---
title: Claude Managed Agents overview
url: https://platform.claude.com/docs/en/managed-agents/overview
description: Pre-built, configurable agent harness that runs in managed infrastructure. Best for long-running tasks and asynchronous work.
featureMetadata:
  topic:
    title: Managed Agents
    url: https://platform.claude.com/docs/en/managed-agents/overview
  status: beta
  betaHeader: managed-agents-2026-04-01
  zdr:
    eligibility: not-eligible
    note: Not eligible for ZDR, except for self-hosted Managed Agents under Legacy ZDR. Sessions are stateful resources; transcripts persist until you delete them.
  supportedModels:
    - claude-fable-5-2
    - claude-mythos-5-2
    - claude-fable-5-1
    - claude-mythos-5-1
    - claude-fable-5
    - claude-mythos-5
    - claude-mythos-preview
    - claude-opus-5-6
    - claude-opus-5-5
    - claude-opus-5
    - claude-sonnet-5-6
    - claude-sonnet-5-5
    - claude-sonnet-5
    - claude-haiku-5-5
    - claude-haiku-4-5-20251001
    - claude-opus-4-8
    - claude-opus-4-7
    - claude-opus-4-6
    - claude-sonnet-4-6
    - claude-opus-4-5-20251101
  supportedPlatforms:
    Claude API: beta
    Amazon Bedrock: beta
    Claude Platform on AWS: beta
    Claude Models on Google Cloud (Anthropic managed): beta
---

Anthropic offers two ways to build with Claude, each suited to different use cases:

|  | Messages API | Claude Managed Agents |
| ----- | ----- | ----- |
| **What it is** | Direct model prompting access | Pre-built, configurable agent harness that runs in managed infrastructure |
| **Best for** | Custom agent loops and fine-grained control | Long-running tasks and asynchronous work |

Claude Managed Agents provides the harness and infrastructure for running Claude as an autonomous agent. Instead of building your own agent loop, tool execution, and runtime, you get a fully managed environment where Claude can read files, run commands, browse the web, and run code securely. The harness supports built-in prompt caching, compaction, and other performance optimizations for high-quality, efficient agent outputs. To build your own agent loop with direct model access instead, see [Using the Messages API](https://platform.claude.com/docs/en/build-with-claude/working-with-messages).

<Note>
  Claude Managed Agents is also available on [Amazon Bedrock](https://platform.claude.com/docs/en/managed-agents/amazon-bedrock), [Claude Platform on AWS](https://platform.claude.com/docs/en/build-with-claude/claude-platform-on-aws#claude-managed-agents), and [Claude Models on Google Cloud (Anthropic managed)](https://platform.claude.com/docs/en/build-with-claude/claude-models-on-google-cloud/anthropic-managed#claude-managed-agents). On these platforms, some features and session behavior differ from the Claude API. For the differences, follow those links.
</Note>

<CardGroup cols={3}>
  <Card title="Quickstart" icon="play" href="https://platform.claude.com/docs/en/managed-agents/quickstart">
    Create your first agent session
  </Card>

  <Card title="Start a session" icon="code-brackets" href="https://platform.claude.com/docs/en/managed-agents/sessions">
    Create a session and send your first event
  </Card>

  <Card title="Reference" icon="book" href="https://platform.claude.com/docs/en/managed-agents/reference">
    Event types, rate limits, CLI flags, and other lookup tables
  </Card>
</CardGroup>

## Core concepts

Claude Managed Agents is built around four concepts:

| Concept | Description |
| ----- | ----- |
| **Agent** | The model, system prompt, tools, MCP servers, and skills |
| **Environment** | Configuration for where sessions run: an Anthropic-managed cloud sandbox, or a self-hosted sandbox on your own infrastructure |
| **Session** | A running agent instance within an environment, performing a specific task and generating outputs |
| **Events** | Messages exchanged between your application and the agent (user turns, tool results, status updates) |

## How it works

<Steps>
  <Step title="Create an agent">
    Define the model, system prompt, tools, MCP servers, and skills. Create the agent once and reference it by ID across sessions.
  </Step>

  <Step title="Create an environment">
    [Configure where the agent runs](https://platform.claude.com/docs/en/managed-agents/choosing-an-environment): a cloud sandbox, or a [self-hosted sandbox](https://platform.claude.com/docs/en/managed-agents/self-hosted-sandboxes) on your own infrastructure.
  </Step>

  <Step title="Start a session">
    Launch a session that references your agent and environment configuration.
  </Step>

  <Step title="Send events and stream responses">
    Send user messages as events. Claude autonomously runs tools and streams back results through server-sent events (SSE). The Managed Agents service keeps the event history, and you can fetch it in full.
  </Step>

  <Step title="Steer or interrupt">
    Send additional user events to guide the agent while it runs, or interrupt it to change direction.
  </Step>
</Steps>

## When to use Claude Managed Agents

Claude Managed Agents is best for workloads that need:

* **Long-running execution:** Tasks that run for minutes or hours with multiple tool calls
* **Cloud infrastructure:** Secure sandboxes with preinstalled packages and network access
* **Self-hosted execution:** Sandboxes on infrastructure you control for compliance or data-residency requirements
* **Self-hosted service:** The whole Managed Agents service on your own infrastructure, with [self-hosted Claude Managed Agents](https://platform.claude.com/docs/en/managed-agents/self-hosted)
* **Minimal infrastructure:** No need to build your own agent loop, sandbox, or tool execution layer
* **Stateful sessions:** Persistent filesystems and conversation history across multiple interactions
* **Scheduled execution:** Recurring agent runs on a cron schedule through [scheduled deployments](https://platform.claude.com/docs/en/managed-agents/scheduled-deployments)

## Supported tools

Claude Managed Agents gives Claude access to a set of built-in tools:

* **Bash:** Run shell commands in the sandbox
* **File operations:** Read, write, edit, glob, and grep files in the sandbox
* **Web search and fetch:** Search the web and retrieve content from URLs, optionally restricted to an allowlist or blocklist of domains
* **MCP servers:** Connect to external tool providers

See [Tools](https://platform.claude.com/docs/en/managed-agents/tools) for the full list and configuration options.

## Beta access

Claude Managed Agents is in beta, and you can use it with cloud or self-hosted sandboxes without applying to join the beta. To get started, you need:

1. Credentials for the Claude API (see [Authentication](https://platform.claude.com/docs/en/manage-claude/authentication)) or for a [cloud platform that offers Managed Agents](https://platform.claude.com/docs/en/managed-agents/overview#feature-availability).
2. A [beta header](https://platform.claude.com/docs/en/api/beta-headers#endpoint-specific-headers) on each request to a Managed Agents endpoint.
3. For cloud or self-hosted sandboxes, an organization without [HIPAA readiness](https://platform.claude.com/docs/en/manage-claude/api-and-data-retention#hipaa-readiness) enabled.

The SDK and the [`ant` CLI](https://platform.claude.com/docs/en/cli-sdks-libraries/cli/quickstart) set the beta header for you. In raw HTTP requests, send `anthropic-beta: managed-agents-2026-04-01`. If the page for the feature you’re calling gives other header instructions, follow that page.

Within the beta, [MCP tunnels](https://platform.claude.com/docs/en/agents-and-tools/mcp-tunnels/overview) and [dreaming](https://platform.claude.com/docs/en/managed-agents/dreams) are in a more limited research preview. To enable them, [request access to the research preview](https://claude.com/form/claude-managed-agents).

Claude Managed Agents is stateful by design: sessions are long-running, resume cleanly after pauses, and store conversation history, sandbox state, and outputs server-side. Because of this, Managed Agents is not currently eligible for [Zero Data Retention](https://platform.claude.com/docs/en/manage-claude/api-and-data-retention#zero-data-retention-zdr-scope) or HIPAA Business Associate Agreement (BAA) coverage. The exception for Zero Data Retention is self-hosted Claude Managed Agents, where you store that data yourself, as [How long data is kept](https://platform.claude.com/docs/en/managed-agents/self-hosted-data-and-access#how-long-data-is-kept) describes. You retain control over this data: you can [delete sessions](https://platform.claude.com/docs/en/managed-agents/session-operations#deleting-a-session), and separately delete any [files](https://platform.claude.com/docs/en/build-with-claude/files#delete-a-file) you uploaded, at any time through the API. For eligibility across all features, see [API and data retention](https://platform.claude.com/docs/en/manage-claude/api-and-data-retention#feature-eligibility).

See [Rate limits](https://platform.claude.com/docs/en/managed-agents/reference#rate-limits) and [Branding guidelines](https://platform.claude.com/docs/en/managed-agents/reference#branding-guidelines) in the reference.

## Availability

Managed Agents are in beta on every model.

### API support

#### Claude API, [Amazon Bedrock](https://platform.claude.com/docs/en/build-with-claude/claude-in-amazon-bedrock), [Claude Platform on AWS](https://platform.claude.com/docs/en/build-with-claude/claude-platform-on-aws), [Claude Models on Google Cloud (Anthropic managed)](https://platform.claude.com/docs/en/build-with-claude/claude-models-on-google-cloud/anthropic-managed)

| Status | Models |
| ----- | ----- |
| Beta | [All models](https://platform.claude.com/docs/en/models/overview) |

### Required beta headers

[Beta headers overview](https://platform.claude.com/docs/en/api/beta-headers)

Beta headers allow you to access experimental features and new model capabilities before they become part of the standard API.

* `managed-agents-2026-04-01`

### Data handling

[Data handling overview](https://platform.claude.com/docs/en/manage-claude/api-and-data-retention#feature-eligibility)

| Item | Zero data retention | HIPAA |
| ----- | ----- | ----- |
| Status | Not eligible | Not eligible |
| Details | Not eligible for ZDR, except for self-hosted Managed Agents under Legacy ZDR. Sessions are stateful resources; transcripts persist until you delete them. [Learn more](https://platform.claude.com/docs/en/managed-agents/self-hosted-data-and-access#how-long-data-is-kept) | Not eligible for HIPAA. Applies to all Managed Agents sub-features. |

Applicable endpoints:

* `/v1/agents`
* `/v1/sessions`
* `/v1/environments`