---
title: Get started with Claude Managed Agents
url: https://platform.claude.com/docs/en/managed-agents/quickstart
description: Create your first autonomous agent.
featureMetadata:
  topic:
    title: Managed Agents
    url: https://platform.claude.com/docs/en/managed-agents/overview
  status: beta
  betaHeader: managed-agents-2026-04-01
  zdr:
    eligibility: not-eligible
    note: Not eligible for ZDR, except for self-hosted Managed Agents under Legacy ZDR. Sessions are stateful resources; transcripts persist until you delete them.
  supportedModels:
    - claude-fable-5-2
    - claude-mythos-5-2
    - claude-fable-5-1
    - claude-mythos-5-1
    - claude-fable-5
    - claude-mythos-5
    - claude-mythos-preview
    - claude-opus-5-6
    - claude-opus-5-5
    - claude-opus-5
    - claude-sonnet-5-6
    - claude-sonnet-5-5
    - claude-sonnet-5
    - claude-haiku-5-5
    - claude-haiku-4-5-20251001
    - claude-opus-4-8
    - claude-opus-4-7
    - claude-opus-4-6
    - claude-sonnet-4-6
    - claude-opus-4-5-20251101
  supportedPlatforms:
    Claude API: beta
    Amazon Bedrock: beta
    Claude Platform on AWS: beta
    Claude Models on Google Cloud (Anthropic managed): beta
---

This guide walks you through creating an agent, setting up an environment, starting a session, and streaming agent responses.

Let Claude Code set up your agent for you

```text
/claude-api managed-agents-onboard
```

## Core concepts

| Concept | Description |
| ----- | ----- |
| **Agent** | The model, system prompt, tools, MCP servers, and skills |
| **Environment** | Configuration for where sessions run: an Anthropic-managed cloud sandbox, or a self-hosted sandbox on your own infrastructure |
| **Session** | A running agent instance within an environment, performing a specific task and generating outputs |
| **Events** | Messages exchanged between your application and the agent (user turns, tool results, status updates) |

## Before you begin

The examples use the Claude API. If you use one of the following cloud platforms, follow its setup steps instead and adapt this page’s examples:

* **Claude Models on Google Cloud (Anthropic managed):** Follow the [setup steps on Claude Models on Google Cloud (Anthropic managed)](https://platform.claude.com/docs/en/build-with-claude/claude-models-on-google-cloud/anthropic-managed#before-making-api-calls), then see [Making requests on Claude Models on Google Cloud (Anthropic managed)](https://platform.claude.com/docs/en/build-with-claude/claude-models-on-google-cloud/anthropic-managed#making-requests).
* **Claude Platform on AWS:** Follow the [setup steps on Claude Platform on AWS](https://platform.claude.com/docs/en/build-with-claude/claude-platform-on-aws#before-making-api-calls), then see [Making requests on Claude Platform on AWS](https://platform.claude.com/docs/en/build-with-claude/claude-platform-on-aws#making-requests).

<Steps continues>
  <Step title="Create a Claude Console account">
    [Sign up](https://platform.claude.com/) for a Claude Console account, or sign in to the one you have.
  </Step>

  <Step title="Choose how to authenticate">
    Signing in with the CLI is recommended for local development.

    For code that runs in CI or on a server with an identity provider, set up [Workload Identity Federation](https://platform.claude.com/docs/en/manage-claude/workload-identity-federation) instead. For other ways to authenticate, see [Authentication](https://platform.claude.com/docs/en/manage-claude/authentication).

    Follow the steps for one of the following options.
  </Step>
</Steps>

**CLI**

<Steps continued>
  <Step title="Install the CLI" stepNumber={3}>
    <Tabs noDeepLinks>
      <Tab title="curl (macOS, Linux, WSL)">
        ```bash
        curl -fsSL https://platform.claude.com/install/ant.sh | sh
        ```
      </Tab>

      <Tab title="Homebrew (macOS)">
        ```bash
        brew install anthropics/tap/ant
        ```
      </Tab>

      <Tab title="go install">
        You can also install the CLI from source with `go install`, which requires Go 1.26.11 or later.

        ```bash
        go install github.com/anthropics/anthropic-cli/v2/cmd/ant@latest
        ```

        `go install` places the binary in `$(go env GOPATH)/bin`. Add that directory to your `PATH` if it isn’t already there:

        ```bash
        export PATH="$PATH:$(go env GOPATH)/bin"
        ```
      </Tab>
    </Tabs>

    On Windows, you can install the CLI inside [Windows Subsystem for Linux (WSL)](https://learn.microsoft.com/windows/wsl/install) with the curl command. If you sign in with the CLI inside WSL, also run your code there so that it finds your sign-in.
  </Step>

  <Step title="Sign in" stepNumber={4}>
    ```bash CLI
    ant auth login
    ```

    Your browser opens. The first time you sign in, select an organization if you belong to more than one, and then a workspace.

    After you sign in, the SDK and the CLI use your credentials automatically unless `ANTHROPIC_API_KEY` is set (see [Which credential is used](https://platform.claude.com/docs/en/manage-claude/authentication#which-credential-is-used)).
  </Step>
</Steps>

**API key**

<Steps continued>
  <Step title="Create an API key" stepNumber={3}>
    Create an API key by following the steps in [Get your Claude API key](https://platform.claude.com/docs/en/get-api-key#create-an-api-key).
  </Step>

  <Step title="Set the environment variable" stepNumber={4}>
    Set the key as an environment variable for your current shell session:

    ```bash
    export ANTHROPIC_API_KEY="sk-ant-..."
    ```

    The SDK and the CLI read `ANTHROPIC_API_KEY` automatically. To set it for every new shell or on Windows, see [API key](https://platform.claude.com/docs/en/cli-sdks-libraries/cli/authentication#api-key) on the CLI authentication options page.
  </Step>
</Steps>

**API key**

To run the CLI examples, install the CLI:

<Tabs noDeepLinks>
  <Tab title="curl (macOS, Linux, WSL)">
    ```bash
    curl -fsSL https://platform.claude.com/install/ant.sh | sh
    ```
  </Tab>

  <Tab title="Homebrew (macOS)">
    ```bash
    brew install anthropics/tap/ant
    ```
  </Tab>

  <Tab title="go install">
    You can also install the CLI from source with `go install`, which requires Go 1.26.11 or later.

    ```bash
    go install github.com/anthropics/anthropic-cli/v2/cmd/ant@latest
    ```

    `go install` places the binary in `$(go env GOPATH)/bin`. Add that directory to your `PATH` if it isn’t already there:

    ```bash
    export PATH="$PATH:$(go env GOPATH)/bin"
    ```
  </Tab>
</Tabs>

On Windows, you can install the CLI inside [Windows Subsystem for Linux (WSL)](https://learn.microsoft.com/windows/wsl/install) with the curl command. If you sign in with the CLI inside WSL, also run your code there so that it finds your sign-in.

## Install the SDK

<Tabs>
  <Tab title="Python">
    ```bash
    pip install anthropic
    ```
  </Tab>

  <Tab title="TypeScript">
    ```bash
    npm install @anthropic-ai/sdk
    ```
  </Tab>

  <Tab title="Java">
    <Tabs>
      <Tab title="Gradle">
        ```kotlin
        implementation("com.anthropic:anthropic-java:3.27.0")
        ```
      </Tab>

      <Tab title="Maven">
        ```xml
        <dependency>
            <groupId>com.anthropic</groupId>
            <artifactId>anthropic-java</artifactId>
            <version>3.27.0</version>
        </dependency>
        ```
      </Tab>
    </Tabs>
  </Tab>

  <Tab title="Go">
    ```bash
    go get github.com/anthropics/anthropic-sdk-go/v2
    ```
  </Tab>

  <Tab title="C#">
    ```bash
    dotnet add package Anthropic
    ```
  </Tab>

  <Tab title="Ruby">
    ```bash
    bundle add anthropic
    ```
  </Tab>

  <Tab title="PHP">
    ```bash
    composer require "anthropic-ai/sdk" "guzzlehttp/guzzle:^7"
    ```
  </Tab>

  <Tab title="Rust">
    ```bash
    cargo add anthropic
    cargo add tokio --features macros,rt-multi-thread
    ```
  </Tab>
</Tabs>

## Create your first session

<Steps>
  <Step title="Create an agent">
    Create an agent that defines the model, system prompt, and available tools.

    <CodeGroup defaultLanguage="CLI">
      **CLI sign-in**

      <CodeGroupItem>
        ```bash cURL
        curl -sS --fail-with-body https://api.anthropic.com/v1/agents \
          -H "Authorization: Bearer $(ant auth print-credentials --access-token)" \
          -H "anthropic-version: 2026-10-21" \
          -H "anthropic-beta: managed-agents-2026-04-01" \
          -H "content-type: application/json" \
          -d '{
            "name": "Coding Assistant",
            "model": "claude-opus-5-6",
            "system": "You are a helpful coding assistant. Write clean, well-documented code.",
            "tools": [
              {
                "type": "agent_toolset_20260401",
                "configs": [
                  {"name": "web_search", "enabled": false},
                  {"name": "web_fetch", "enabled": false}
                ]
              }
            ]
          }'
        ```

        Save the returned `agent.id`. You’ll reference it in every session you create.
      </CodeGroupItem>

      **API key**

      <CodeGroupItem>
        ```bash cURL
        curl -sS --fail-with-body https://api.anthropic.com/v1/agents \
          -H "x-api-key: $ANTHROPIC_API_KEY" \
          -H "anthropic-version: 2026-10-21" \
          -H "anthropic-beta: managed-agents-2026-04-01" \
          -H "content-type: application/json" \
          -d '{
            "name": "Coding Assistant",
            "model": "claude-opus-5-6",
            "system": "You are a helpful coding assistant. Write clean, well-documented code.",
            "tools": [
              {
                "type": "agent_toolset_20260401",
                "configs": [
                  {"name": "web_search", "enabled": false},
                  {"name": "web_fetch", "enabled": false}
                ]
              }
            ]
          }'
        ```

        Save the returned `agent.id`. You’ll reference it in every session you create.
      </CodeGroupItem>

      <CodeGroupItem>
        ```bash CLI
        ant apply coding-assistant.md
        ```

        <File filename="coding-assistant.md">
          ```markdown
          ---
          name: Coding Assistant
          model: claude-opus-5-6
          tools:
            - type: agent_toolset_20260401
              configs:
                - name: web_search
                  enabled: false
                - name: web_fetch
                  enabled: false
          ---

          You are a helpful coding assistant. Write clean, well-documented code.
          ```
        </File>

        [`ant apply`](https://platform.claude.com/docs/en/cli-sdks-libraries/cli/apply) prints the agent’s ID and records it in `claude-lock.json`. You’ll reference it in every session you create.
      </CodeGroupItem>

      <CodeGroupItem>
        ```python Python
        from anthropic import Anthropic

        client = Anthropic()

        agent = client.beta.agents.create(
            name="Coding Assistant",
            model="claude-opus-5-6",
            system="You are a helpful coding assistant. Write clean, well-documented code.",
            tools=[
                {
                    "type": "agent_toolset_20260401",
                    "configs": [
                        {"name": "web_search", "enabled": False},
                        {"name": "web_fetch", "enabled": False},
                    ],
                },
            ],
        )

        print(f"Agent ID: {agent.id}, version: {agent.version}")
        ```

        Save the returned `agent.id`. You’ll reference it in every session you create.
      </CodeGroupItem>

      <CodeGroupItem>
        ```typescript TypeScript
        import Anthropic from "@anthropic-ai/sdk";

        const client = new Anthropic();

        const agent = await client.beta.agents.create({
          name: "Coding Assistant",
          model: "claude-opus-5-6",
          system: "You are a helpful coding assistant. Write clean, well-documented code.",
          tools: [
            {
              type: "agent_toolset_20260401",
              configs: [
                { name: "web_search", enabled: false },
                { name: "web_fetch", enabled: false }
              ]
            }
          ]
        });

        console.log(`Agent ID: ${agent.id}, version: ${agent.version}`);
        ```

        Save the returned `agent.id`. You’ll reference it in every session you create.
      </CodeGroupItem>

      <CodeGroupItem>
        ```csharp C#
        using Anthropic;
        using Anthropic.Models.Beta.Agents;
        using Anthropic.Models.Beta.Environments;
        using Anthropic.Models.Beta.Sessions;
        using Anthropic.Models.Beta.Sessions.Events;

        var client = new AnthropicClient();

        var agent = await client.Beta.Agents.Create(new()
        {
            Name = "Coding Assistant",
            Model = BetaManagedAgentsModel.ClaudeOpus5_6,
            System = "You are a helpful coding assistant. Write clean, well-documented code.",
            Tools =
            [
                new BetaManagedAgentsAgentToolset20260401Params
                {
                    Configs =
                    [
                        new BetaManagedAgentsWebSearchToolConfigParams { Enabled = false },
                        new BetaManagedAgentsWebFetchToolConfigParams { Enabled = false },
                    ],
                },
            ],
        });

        Console.WriteLine($"Agent ID: {agent.ID}, version: {agent.Version}");
        ```

        Save the returned `agent.id`. You’ll reference it in every session you create.
      </CodeGroupItem>

      <CodeGroupItem>
        ```go Go
        package main

        import (
        	"context"
        	"fmt"

        	"github.com/anthropics/anthropic-sdk-go/v2"
        )

        func main() {
        	client := anthropic.NewClient()
        	ctx := context.Background()

        	agent, err := client.Beta.Agents.New(ctx, anthropic.BetaAgentNewParams{
        		Name: "Coding Assistant",
        		Model: anthropic.BetaManagedAgentsModelConfigParams{
        			ID: anthropic.BetaManagedAgentsModelClaudeOpus5_6,
        		},
        		System: anthropic.String("You are a helpful coding assistant. Write clean, well-documented code."),
        		Tools: []anthropic.BetaAgentNewParamsToolUnion{{
        			OfAgentToolset20260401: &anthropic.BetaManagedAgentsAgentToolset20260401Params{
        				Configs: []anthropic.BetaManagedAgentsAgentToolConfigParamsUnion{
        					{OfWebSearch: &anthropic.BetaManagedAgentsWebSearchToolConfigParams{
        						Enabled: anthropic.Bool(false),
        					}},
        					{OfWebFetch: &anthropic.BetaManagedAgentsWebFetchToolConfigParams{
        						Enabled: anthropic.Bool(false),
        					}},
        				},
        			},
        		}},
        	})
        	if err != nil {
        		panic(err)
        	}

        	fmt.Printf("Agent ID: %s, version: %d\n", agent.ID, agent.Version)
        ```

        Save the returned `agent.id`. You’ll reference it in every session you create.
      </CodeGroupItem>

      <CodeGroupItem>
        ```java Java
        import com.anthropic.client.okhttp.AnthropicOkHttpClient;
        import com.anthropic.models.beta.agents.AgentCreateParams;
        import com.anthropic.models.beta.agents.BetaManagedAgentsAgentToolset20260401Params;
        import com.anthropic.models.beta.agents.BetaManagedAgentsModel;
        import com.anthropic.models.beta.agents.BetaManagedAgentsWebFetchToolConfigParams;
        import com.anthropic.models.beta.agents.BetaManagedAgentsWebSearchToolConfigParams;
        import com.anthropic.models.beta.environments.BetaCloudConfigParams;
        import com.anthropic.models.beta.environments.BetaLimitedNetworkParams;
        import com.anthropic.models.beta.environments.EnvironmentCreateParams;
        import com.anthropic.models.beta.sessions.SessionCreateParams;
        import com.anthropic.models.beta.sessions.events.BetaManagedAgentsUserMessageEventParams;
        import com.anthropic.models.beta.sessions.events.EventSendParams;

        void main() {
            var client = AnthropicOkHttpClient.fromEnv();

            var agent = client.beta().agents().create(AgentCreateParams.builder()
                .name("Coding Assistant")
                .model(BetaManagedAgentsModel.CLAUDE_OPUS_5_6)
                .system("You are a helpful coding assistant. Write clean, well-documented code.")
                .addTool(BetaManagedAgentsAgentToolset20260401Params.builder()
                    .addConfig(BetaManagedAgentsWebSearchToolConfigParams.builder()
                        .enabled(false)
                        .build())
                    .addConfig(BetaManagedAgentsWebFetchToolConfigParams.builder()
                        .enabled(false)
                        .build())
                    .build())
                .build());

            IO.println("Agent ID: " + agent.id() + ", version: " + agent.version());
        ```

        Save the returned `agent.id`. You’ll reference it in every session you create.
      </CodeGroupItem>

      <CodeGroupItem>
        ```php PHP
        use Anthropic\Beta\Agents\BetaManagedAgentsAgentToolset20260401Params;
        use Anthropic\Beta\Agents\BetaManagedAgentsModel;
        use Anthropic\Beta\Agents\BetaManagedAgentsWebFetchToolConfigParams;
        use Anthropic\Beta\Agents\BetaManagedAgentsWebSearchToolConfigParams;
        use Anthropic\Client;

        $client = new Client();

        $agent = $client->beta->agents->create(
            name: 'Coding Assistant',
            model: BetaManagedAgentsModel::CLAUDE_OPUS_5_6,
            system: 'You are a helpful coding assistant. Write clean, well-documented code.',
            tools: [
                BetaManagedAgentsAgentToolset20260401Params::with(
                    configs: [
                        BetaManagedAgentsWebSearchToolConfigParams::with(enabled: false),
                        BetaManagedAgentsWebFetchToolConfigParams::with(enabled: false),
                    ],
                ),
            ],
        );

        echo "Agent ID: {$agent->id}, version: {$agent->version}\n";
        ```

        Save the returned `agent.id`. You’ll reference it in every session you create.
      </CodeGroupItem>

      <CodeGroupItem>
        ```ruby Ruby
        require "anthropic"

        client = Anthropic::Client.new

        agent = client.beta.agents.create(
          name: "Coding Assistant",
          model: Anthropic::Beta::BetaManagedAgentsModel::CLAUDE_OPUS_5_6,
          system_: "You are a helpful coding assistant. Write clean, well-documented code.",
          tools: [
            {
              type: "agent_toolset_20260401",
              configs: [
                {name: "web_search", enabled: false},
                {name: "web_fetch", enabled: false}
              ]
            }
          ]
        )

        puts "Agent ID: #{agent.id}, version: #{agent.version}"
        ```

        Save the returned `agent.id`. You’ll reference it in every session you create.
      </CodeGroupItem>

      <CodeGroupItem>
        ```rust Rust
        use anthropic::{
            Client,
            types::beta::{
                agents::{
                    AgentCreateParams, BetaManagedAgentsAgentToolset20260401Params, BetaManagedAgentsModel,
                    BetaManagedAgentsWebFetchToolConfigParams, BetaManagedAgentsWebSearchToolConfigParams,
                },
                environments::{BetaCloudConfigParams, BetaLimitedNetworkParams, EnvironmentCreateParams},
                sessions::{
                    SessionCreateParams,
                    events::{
                        BetaManagedAgentsAgentMessageContentBlock as Block, BetaManagedAgentsEventParams,
                        BetaManagedAgentsStreamSessionEvents as Event, EventSendParams,
                    },
                },
            },
        };

        #[tokio::main]
        async fn main() -> anthropic::Result<()> {
            let client = Client::from_env()?;

            let toolset = BetaManagedAgentsAgentToolset20260401Params::new()
                .add_config(BetaManagedAgentsWebSearchToolConfigParams::new().enabled(false))
                .add_config(BetaManagedAgentsWebFetchToolConfigParams::new().enabled(false));
            let params = AgentCreateParams::builder()
                .name("Coding Assistant")
                .model(BetaManagedAgentsModel::ClaudeOpus5_6)
                .system("You are a helpful coding assistant. Write clean, well-documented code.")
                .add_tool(toolset)
                .build();
            let agent = client.beta().agents().create(params).await?;

            println!("Agent ID: {}, version: {}", agent.id, agent.version);
        ```

        Save the returned `agent.id`. You’ll reference it in every session you create.
      </CodeGroupItem>

      <CodeGroupItem>
        ```hcl Terraform
        terraform {
          required_providers {
            anthropic = {
              source = "anthropics/anthropic"
            }
          }
        }

        provider "anthropic" {
          organization_id = "00000000-0000-0000-0000-000000000000" # Replace with your organization ID
        }

        resource "anthropic_beta_agent" "coding_assistant" {
          name   = "Coding Assistant"
          model  = { id = "claude-opus-5-6" }
          system = "You are a helpful coding assistant. Write clean, well-documented code."
          tools = [
            {
              agent_toolset_20260401 = {
                configs = [
                  { web_search = { enabled = false } },
                  { web_fetch = { enabled = false } },
                ]
              }
            },
          ]
        }

        output "agent_id" {
          value = anthropic_beta_agent.coding_assistant.id
        }

        output "agent_version" {
          value = anthropic_beta_agent.coding_assistant.version
        }
        ```

        `terraform apply` prints the agent’s ID as the `agent_id` output. You’ll reference it in every session you create.
      </CodeGroupItem>
    </CodeGroup>

    The `agent_toolset_20260401` tool type enables the prebuilt agent tools (bash, file operations, web search, and more). This example disables web search and web fetch because the task in this guide, writing a short Python script, doesn’t use the web. Give an agent [only the tools it needs](https://platform.claude.com/docs/en/managed-agents/secure-deployment#give-the-agent-the-smallest-tool-set). See [Tools](https://platform.claude.com/docs/en/managed-agents/tools) for the complete list and per-tool configuration options.
  </Step>

  <Step title="Create an environment">
    An environment defines the sandbox where your agent runs. This one uses `limited` [networking](https://platform.claude.com/docs/en/managed-agents/environments#networking) with package managers allowed, so code running in the sandbox can reach public [package registries and code hosts](https://platform.claude.com/docs/en/managed-agents/environments#package-manager-hosts). With `limited` networking, the [`allowed_hosts` (java, php: `allowedHosts`; csharp, go: `AllowedHosts`) list](https://platform.claude.com/docs/en/managed-agents/environments#networking) also applies to web search and web fetch, even though they run outside the sandbox. With no hosts listed, as in this environment, they return no pages or search results. If your own agent uses these tools, add the hosts it needs to that list.

    <CodeGroup defaultLanguage="CLI">
      **CLI sign-in**

      <CodeGroupItem>
        ```bash cURL
        curl -sS --fail-with-body https://api.anthropic.com/v1/environments \
          -H "Authorization: Bearer $(ant auth print-credentials --access-token)" \
          -H "anthropic-version: 2026-10-21" \
          -H "anthropic-beta: managed-agents-2026-04-01" \
          -H "content-type: application/json" \
          -d '{
            "name": "quickstart-env",
            "config": {
              "type": "cloud",
              "networking": {"type": "limited", "allow_package_managers": true}
            }
          }'
        ```

        Save the returned `environment.id` too.
      </CodeGroupItem>

      **API key**

      <CodeGroupItem>
        ```bash cURL
        curl -sS --fail-with-body https://api.anthropic.com/v1/environments \
          -H "x-api-key: $ANTHROPIC_API_KEY" \
          -H "anthropic-version: 2026-10-21" \
          -H "anthropic-beta: managed-agents-2026-04-01" \
          -H "content-type: application/json" \
          -d '{
            "name": "quickstart-env",
            "config": {
              "type": "cloud",
              "networking": {"type": "limited", "allow_package_managers": true}
            }
          }'
        ```

        Save the returned `environment.id` too.
      </CodeGroupItem>

      <CodeGroupItem>
        ```bash CLI
        ant apply environment.yaml
        ```

        <File filename="environment.yaml">
          ```yaml
          # yaml-language-server: $schema=https://platform.claude.com/schemas/ant/beta/environment.json
          name: quickstart-env
          config:
            type: cloud
            networking:
              type: limited
              allow_package_managers: true
          ```
        </File>

        [`ant apply`](https://platform.claude.com/docs/en/cli-sdks-libraries/cli/apply) records the environment’s ID in `claude-lock.json` too. To create the agent and the environment with one command, pass both files: `ant apply coding-assistant.md environment.yaml`.
      </CodeGroupItem>

      <CodeGroupItem>
        ```python Python
        environment = client.beta.environments.create(
            name="quickstart-env",
            config={
                "type": "cloud",
                "networking": {"type": "limited", "allow_package_managers": True},
            },
        )

        print(f"Environment ID: {environment.id}")
        ```

        Save the returned `environment.id` too.
      </CodeGroupItem>

      <CodeGroupItem>
        ```typescript TypeScript
        const environment = await client.beta.environments.create({
          name: "quickstart-env",
          config: {
            type: "cloud",
            networking: { type: "limited", allow_package_managers: true }
          }
        });

        console.log(`Environment ID: ${environment.id}`);
        ```

        Save the returned `environment.id` too.
      </CodeGroupItem>

      <CodeGroupItem>
        ```csharp C#
        var environment = await client.Beta.Environments.Create(new()
        {
            Name = "quickstart-env",
            Config = new BetaCloudConfigParams
            {
                Networking = new BetaLimitedNetworkParams { AllowPackageManagers = true },
            },
        });

        Console.WriteLine($"Environment ID: {environment.ID}");
        ```

        Save the returned `environment.id` too.
      </CodeGroupItem>

      <CodeGroupItem>
        ```go Go
        environment, err := client.Beta.Environments.New(ctx, anthropic.BetaEnvironmentNewParams{
        	Name: "quickstart-env",
        	Config: anthropic.BetaEnvironmentNewParamsConfigUnion{
        		OfCloud: &anthropic.BetaCloudConfigParams{
        			Networking: anthropic.BetaCloudConfigParamsNetworkingUnion{
        				OfLimited: &anthropic.BetaLimitedNetworkParams{
        					AllowPackageManagers: anthropic.Bool(true),
        				},
        			},
        		},
        	},
        })
        if err != nil {
        	panic(err)
        }

        fmt.Printf("Environment ID: %s\n", environment.ID)
        ```

        Save the returned `environment.id` too.
      </CodeGroupItem>

      <CodeGroupItem>
        ```java Java
        var environment = client.beta().environments().create(EnvironmentCreateParams.builder()
            .name("quickstart-env")
            .config(BetaCloudConfigParams.builder()
                .networking(BetaLimitedNetworkParams.builder()
                    .allowPackageManagers(true)
                    .build())
                .build())
            .build());

        IO.println("Environment ID: " + environment.id());
        ```

        Save the returned `environment.id` too.
      </CodeGroupItem>

      <CodeGroupItem>
        ```php PHP
        $environment = $client->beta->environments->create(
            name: 'quickstart-env',
            config: [
                'type' => 'cloud',
                'networking' => ['type' => 'limited', 'allow_package_managers' => true],
            ],
        );

        echo "Environment ID: {$environment->id}\n";
        ```

        Save the returned `environment.id` too.
      </CodeGroupItem>

      <CodeGroupItem>
        ```ruby Ruby
        environment = client.beta.environments.create(
          name: "quickstart-env",
          config: {type: "cloud", networking: {type: "limited", allow_package_managers: true}}
        )

        puts "Environment ID: #{environment.id}"
        ```

        Save the returned `environment.id` too.
      </CodeGroupItem>

      <CodeGroupItem>
        ```rust Rust
        let networking = BetaLimitedNetworkParams::new().allow_package_managers(true);
        let params = EnvironmentCreateParams::new("quickstart-env")
            .config(BetaCloudConfigParams::new().networking(networking));
        let environment = client.beta().environments().create(params).await?;

        println!("Environment ID: {}", environment.id);
        ```

        Save the returned `environment.id` too.
      </CodeGroupItem>

      <CodeGroupItem>
        ```hcl Terraform
        resource "anthropic_beta_environment" "quickstart_env" {
          name = "quickstart-env"
          config = {
            cloud = {
              networking = {
                limited = {
                  allow_package_managers = true
                }
              }
            }
          }
        }

        output "environment_id" {
          value = anthropic_beta_environment.quickstart_env.id
        }
        ```

        `terraform apply` prints the environment’s ID as the `environment_id` output.
      </CodeGroupItem>
    </CodeGroup>

    <Tip>
      This quickstart uses a cloud environment. To decide whether to run tools on your own infrastructure with a [self-hosted sandbox](https://platform.claude.com/docs/en/managed-agents/self-hosted-sandboxes) instead, see [Choosing an agent environment](https://platform.claude.com/docs/en/managed-agents/choosing-an-environment).
    </Tip>
  </Step>

  <Step title="Start a session">
    Create a session that references your agent and environment.

    <CodeGroup>
      **CLI sign-in**

      ```bash cURL
      curl -sS --fail-with-body https://api.anthropic.com/v1/sessions \
        -H "Authorization: Bearer $(ant auth print-credentials --access-token)" \
        -H "anthropic-version: 2026-10-21" \
        -H "anthropic-beta: managed-agents-2026-04-01" \
        -H "content-type: application/json" \
        -d '{
          "agent": "'"$AGENT_ID"'",
          "environment_id": "'"$ENVIRONMENT_ID"'",
          "title": "Quickstart session"
        }'
      ```

      **API key**

      ```bash cURL
      curl -sS --fail-with-body https://api.anthropic.com/v1/sessions \
        -H "x-api-key: $ANTHROPIC_API_KEY" \
        -H "anthropic-version: 2026-10-21" \
        -H "anthropic-beta: managed-agents-2026-04-01" \
        -H "content-type: application/json" \
        -d '{
          "agent": "'"$AGENT_ID"'",
          "environment_id": "'"$ENVIRONMENT_ID"'",
          "title": "Quickstart session"
        }'
      ```

      ```bash CLI
      ant beta:sessions create \
        --agent "$AGENT_ID" \
        --environment-id "$ENVIRONMENT_ID" \
        --title "Quickstart session"
      ```

      ```python Python
      session = client.beta.sessions.create(
          agent=agent.id,
          environment_id=environment.id,
          title="Quickstart session",
      )

      print(f"Session ID: {session.id}")
      ```

      ```typescript TypeScript
      const session = await client.beta.sessions.create({
        agent: agent.id,
        environment_id: environment.id,
        title: "Quickstart session"
      });

      console.log(`Session ID: ${session.id}`);
      ```

      ```csharp C#
      var session = await client.Beta.Sessions.Create(new()
      {
          Agent = agent.ID,
          EnvironmentID = environment.ID,
          Title = "Quickstart session",
      });

      Console.WriteLine($"Session ID: {session.ID}");
      ```

      ```go Go
      session, err := client.Beta.Sessions.New(ctx, anthropic.BetaSessionNewParams{
      	Agent:         anthropic.BetaSessionNewParamsAgentUnion{OfString: anthropic.String(agent.ID)},
      	EnvironmentID: environment.ID,
      	Title:         anthropic.String("Quickstart session"),
      })
      if err != nil {
      	panic(err)
      }

      fmt.Printf("Session ID: %s\n", session.ID)
      ```

      ```java Java
      var session = client.beta().sessions().create(SessionCreateParams.builder()
          .agent(agent.id())
          .environmentId(environment.id())
          .title("Quickstart session")
          .build());

      IO.println("Session ID: " + session.id());
      ```

      ```php PHP
      $session = $client->beta->sessions->create(
          agent: $agent->id,
          environmentID: $environment->id,
          title: 'Quickstart session',
      );

      echo "Session ID: {$session->id}\n";
      ```

      ```ruby Ruby
      session = client.beta.sessions.create(
        agent: agent.id,
        environment_id: environment.id,
        title: "Quickstart session"
      )

      puts "Session ID: #{session.id}"
      ```

      ```rust Rust
      let params = SessionCreateParams::builder()
          .agent(&agent.id)
          .environment_id(&environment.id)
          .title("Quickstart session")
          .build();
      let session = client.beta().sessions().create(params).await?;

      println!("Session ID: {}", session.id);
      ```
    </CodeGroup>
  </Step>

  <Step title="Send a message and stream the response">
    Open a stream, send a user event, then process events as they arrive:

    <CodeGroup exclude="shell">
      <CodeGroupItem language="cURL">
        This workflow needs more logic than a single shell command. Use the [Anthropic SDK](https://platform.claude.com/docs/en/cli-sdks-libraries/overview) to run it.
      </CodeGroupItem>

      <CodeGroupItem language="CLI">
        This workflow needs more logic than a single shell command. Use the [Anthropic SDK](https://platform.claude.com/docs/en/cli-sdks-libraries/overview) to run it.
      </CodeGroupItem>

      ```python Python
      with client.beta.sessions.events.stream(session.id) as stream:
          # Send the user message after the stream opens
          client.beta.sessions.events.send(
              session.id,
              events=[
                  {
                      "type": "user.message",
                      "content": [
                          {
                              "type": "text",
                              "text": "Create a Python script that generates the first 20 Fibonacci numbers and saves them to fibonacci.txt",
                          },
                      ],
                  },
              ],
          )

          # Process streaming events
          for event in stream:
              match event.type:
                  case "agent.message":
                      for block in event.content:
                          if block.type == "text":
                              print(block.text, end="")
                  case "agent.tool_use":
                      print(f"\n[Using tool: {event.name}]")
                  case "session.status_idle":
                      print("\n\nAgent finished.")
                      break
      ```

      ```typescript TypeScript
      const stream = await client.beta.sessions.events.stream(session.id);

      // Send the user message after the stream opens
      await client.beta.sessions.events.send(session.id, {
        events: [
          {
            type: "user.message",
            content: [
              {
                type: "text",
                text: "Create a Python script that generates the first 20 Fibonacci numbers and saves them to fibonacci.txt"
              }
            ]
          }
        ]
      });

      // Process streaming events
      loop: for await (const event of stream) {
        switch (event.type) {
          case "agent.message":
            for (const block of event.content) {
              if (block.type === "text") {
                process.stdout.write(block.text);
              }
            }
            break;
          case "agent.tool_use":
            console.log(`\n[Using tool: ${event.name}]`);
            break;
          case "session.status_idle":
            console.log("\n\nAgent finished.");
            break loop;
        }
      }
      ```

      ```csharp C#
      var stream = client.Beta.Sessions.Events.StreamStreaming(session.ID);

      // Send the user message after the stream opens
      await client.Beta.Sessions.Events.Send(session.ID, new()
      {
          Events =
          [
              new BetaManagedAgentsUserMessageEventParams
              {
                  Content =
                  [
                      new BetaManagedAgentsTextBlock
                      {
                          Text = "Create a Python script that generates the first 20 Fibonacci numbers and saves them to fibonacci.txt",
                      },
                  ],
              },
          ],
      });

      // Process streaming events
      await foreach (var streamEvent in stream)
      {
          if (streamEvent.Value is BetaManagedAgentsAgentMessageEvent message)
          {
              foreach (var block in message.Content)
              {
                  if (block.Value is BetaManagedAgentsTextBlock textBlock)
                  {
                      Console.Write(textBlock.Text);
                  }
              }
          }
          else if (streamEvent.Value is BetaManagedAgentsAgentToolUseEvent toolUse)
          {
              Console.WriteLine($"\n[Using tool: {toolUse.Name}]");
          }
          else if (streamEvent.Value is BetaManagedAgentsSessionStatusIdleEvent)
          {
              Console.WriteLine("\n\nAgent finished.");
              break;
          }
      }
      ```

      ```go Go
      	stream := client.Beta.Sessions.Events.StreamEvents(ctx, session.ID, anthropic.BetaSessionEventStreamParams{})
      	defer stream.Close()

      	// Send the user message after the stream opens
      	_, err = client.Beta.Sessions.Events.Send(ctx, session.ID, anthropic.BetaSessionEventSendParams{
      		Events: []anthropic.BetaManagedAgentsEventParamsUnion{{
      			OfUserMessage: &anthropic.BetaManagedAgentsUserMessageEventParams{
      				Content: []anthropic.BetaManagedAgentsUserMessageEventParamsContentUnion{{
      					OfText: &anthropic.BetaManagedAgentsTextBlockParam{
      						Text: "Create a Python script that generates the first 20 Fibonacci numbers and saves them to fibonacci.txt",
      					},
      				}},
      			},
      		}},
      	})
      	if err != nil {
      		panic(err)
      	}

      	// Process streaming events
      loop:
      	for stream.Next() {
      		switch event := stream.Current().AsAny().(type) {
      		case anthropic.BetaManagedAgentsAgentMessageEvent:
      			for _, block := range event.Content {
      				if block.Type == "text" {
      					fmt.Print(block.Text)
      				}
      			}
      		case anthropic.BetaManagedAgentsAgentToolUseEvent:
      			fmt.Printf("\n[Using tool: %s]\n", event.Name)
      		case anthropic.BetaManagedAgentsSessionStatusIdleEvent:
      			fmt.Print("\n\nAgent finished.\n")
      			break loop
      		}
      	}
      	if err := stream.Err(); err != nil {
      		panic(err)
      	}
      ```

      ```java Java
      try (var stream = client.beta().sessions().events().streamStreaming(session.id())) {
          // Send the user message after the stream opens
          client.beta().sessions().events().send(session.id(), EventSendParams.builder()
              .addEvent(BetaManagedAgentsUserMessageEventParams.builder()
                  .addTextContent("Create a Python script that generates the first 20 Fibonacci numbers and saves them to fibonacci.txt")
                  .build())
              .build());

          // Process streaming events
          loop:
          for (var event : stream) {
              switch (event.type().value()) {
                  case AGENT_MESSAGE -> event.asAgentMessage().content().forEach(block -> block.text().ifPresent(textBlock -> IO.print(textBlock.text())));
                  case AGENT_TOOL_USE -> IO.println("\n[Using tool: " + event.asAgentToolUse().name() + "]");
                  case SESSION_STATUS_IDLE -> {
                      IO.println("\n\nAgent finished.");
                      break loop;
                  }
              }
          }
      }
      ```

      ```php PHP
      $stream = $client->beta->sessions->events->streamStream($session->id);

      // Send the user message after the stream opens
      $client->beta->sessions->events->send(
          $session->id,
          events: [
              [
                  'type' => 'user.message',
                  'content' => [
                      ['type' => 'text', 'text' => 'Create a Python script that generates the first 20 Fibonacci numbers and saves them to fibonacci.txt'],
                  ],
              ],
          ],
      );

      // Process streaming events
      foreach ($stream as $event) {
          match (true) {
              $event instanceof \Anthropic\Beta\Sessions\Events\ManagedAgentsAgentMessageEvent => array_walk(
                  $event->content,
                  static fn ($block) => $block instanceof \Anthropic\Beta\Sessions\Events\ManagedAgentsTextBlock ? print($block->text) : null,
              ),
              $event instanceof \Anthropic\Beta\Sessions\Events\ManagedAgentsAgentToolUseEvent => print("\n[Using tool: {$event->name}]\n"),
              $event instanceof \Anthropic\Beta\Sessions\Events\ManagedAgentsSessionStatusIdleEvent => print("\n\nAgent finished.\n"),
              default => null,
          };
          if ($event->type === 'session.status_idle') {
              break;
          }
      }
      ```

      ```ruby Ruby
      stream = client.beta.sessions.events.stream_events(session.id)

      # Send the user message after the stream opens
      client.beta.sessions.events.send_(
        session.id,
        events: [{
          type: "user.message",
          content: [{type: "text", text: "Create a Python script that generates the first 20 Fibonacci numbers and saves them to fibonacci.txt"}]
        }]
      )

      # Process streaming events
      stream.each do |event|
        case event
        when Anthropic::Beta::Sessions::BetaManagedAgentsAgentMessageEvent
          event.content.each { print it.text if it.is_a?(Anthropic::Beta::Sessions::BetaManagedAgentsTextBlock) }
        when Anthropic::Beta::Sessions::BetaManagedAgentsAgentToolUseEvent
          puts "\n[Using tool: #{event.name}]"
        when Anthropic::Beta::Sessions::BetaManagedAgentsSessionStatusIdleEvent
          puts "\n\nAgent finished."
          break
        else
          # ignore other event types
        end
      end
      ```

      ```rust Rust
      let events = client.beta().sessions().events();
      let mut stream = events.stream(&session.id).await?;

      // Send the user message after the stream opens
      let task = "Create a Python script that generates the first 20 Fibonacci numbers \
                  and saves them to fibonacci.txt";
      let params = EventSendParams::builder()
          .session_id(&session.id)
          .events([BetaManagedAgentsEventParams::user_message(task)])
          .build();
      events.send(params).await?;

      // Process streaming events
      while let Some(event) = stream.try_next().await? {
          match event {
              Event::AgentMessage(event) => {
                  for block in event.content {
                      if let Block::Text(block) = block {
                          print!("{}", block.text);
                      }
                  }
              }
              Event::AgentToolUse(event) => println!("\n[Using tool: {}]", event.name),
              Event::SessionStatusIdle(_) => {
                  println!("\n\nAgent finished.");
                  break;
              }
              _ => {}
          }
      }
      ```
    </CodeGroup>

    The agent writes a Python script, runs it in the sandbox, and verifies the output file was created. Your output looks similar to this:

    ```text wrap
    I'll create a Python script that generates the first 20 Fibonacci numbers and saves them to a file.
    [Using tool: write]
    [Using tool: bash]
    The script ran successfully. Let me verify the output file.
    [Using tool: bash]
    fibonacci.txt contains the first 20 Fibonacci numbers (0 through 4181).

    Agent finished.
    ```
  </Step>
</Steps>

## What’s happening

When you send a user event, Claude Managed Agents:

1. **Provisions a sandbox:** Your environment configuration determines how it’s built.
2. **Runs the agent loop:** Claude determines which tools to use based on your message.
3. **Runs tools:** File writes, bash commands, and other tool calls run inside the sandbox.
4. **Streams events:** You receive real-time updates as the agent works.
5. **Goes idle:** The agent emits a `session.status_idle` event when it has nothing more to do.

## Build a complete app

Each of these quickstarts pairs Claude Managed Agents with a popular chat framework to make a complete, runnable application. In each one, the framework renders the chat surface while a managed session runs the agent loop server-side: the session holds the transcript, runs tools in a sandbox, and streams events that the front end renders.

<CardGroup cols={3}>
  <Card title="Chat SDK" icon="github-logo" href="https://github.com/anthropics/claude-quickstarts/tree/main/managed-agents/chat-sdk">
    A research analyst in a browser chat built with Vercel’s Chat SDK. Each conversation is one persistent session that streams its reply while a live feed shows the tool calls. Swapping the Chat SDK adapter moves the same handler to Slack, Teams, Discord, or WhatsApp.
  </Card>

  <Card title="assistant-ui" icon="github-logo" href="https://github.com/anthropics/claude-quickstarts/tree/main/managed-agents/assistant-ui">
    A spreadsheet analyst in a chat built from assistant-ui primitives. Sessions are the thread list, one reducer turns the session event log into messages and tool cards, and each bash command renders an inline Allow/Deny gate before it runs.
  </Card>

  <Card title="CopilotKit (AG-UI)" icon="github-logo" href="https://github.com/anthropics/claude-quickstarts/tree/main/managed-agents/copilot-kit-ag-ui">
    A personal finance assistant in a CopilotKit chat. The AG-UI adapter for Claude Managed Agents maps each chat thread to a managed session and streams replies token by token, and custom tools render interactive charts inline in the conversation.
  </Card>
</CardGroup>

## Next steps

<CardGroup cols={2}>
  <Card title="Define your agent" icon="brain" href="https://platform.claude.com/docs/en/managed-agents/agent-setup">
    Create reusable, versioned agent configurations
  </Card>

  <Card title="Configure environments" icon="settings" href="https://platform.claude.com/docs/en/managed-agents/environments">
    Customize networking and sandbox settings
  </Card>

  <Card title="Agent tools" icon="tool" href="https://platform.claude.com/docs/en/managed-agents/tools">
    Enable specific tools for your agent
  </Card>

  <Card title="Session event stream" icon="lightning" href="https://platform.claude.com/docs/en/managed-agents/events-and-streaming">
    Handle events and steer the agent while it runs
  </Card>

  <Card title="Scheduled deployments" icon="arrows-clockwise" href="https://platform.claude.com/docs/en/managed-agents/scheduled-deployments">
    Run your agent on a recurring cron schedule
  </Card>

  <Card title="Knowledge wiki quickstart" icon="github-logo" href="https://github.com/anthropics/claude-quickstarts/tree/main/managed-agents/knowledge-wiki">
    Distill a document corpus once into a knowledge wiki, then answer repeated questions from it at a fraction of the cost
  </Card>
</CardGroup>