---
title: Build in Console
url: https://platform.claude.com/docs/en/managed-agents/onboarding
description: Create, test, and iterate on agents visually in the Claude Console, then run them from your code with the API.
featureMetadata:
  topic:
    title: Managed Agents
    url: https://platform.claude.com/docs/en/managed-agents/overview
  status: beta
  betaHeader: managed-agents-2026-04-01
  zdr:
    eligibility: not-eligible
    note: Not eligible for ZDR, except for self-hosted Managed Agents under Legacy ZDR. Sessions are stateful resources; transcripts persist until you delete them.
  supportedModels:
    - claude-fable-5-2
    - claude-mythos-5-2
    - claude-fable-5-1
    - claude-mythos-5-1
    - claude-fable-5
    - claude-mythos-5
    - claude-mythos-preview
    - claude-opus-5-6
    - claude-opus-5-5
    - claude-opus-5
    - claude-sonnet-5-6
    - claude-sonnet-5-5
    - claude-sonnet-5
    - claude-haiku-5-5
    - claude-haiku-4-5-20251001
    - claude-opus-4-8
    - claude-opus-4-7
    - claude-opus-4-6
    - claude-sonnet-4-6
    - claude-opus-4-5-20251101
  supportedPlatforms:
    Claude API: beta
    Claude Platform on AWS: beta
---

The [Claude Console](https://platform.claude.com/workspaces/default/agents/create/) provides a visual interface for creating and configuring agents. It lets you iterate on configuration interactively before writing code.

## How to build an agent

The [visual interface](https://platform.claude.com/workspaces/default/agents/create/) in the Claude Console walks you through each field of an agent definition:

* **Model and system prompt:** Pick a model and write the system prompt in a full-width editor.
* **MCP servers:** Add remote MCP servers by URL and authenticate your agent to take action on your behalf.
* **Tools:** Extend your agent’s capabilities using a pre-built agent toolset and MCP tools.
* **Skills:** Attach Anthropic or custom skills from your organization’s library.

As you configure, Console shows the equivalent API request so you can copy it into your code once you’re satisfied.

## Testing an agent

Console includes an inline session runner. After configuring your agent, you can start a test session directly, send messages, and watch the event stream without leaving the page. This is the fastest way to check that your system prompt and tool selection produce the behavior you expect.

## From Console to your code base

Once your agent works as expected:

1. Copy the agent ID and [environment ID](https://platform.claude.com/docs/en/managed-agents/environments) from Console.
2. Reference them in your code when [creating sessions](https://platform.claude.com/docs/en/managed-agents/sessions):

<CodeGroup>
  ```bash cURL
  curl -fsSL https://api.anthropic.com/v1/sessions \
    -H "x-api-key: $ANTHROPIC_API_KEY" \
    -H "anthropic-version: 2026-10-21" \
    -H "anthropic-beta: managed-agents-2026-04-01" \
    -H "content-type: application/json" \
    -d '{
      "agent": "agent_01J8XkN5uT3vHpLqRfWdY2",
      "environment_id": "env_01K2mPsT7hNwR4jXuLvCqD8",
      "title": "My first session"
    }'
  ```

  ```bash CLI
  ant beta:sessions create \
    --agent agent_01J8XkN5uT3vHpLqRfWdY2 \
    --environment-id env_01K2mPsT7hNwR4jXuLvCqD8 \
    --title "My first session"
  ```

  ```python Python
  session = client.beta.sessions.create(
      agent="agent_01J8XkN5uT3vHpLqRfWdY2",
      environment_id="env_01K2mPsT7hNwR4jXuLvCqD8",
      title="My first session",
  )
  ```

  ```typescript TypeScript
  const session = await client.beta.sessions.create({
    agent: "agent_01J8XkN5uT3vHpLqRfWdY2",
    environment_id: "env_01K2mPsT7hNwR4jXuLvCqD8",
    title: "My first session"
  });
  ```

  ```csharp C#
  var session = await client.Beta.Sessions.Create(new()
  {
      Agent = "agent_01J8XkN5uT3vHpLqRfWdY2",
      EnvironmentID = "env_01K2mPsT7hNwR4jXuLvCqD8",
      Title = "My first session",
  });
  ```

  ```go Go
  session, err := client.Beta.Sessions.New(ctx, anthropic.BetaSessionNewParams{
  	Agent: anthropic.BetaSessionNewParamsAgentUnion{
  		OfString: anthropic.String("agent_01J8XkN5uT3vHpLqRfWdY2"),
  	},
  	EnvironmentID: "env_01K2mPsT7hNwR4jXuLvCqD8",
  	Title:         anthropic.String("My first session"),
  })
  if err != nil {
  	panic(err)
  }
  ```

  ```java Java
  var session = client.beta().sessions().create(
      SessionCreateParams.builder()
          .agent("agent_01J8XkN5uT3vHpLqRfWdY2")
          .environmentId("env_01K2mPsT7hNwR4jXuLvCqD8")
          .title("My first session")
          .build()
  );
  ```

  ```php PHP
  $session = $client->beta->sessions->create(
      agent: 'agent_01J8XkN5uT3vHpLqRfWdY2',
      environmentID: 'env_01K2mPsT7hNwR4jXuLvCqD8',
      title: 'My first session',
  );
  ```

  ```ruby Ruby
  session = client.beta.sessions.create(
    agent: "agent_01J8XkN5uT3vHpLqRfWdY2",
    environment_id: "env_01K2mPsT7hNwR4jXuLvCqD8",
    title: "My first session"
  )
  ```

  ```rust Rust
  let params = SessionCreateParams::builder()
      .agent("agent_01J8XkN5uT3vHpLqRfWdY2")
      .environment_id("env_01K2mPsT7hNwR4jXuLvCqD8")
      .title("My first session")
      .build();
  let session = client.beta().sessions().create(params).await?;
  ```
</CodeGroup>

## Availability

Console agent builder is in beta on every model.

### API support

#### Claude API, [Claude Platform on AWS](https://platform.claude.com/docs/en/build-with-claude/claude-platform-on-aws)

| API | Status | Models |
| ----- | ----- | ----- |
| [Managed Agents](https://platform.claude.com/docs/en/managed-agents/overview) | Beta | [All models](https://platform.claude.com/docs/en/models/overview) |

### Required beta headers

[Beta headers overview](https://platform.claude.com/docs/en/api/beta-headers)

Beta headers allow you to access experimental features and new model capabilities before they become part of the standard API.

* `managed-agents-2026-04-01`

### Data handling

[Data handling overview](https://platform.claude.com/docs/en/manage-claude/api-and-data-retention#feature-eligibility)

| Item | Zero data retention | HIPAA |
| ----- | ----- | ----- |
| Status | Not eligible | Not eligible |
| Details | Not eligible for ZDR, except for self-hosted Managed Agents under Legacy ZDR. Sessions are stateful resources; transcripts persist until you delete them. [Learn more](https://platform.claude.com/docs/en/managed-agents/self-hosted-data-and-access#how-long-data-is-kept) | Not eligible for HIPAA. Applies to all Managed Agents sub-features. |

Applicable endpoints:

* `/v1/agents`
* `/v1/sessions`
* `/v1/environments`