---
title: Define your agent
url: https://platform.claude.com/docs/en/managed-agents/agent-setup
description: Create a reusable, versioned agent configuration.
featureMetadata:
  topic:
    title: Managed Agents
    url: https://platform.claude.com/docs/en/managed-agents/overview
  status: beta
  betaHeader: managed-agents-2026-04-01
  zdr:
    eligibility: not-eligible
    note: Not eligible for ZDR, except for self-hosted Managed Agents under Legacy ZDR. Sessions are stateful resources; transcripts persist until you delete them.
  supportedModels:
    - claude-fable-5-2
    - claude-mythos-5-2
    - claude-fable-5-1
    - claude-mythos-5-1
    - claude-fable-5
    - claude-mythos-5
    - claude-mythos-preview
    - claude-opus-5-6
    - claude-opus-5-5
    - claude-opus-5
    - claude-sonnet-5-6
    - claude-sonnet-5-5
    - claude-sonnet-5
    - claude-haiku-5-5
    - claude-haiku-4-5-20251001
    - claude-opus-4-8
    - claude-opus-4-7
    - claude-opus-4-6
    - claude-sonnet-4-6
    - claude-opus-4-5-20251101
  supportedPlatforms:
    Claude API: beta
    Amazon Bedrock: beta
    Claude Platform on AWS: beta
    Claude Models on Google Cloud (Anthropic managed): beta
---

An agent is a reusable, versioned configuration that defines persona and capabilities. It bundles the model, system prompt, tools, MCP servers, and skills that shape how Claude behaves during a session.

Create the agent once as a reusable resource and reference it by ID each time you [start a session](https://platform.claude.com/docs/en/managed-agents/sessions). Agents are versioned and easier to manage across many sessions.

On Amazon Bedrock, some of what this page describes works differently: see [Claude Managed Agents for Amazon Bedrock](https://platform.claude.com/docs/en/managed-agents/amazon-bedrock).

## Agent configuration fields

| Field | Description |
| ----- | ----- |
| `name` (csharp, go: `Name`) | Required. A human-readable name for the agent. |
| `model` (csharp, go: `Model`) | Required. The Claude model that powers the agent (see [Models overview](https://platform.claude.com/docs/en/models/overview)). Accepts a model ID string (for example, `"claude-opus-5-6"`) or an object (for example, `{"id": "claude-opus-5-6", "speed": "standard", "effort": "high", "inference_geo": "global"}`). |
| `system` (csharp, go: `System`; ruby: `system_`) | A [system prompt](https://platform.claude.com/docs/en/build-with-claude/prompt-engineering/claude-prompting-best-practices#give-claude-a-role) that defines the agent’s behavior and persona. The system prompt is distinct from [user messages](https://platform.claude.com/docs/en/managed-agents/reference#event-types), which should describe the work to be done. |
| `tools` (csharp, go: `Tools`) | The tools available to the agent. Combines [pre-built agent tools](https://platform.claude.com/docs/en/managed-agents/tools), [MCP tools](https://platform.claude.com/docs/en/managed-agents/mcp-connector), and [custom tools](https://platform.claude.com/docs/en/managed-agents/tools#custom-tools). |
| `mcp_servers` (java, php: `mcpServers`; csharp: `McpServers`; go: `MCPServers`) | [MCP servers](https://platform.claude.com/docs/en/managed-agents/mcp-connector) that provide standardized third-party capabilities. |
| `skills` (csharp, go: `Skills`) | [Skills](https://platform.claude.com/docs/en/managed-agents/skills) that supply domain-specific context with progressive disclosure. |
| `multiagent` (csharp, go: `Multiagent`) | Lets the agent hand work to other agents, as subagents or in [dynamic workflows](https://platform.claude.com/docs/en/managed-agents/multiagent-orchestration#dynamic-workflows), and optionally consult an [advisor](https://platform.claude.com/docs/en/managed-agents/multiagent-orchestration#give-the-session-an-advisor) model. With the `multiagent_20261001` type, dynamic workflows are on unless you disable them. See [Multiagent orchestration](https://platform.claude.com/docs/en/managed-agents/multiagent-orchestration). |
| `description` (csharp, go: `Description`) | A description of what the agent does. |
| `metadata` (csharp, go: `Metadata`) | Arbitrary key-value pairs for your own tracking. |

You can also override `model` (csharp, go: `Model`), `system` (csharp, go: `System`; ruby: `system_`), `tools` (csharp, go: `Tools`), `mcp_servers` (java, php: `mcpServers`; csharp: `McpServers`; go: `MCPServers`), and `skills` (csharp, go: `Skills`) for a single session without changing the agent. A `model` (csharp, go: `Model`) override replaces the agent’s `model` (csharp, go: `Model`) object in full, so the agent’s own `effort` (csharp, go: `Effort`) isn’t carried over. To run the session at a specific effort level, set `effort` (csharp, go: `Effort`) inside the override’s `model` (csharp, go: `Model`) object. See [Override agent configuration for a session](https://platform.claude.com/docs/en/managed-agents/sessions#override-agent-configuration-for-a-session).

## Create an agent

The following example defines a coding agent that uses the newest Claude Opus model with access to the pre-built agent toolset. The toolset lets the agent write code, read files, search the web, and more. See [Tools](https://platform.claude.com/docs/en/managed-agents/tools) for the full list of supported tools.

The examples use curl, the `ant` CLI, or the SDK. If you haven’t set one up, [Get started with Claude Managed Agents](https://platform.claude.com/docs/en/managed-agents/quickstart#before-you-begin) covers installation and client setup.

<CodeGroup defaultLanguage="CLI">
  ```bash cURL
  curl -fsSL https://api.anthropic.com/v1/agents \
    -H "x-api-key: $ANTHROPIC_API_KEY" \
    -H "anthropic-version: 2026-10-21" \
    -H "anthropic-beta: managed-agents-2026-04-01" \
    -H "content-type: application/json" \
    -d '{
      "name": "Coding Assistant",
      "model": "claude-opus-5-6",
      "system": "You are a helpful coding agent.",
      "tools": [{"type": "agent_toolset_20260401"}]
    }'
  ```

  <CodeGroupItem>
    ```bash CLI
    ant apply coding-assistant.md
    ```

    <File filename="coding-assistant.md">
      ```markdown
      ---
      name: Coding Assistant
      model: claude-opus-5-6
      tools:
        - type: agent_toolset_20260401
      ---

      You are a helpful coding agent.
      ```
    </File>

    [`ant apply`](https://platform.claude.com/docs/en/cli-sdks-libraries/cli/apply) creates the agent from `coding-assistant.md`, prints its ID, and records it in `claude-lock.json`. Commit `claude-lock.json` so the next `ant apply` updates this agent instead of creating a second one.
  </CodeGroupItem>

  ```python Python
  agent = client.beta.agents.create(
      name="Coding Assistant",
      model="claude-opus-5-6",
      system="You are a helpful coding agent.",
      tools=[
          {"type": "agent_toolset_20260401"},
      ],
  )
  ```

  ```typescript TypeScript
  const agent = await client.beta.agents.create({
    name: "Coding Assistant",
    model: "claude-opus-5-6",
    system: "You are a helpful coding agent.",
    tools: [{ type: "agent_toolset_20260401" }]
  });
  ```

  ```csharp C#
  var agent = await client.Beta.Agents.Create(new()
  {
      Name = "Coding Assistant",
      Model = BetaManagedAgentsModel.ClaudeOpus5_6,
      System = "You are a helpful coding agent.",
      Tools = [new BetaManagedAgentsAgentToolset20260401Params()],
  });
  ```

  ```go Go
  agent, err := client.Beta.Agents.New(ctx, anthropic.BetaAgentNewParams{
  	Name: "Coding Assistant",
  	Model: anthropic.BetaManagedAgentsModelConfigParams{
  		ID: anthropic.BetaManagedAgentsModelClaudeOpus5_6,
  	},
  	System: anthropic.String("You are a helpful coding agent."),
  	Tools: []anthropic.BetaAgentNewParamsToolUnion{{
  		OfAgentToolset20260401: &anthropic.BetaManagedAgentsAgentToolset20260401Params{},
  	}},
  })
  if err != nil {
  	panic(err)
  }
  ```

  ```java Java
  var agent = client.beta().agents().create(
      AgentCreateParams.builder()
          .name("Coding Assistant")
          .model(BetaManagedAgentsModel.CLAUDE_OPUS_5_6)
          .system("You are a helpful coding agent.")
          .addTool(BetaManagedAgentsAgentToolset20260401Params.builder().build())
          .build()
  );
  ```

  ```php PHP
  $agent = $client->beta->agents->create(
      name: 'Coding Assistant',
      model: 'claude-opus-5-6',
      system: 'You are a helpful coding agent.',
      tools: [
          BetaManagedAgentsAgentToolset20260401Params::with(),
      ],
  );
  ```

  ```ruby Ruby
  agent = client.beta.agents.create(
    name: "Coding Assistant",
    model: Anthropic::Beta::BetaManagedAgentsModel::CLAUDE_OPUS_5_6,
    system_: "You are a helpful coding agent.",
    tools: [{type: "agent_toolset_20260401"}]
  )
  ```

  ```rust Rust
  let params = AgentCreateParams::builder()
      .name("Coding Assistant")
      .model(BetaManagedAgentsModel::ClaudeOpus5_6)
      .system("You are a helpful coding agent.")
      .add_tool(BetaManagedAgentsAgentToolParams::agent_toolset_20260401())
      .build();
  let agent = client.beta().agents().create(params).await?;
  ```

  ```hcl Terraform
  resource "anthropic_beta_agent" "coding_assistant" {
    name   = "Coding Assistant"
    model  = { id = "claude-opus-5-6" }
    system = "You are a helpful coding agent."
    tools = [
      { agent_toolset_20260401 = {} },
    ]
  }
  ```
</CodeGroup>

The response echoes your configuration and fills in defaults for the `model` fields you omit, such as `effort`. It also adds the agent’s `id`, `type`, `version`, and timestamps. The `version` starts at 1 and increments each time an update changes the agent.

```json
{
  "id": "agent_01HqR2k7vXbZ9mNpL3wYcT8f",
  "type": "agent",
  "name": "Coding Assistant",
  "model": {
    "id": "claude-opus-5-6",
    "effort": { "type": "medium" },
    "speed": "standard"
  },
  "system": "You are a helpful coding agent.",
  "description": null,
  "tools": [
    {
      "type": "agent_toolset_20260401",
      "default_config": {
        "permission_policy": { "type": "always_allow" }
      }
    }
  ],
  "skills": [],
  "mcp_servers": [],
  "multiagent": null,
  "metadata": {},
  "version": 1,
  "created_at": "2026-04-03T18:24:10.412Z",
  "updated_at": "2026-04-03T18:24:10.412Z",
  "archived_at": null
}
```

The `default_config` on the toolset shows its default [permission policy](https://platform.claude.com/docs/en/managed-agents/permission-policies), `always_allow`, which applies unless you configure one.

### Set effort and speed

To set the [effort level](https://platform.claude.com/docs/en/build-with-claude/effort#effort-levels), pass `model` (csharp, go: `Model`) as an object, such as `{"id": "claude-opus-5-6", "effort": "high"}`. The `effort` (csharp, go: `Effort`) field accepts a level string (`low`, `medium`, `high`, `xhigh`, or `max`) or an object such as `{"type": "high"}`.

To use [fast mode](https://platform.claude.com/docs/en/build-with-claude/fast-mode), choose a [model that supports it](https://platform.claude.com/docs/en/build-with-claude/fast-mode#feature-availability) on Claude Managed Agents. Then, set `speed` (csharp, go: `Speed`) in the model object, as in `{"id": "claude-opus-5-5", "speed": "fast"}`. Fast mode has [premium pricing](https://platform.claude.com/docs/en/about-claude/pricing#fast-mode-pricing).

### Pin the inference geo

Like `speed` (csharp, go: `Speed`) and `effort` (csharp, go: `Effort`), `inference_geo` (java, php: `inferenceGeo`; csharp, go: `InferenceGeo`) is set through the object form of `model` (csharp, go: `Model`): pass `model` (csharp, go: `Model`) as an object and set `inference_geo` (java, php: `inferenceGeo`; csharp, go: `InferenceGeo`) alongside `id` (csharp, go: `ID`). The field accepts `"us"` or `"global"`. When it’s unset, each model request follows the workspace’s default inference geo at the time it’s served. See [Data residency](https://platform.claude.com/docs/en/manage-claude/data-residency) for the workspace-level geo controls and pricing.

The following example pins an agent to US inference. The response carries the `inference_geo` (java, php: `inferenceGeo`; csharp, go: `InferenceGeo`) value in the agent’s `model` (csharp, go: `Model`) object:

<CodeGroup defaultLanguage="CLI">
  ```bash cURL
  curl -fsSL https://api.anthropic.com/v1/agents \
    -H "x-api-key: $ANTHROPIC_API_KEY" \
    -H "anthropic-version: 2026-10-21" \
    -H "anthropic-beta: managed-agents-2026-04-01" \
    -H "content-type: application/json" \
    -d '{
      "name": "Geo-pinned assistant",
      "model": {"id": "claude-opus-5-6", "inference_geo": "us"},
      "system": "You are a helpful assistant."
    }'
  ```

  <CodeGroupItem>
    ```bash CLI
    ant apply geo-pinned-assistant.md
    ```

    <File filename="geo-pinned-assistant.md">
      ```markdown
      ---
      name: Geo-pinned assistant
      model:
        id: claude-opus-5-6
        inference_geo: us
      ---

      You are a helpful assistant.
      ```
    </File>
  </CodeGroupItem>

  ```python Python
  agent = client.beta.agents.create(
      name="Geo-pinned assistant",
      model={
          "id": "claude-opus-5-6",
          "inference_geo": "us",
      },
      system="You are a helpful assistant.",
  )

  print(f"Inference geo: {agent.model.inference_geo}")
  ```

  ```typescript TypeScript
  const agent = await client.beta.agents.create({
    name: "Geo-pinned assistant",
    model: { id: "claude-opus-5-6", inference_geo: "us" },
    system: "You are a helpful assistant."
  });

  console.log(`Inference geo: ${agent.model.inference_geo}`);
  ```

  ```csharp C#
  var agent = await client.Beta.Agents.Create(new()
  {
      Name = "Geo-pinned assistant",
      Model = new BetaManagedAgentsModelConfigParams
      {
          ID = BetaManagedAgentsModel.ClaudeOpus5_6,
          InferenceGeo = "us",
      },
      System = "You are a helpful assistant.",
  });

  Console.WriteLine($"Inference geo: {agent.Model.InferenceGeo}");
  ```

  ```go Go
  agent, err := client.Beta.Agents.New(ctx, anthropic.BetaAgentNewParams{
  	Name: "Geo-pinned assistant",
  	Model: anthropic.BetaManagedAgentsModelConfigParams{
  		ID:           anthropic.BetaManagedAgentsModelClaudeOpus5_6,
  		InferenceGeo: anthropic.String("us"),
  	},
  	System: anthropic.String("You are a helpful assistant."),
  })
  if err != nil {
  	panic(err)
  }

  fmt.Printf("Inference geo: %s\n", agent.Model.InferenceGeo)
  ```

  ```java Java
  var agent = client.beta().agents().create(
      AgentCreateParams.builder()
          .name("Geo-pinned assistant")
          .model(
              BetaManagedAgentsModelConfigParams.builder()
                  .id(BetaManagedAgentsModel.CLAUDE_OPUS_5_6)
                  .inferenceGeo("us")
                  .build()
          )
          .system("You are a helpful assistant.")
          .build()
  );

  IO.println("Inference geo: " + agent.model().inferenceGeo().orElseThrow());
  ```

  ```php PHP
  $agent = $client->beta->agents->create(
      name: 'Geo-pinned assistant',
      model: BetaManagedAgentsModelConfigParams::with(
          id: 'claude-opus-5-6',
          inferenceGeo: 'us',
      ),
      system: 'You are a helpful assistant.',
  );

  echo "Inference geo: {$agent->model->inferenceGeo}\n";
  ```

  ```ruby Ruby
  agent = client.beta.agents.create(
    name: "Geo-pinned assistant",
    model: {id: "claude-opus-5-6", inference_geo: "us"},
    system_: "You are a helpful assistant."
  )

  puts "Inference geo: #{agent.model.inference_geo}"
  ```

  ```rust Rust
  let model = BetaManagedAgentsModelConfigParams::new(BetaManagedAgentsModel::ClaudeOpus5_6)
      .inference_geo("us");
  let params = AgentCreateParams::builder()
      .name("Geo-pinned assistant")
      .model(model)
      .system("You are a helpful assistant.")
      .build();
  let agent = client.beta().agents().create(params).await?;

  if let Some(geo) = &agent.model.inference_geo {
      println!("Inference geo: {geo}");
  }
  ```

  ```hcl Terraform
  resource "anthropic_beta_agent" "geo_pinned_assistant" {
    name = "Geo-pinned assistant"
    model = {
      id            = "claude-opus-5-6"
      inference_geo = "us"
    }
    system = "You are a helpful assistant."
  }

  output "inference_geo" {
    value = anthropic_beta_agent.geo_pinned_assistant.model.inference_geo
  }
  ```
</CodeGroup>

To change or clear the pin later, update the agent’s `model` (csharp, go: `Model`) object. Supplying `model` (csharp, go: `Model`) without `inference_geo` (java, php: `inferenceGeo`; csharp, go: `InferenceGeo`) clears the pin, as described under [Update semantics](https://platform.claude.com/docs/en/managed-agents/agent-setup#update-semantics).

Setting `inference_geo` (java, php: `inferenceGeo`; csharp, go: `InferenceGeo`) on a model that doesn’t support it returns a 400 error. See [Model availability](https://platform.claude.com/docs/en/manage-claude/data-residency#model-availability) for the models that do.

In a `multiagent` (csharp, go: `Multiagent`) configuration, `subagents` (csharp, go: `Subagents`) and `workflows` (csharp, go: `Workflows`) each have a `predefined_agents` (java, php: `predefinedAgents`; csharp, go: `PredefinedAgents`) list. The agent and every agent in those lists must all pin the same geo, or all have no pin. See [Multiagent orchestration](https://platform.claude.com/docs/en/managed-agents/multiagent-orchestration).

The API checks an `inference_geo` (java, php: `inferenceGeo`; csharp, go: `InferenceGeo`) pin against the workspace’s [`allowed_inference_geos`](https://platform.claude.com/docs/en/manage-claude/data-residency#workspace-level-restrictions) list. The check runs when you set the pin, when you create a session from the agent, and on every turn of that session. If the list changes and no longer allows the pin, you can’t create new sessions from the agent. Running sessions also refuse further turns. This applies even to a pin that was allowed when you set it, because workspaces rely on these checks for compliance and data residency.

## Update an agent

Updating an agent generates a new version when the configuration changes. The `version` (csharp, go: `Version`) field is optional. Supply the version that you last read, and the update applies only if the agent is still at that version. Otherwise, the request returns a 409 error. Omit `version` (csharp, go: `Version`) to apply the update whatever the agent’s current version. In that case, if two updates set the same field or `metadata` (csharp, go: `Metadata`) key, the last write wins. The API rejects updates to archived agents.

To move an agent off a retiring model, see [When a model is retired](https://platform.claude.com/docs/en/managed-agents/migration#when-a-model-is-retired).

<CodeGroup defaultLanguage="CLI">
  ```bash cURL
  curl -fsSL "https://api.anthropic.com/v1/agents/$AGENT_ID" \
    -H "x-api-key: $ANTHROPIC_API_KEY" \
    -H "anthropic-version: 2026-10-21" \
    -H "anthropic-beta: managed-agents-2026-04-01" \
    -H "content-type: application/json" \
    -d '{
      "version": '"$AGENT_VERSION"',
      "system": "You are a helpful coding agent. Always write tests."
    }'
  ```

  <CodeGroupItem>
    ```bash CLI
    ant apply coding-assistant.md
    ```

    <File filename="coding-assistant.md">
      ```markdown
      ---
      name: Coding Assistant
      model: claude-opus-5-6
      tools:
        - type: agent_toolset_20260401
      ---

      You are a helpful coding agent. Always write tests.
      ```
    </File>

    Edit the agent’s file and run `ant apply` again. The command supplies `version` for you.
  </CodeGroupItem>

  ```python Python
  updated_agent = client.beta.agents.update(
      agent.id,
      version=agent.version,
      system="You are a helpful coding agent. Always write tests.",
  )

  print(f"New version: {updated_agent.version}")
  ```

  ```typescript TypeScript
  const updatedAgent = await client.beta.agents.update(agent.id, {
    version: agent.version,
    system: "You are a helpful coding agent. Always write tests."
  });

  console.log(`New version: ${updatedAgent.version}`);
  ```

  ```csharp C#
  var updatedAgent = await client.Beta.Agents.Update(agent.ID, new()
  {
      Version = agent.Version,
      System = "You are a helpful coding agent. Always write tests.",
  });

  Console.WriteLine($"New version: {updatedAgent.Version}");
  ```

  ```go Go
  updatedAgent, err := client.Beta.Agents.Update(ctx, agent.ID, anthropic.BetaAgentUpdateParams{
  	Version: anthropic.Int(agent.Version),
  	System:  anthropic.String("You are a helpful coding agent. Always write tests."),
  })
  if err != nil {
  	panic(err)
  }

  fmt.Printf("New version: %d\n", updatedAgent.Version)
  ```

  ```java Java
  var updatedAgent = client.beta().agents().update(
      agent.id(),
      AgentUpdateParams.builder()
          .version(agent.version())
          .system("You are a helpful coding agent. Always write tests.")
          .build()
  );

  IO.println("New version: " + updatedAgent.version());
  ```

  ```php PHP
  $updatedAgent = $client->beta->agents->update(
      $agent->id,
      version: $agent->version,
      system: 'You are a helpful coding agent. Always write tests.',
  );

  echo "New version: {$updatedAgent->version}\n";
  ```

  ```ruby Ruby
  updated_agent = client.beta.agents.update(
    agent.id,
    version: agent.version,
    system_: "You are a helpful coding agent. Always write tests."
  )

  puts "New version: #{updated_agent.version}"
  ```

  ```rust Rust
  let params = AgentUpdateParams::new(&agent.id)
      .version(agent.version)
      .system("You are a helpful coding agent. Always write tests.");
  let updated_agent = client.beta().agents().update(params).await?;

  println!("New version: {}", updated_agent.version);
  ```

  ```hcl Terraform
  resource "anthropic_beta_agent" "coding_assistant" {
    name   = "Coding Assistant"
    model  = { id = "claude-opus-5-6" }
    system = "You are a helpful coding agent. Always write tests."
    tools = [
      { agent_toolset_20260401 = {} },
    ]
  }
  ```
</CodeGroup>

The preceding example supplies `version` (csharp, go: `Version`), so the update only applies if the agent is still at that version. To apply an update unconditionally, omit `version` (csharp, go: `Version`) from the request:

<CodeGroup>
  ```bash cURL
  curl -fsSL "https://api.anthropic.com/v1/agents/$AGENT_ID" \
    -H "x-api-key: $ANTHROPIC_API_KEY" \
    -H "anthropic-version: 2026-10-21" \
    -H "anthropic-beta: managed-agents-2026-04-01" \
    -H "content-type: application/json" \
    -d '{
      "description": "Writes and reviews code."
    }'
  ```

  ```bash CLI
  ant beta:agents update \
    --agent-id "$AGENT_ID" \
    --description "Writes and reviews code."
  ```

  ```python Python
  unconditional_agent = client.beta.agents.update(
      agent.id,
      description="Writes and reviews code.",
  )

  print(f"New version: {unconditional_agent.version}")
  ```

  ```typescript TypeScript
  const unconditionalAgent = await client.beta.agents.update(agent.id, {
    description: "Writes and reviews code."
  });

  console.log(`New version: ${unconditionalAgent.version}`);
  ```

  ```csharp C#
  var unconditionalAgent = await client.Beta.Agents.Update(agent.ID, new()
  {
      Description = "Writes and reviews code.",
  });

  Console.WriteLine($"New version: {unconditionalAgent.Version}");
  ```

  ```go Go
  unconditionalAgent, err := client.Beta.Agents.Update(ctx, agent.ID, anthropic.BetaAgentUpdateParams{
  	Description: anthropic.String("Writes and reviews code."),
  })
  if err != nil {
  	panic(err)
  }

  fmt.Printf("New version: %d\n", unconditionalAgent.Version)
  ```

  ```java Java
  var unconditionalAgent = client.beta().agents().update(
      agent.id(),
      AgentUpdateParams.builder()
          .description("Writes and reviews code.")
          .build()
  );

  IO.println("New version: " + unconditionalAgent.version());
  ```

  ```php PHP
  $unconditionalAgent = $client->beta->agents->update(
      $agent->id,
      description: 'Writes and reviews code.',
  );

  echo "New version: {$unconditionalAgent->version}\n";
  ```

  ```ruby Ruby
  unconditional_agent = client.beta.agents.update(
    agent.id,
    description: "Writes and reviews code."
  )

  puts "New version: #{unconditional_agent.version}"
  ```

  ```rust Rust
  let params = AgentUpdateParams::new(&agent.id).description("Writes and reviews code.");
  let unconditional_agent = client.beta().agents().update(params).await?;

  println!("New version: {}", unconditional_agent.version);
  ```
</CodeGroup>

### Update semantics

* **`version` (csharp, go: `Version`)** is optional and must be at least 1 when supplied. When supplied, it must match the agent’s current version. If it doesn’t, the request returns a 409, even when the fields you send already match the stored values. Reread the agent and retry. When omitted, the update applies unconditionally. If two concurrent updates set the same field or `metadata` (csharp, go: `Metadata`) key, the later value is kept, with no error to either caller. When too many writes reach the agent at once, a request can fail with a 429 error. Supplying `version` (csharp, go: `Version`) is the recommended default for interactive callers. Omitting it fits declarative apply loops where the loop owns the agent, such as a CI job that syncs checked-in agent definitions.

* **Omitted fields are preserved.** You only need to include the fields you want to change.

* **`model` (csharp, go: `Model`), `system` (csharp, go: `System`; ruby: `system_`), `name` (csharp, go: `Name`), and `description` (csharp, go: `Description`)** are replaced with the new value. To clear `system` (csharp, go: `System`; ruby: `system_`) or `description` (csharp, go: `Description`), pass `null` (python: `None`; ruby: `nil`; java: `Optional.empty()`; go: `param.Null[string]()`; php: `requestOptions: ['extraBodyParams' => ['system' => null, 'description' => null]]`; rust: `Nullable::Null`). Every agent needs a `model` (csharp, go: `Model`) and a `name` (csharp, go: `Name`), so those two can’t be cleared. When you supply `model` (csharp, go: `Model`), it replaces the stored object as a whole, so `model` (csharp, go: `Model`) fields that you omit aren’t kept. For example, supplying `model` (csharp, go: `Model`) without `inference_geo` (java, php: `inferenceGeo`; csharp, go: `InferenceGeo`) clears the agent’s inference geo pin. The one exception to this rule is `effort` (csharp, go: `Effort`). If the model `id` (csharp, go: `ID`) is unchanged, omitting `effort` (csharp, go: `Effort`) leaves the stored effort level unchanged. If you change the model `id` (csharp, go: `ID`), an omitted `effort` (csharp, go: `Effort`) resets to the new model’s default.

* **Array fields** (`tools` (csharp, go: `Tools`), `mcp_servers` (java, php: `mcpServers`; csharp: `McpServers`; go: `MCPServers`), `skills` (csharp, go: `Skills`)) take the new array, which fully replaces the stored one. To clear an array field entirely, pass an empty array or null. For example, to clear `tools` (csharp, go: `Tools`), pass `null` (python: `None`; ruby: `nil`; java: `Optional.empty()`; go: `param.NullSlice[[]anthropic.BetaAgentUpdateParamsToolUnion]()`; php: `requestOptions: ['extraBodyParams' => ['tools' => null]]`; rust: `Nullable::Null`). When you update an agent or session, include each custom tool’s `permission_policy` (java, php: `permissionPolicy`; csharp, go: `PermissionPolicy`), or the policy goes back to `always_allow`. If you send back tools that you read, check that the request still includes that field.

* **`multiagent` (csharp, go: `Multiagent`)** updates merge or replace, depending on the type:

  * When the stored block and the update both use the `multiagent_20261001` type, the update is merged into the stored block. A setting that you omit keeps its stored value, both at the top of the block and inside `subagents` (csharp, go: `Subagents`) or `workflows` (csharp, go: `Workflows`). A `predefined_agents` (java, php: `predefinedAgents`; csharp, go: `PredefinedAgents`) list that you send replaces the stored list. A setting that you send with a new `type`, such as `{"type": "disabled"}`, replaces the stored setting. Fields that it omits take their defaults.
  * If the stored block or the update uses the [`coordinator` type](https://platform.claude.com/docs/en/managed-agents/multiagent-orchestration#move-from-the-coordinator-type), the update replaces the stored block as a whole. Settings that it omits take their defaults.

  To clear the whole block, pass `"multiagent": null` (python: `multiagent=None`; typescript: `multiagent: null`; ruby: `multiagent: nil`; go: `Multiagent: param.NullStruct[anthropic.BetaManagedAgentsMultiagentParamsUnion]()`; java: `.multiagent(Optional.empty())`; csharp: `Multiagent = null`; php: `requestOptions: ['extraBodyParams' => ['multiagent' => null]]`; rust: `.multiagent(Nullable::Null)`). To reset one setting to its default, set it to `null` inside the block. For example, setting `workflows` (csharp, go: `Workflows`) to `null` turns dynamic workflows on, because that is its default. See [Turn on dynamic workflows](https://platform.claude.com/docs/en/managed-agents/multiagent-orchestration#turn-on-dynamic-workflows).

* **Metadata** is merged at the key level. Keys you provide are added or updated. Keys you omit are preserved. To delete a specific key, set its value to `null`.

* **No-op detection.** If the update produces no change relative to the current version, no new version is created and the existing version is returned.

* **Other agents’ `predefined_agents` (java, php: `predefinedAgents`; csharp, go: `PredefinedAgents`) lists are not updated.** Updating this agent doesn’t change any agent that lists it in the `predefined_agents` (java, php: `predefinedAgents`; csharp, go: `PredefinedAgents`) list of `subagents` (csharp, go: `Subagents`) or `workflows` (csharp, go: `Workflows`). A listing agent keeps referencing the same version of this agent. That version is set when the listing agent is created, and again whenever an update to the listing agent includes that list. A reference that omits `version` (csharp, go: `Version`) is set to the latest version at that moment, and it doesn’t follow later versions. To delegate to the new version, [update the agent that lists it](https://platform.claude.com/docs/en/managed-agents/multiagent-orchestration#list-the-subagents) so that the list references the new version.

The following update clears the description, deletes the `team` key from `metadata` (csharp, go: `Metadata`), and sets `workflows` (csharp, go: `Workflows`) to `null`, which turns dynamic workflows on:

<CodeGroup defaultLanguage="CLI">
  ```bash cURL
  curl -fsSL "https://api.anthropic.com/v1/agents/$AGENT_ID" \
    -H "x-api-key: $ANTHROPIC_API_KEY" \
    -H "anthropic-version: 2026-10-21" \
    -H "anthropic-beta: managed-agents-2026-04-01" \
    -H "content-type: application/json" \
    -d '{
      "description": null,
      "metadata": {"team": null},
      "multiagent": {"type": "multiagent_20261001", "workflows": null}
    }'
  ```

  <CodeGroupItem>
    ```bash CLI
    ant apply code-reviewer.md
    ```

    <File filename="code-reviewer.md">
      ```markdown
      ---
      name: Code Reviewer
      model: claude-opus-5-6
      tools:
        - type: agent_toolset_20260401
      metadata:
        owner: docs
      multiagent:
        type: multiagent_20261001
        workflows: null
      ---

      You are a helpful coding agent.
      ```
    </File>

    The stored agent has a `description` and a `team` key in `metadata`, but the file doesn’t, so `ant apply` sends `null` for them. `multiagent` is different: for a setting missing from inside it, `ant apply` sends nothing, so the API keeps the stored value. To reset `workflows`, the file sets it to `null`.
  </CodeGroupItem>

  ```python Python
  cleared_agent = client.beta.agents.update(
      agent.id,
      description=None,
      metadata={"team": None},
      multiagent={"type": "multiagent_20261001", "workflows": None},
  )

  print(f"Description: {cleared_agent.description}")
  ```

  ```typescript TypeScript
  const clearedAgent = await client.beta.agents.update(agent.id, {
    description: null,
    metadata: { team: null },
    multiagent: { type: "multiagent_20261001", workflows: null }
  });

  console.log(`Description: ${clearedAgent.description}`);
  ```

  ```csharp C#
  var clearedAgent = await client.Beta.Agents.Update(agent.ID, new()
  {
      Description = null,
      Metadata = new Dictionary<string, string?> { ["team"] = null },
      Multiagent = new BetaManagedAgentsMultiagent20261001Params { Workflows = null },
  });

  Console.WriteLine($"Description: {clearedAgent.Description}");
  ```

  ```go Go
  // Metadata is a map[string]string, so send the null for team as a request option.
  clearedAgent, err := client.Beta.Agents.Update(ctx, agent.ID, anthropic.BetaAgentUpdateParams{
  	Description: param.Null[string](),
  	Multiagent: anthropic.BetaManagedAgentsMultiagentParamsUnion{
  		OfMultiagent20261001: &anthropic.BetaManagedAgentsMultiagent20261001Params{
  			Workflows: param.NullStruct[anthropic.BetaManagedAgentsMultiagentWorkflowsParamsUnion](),
  		},
  	},
  }, option.WithJSONSet("metadata.team", nil))
  if err != nil {
  	panic(err)
  }

  fmt.Printf("Description: %q\n", clearedAgent.Description)
  ```

  ```java Java
  var clearedAgent = client.beta().agents().update(
      agent.id(),
      AgentUpdateParams.builder()
          .description(Optional.empty())
          .metadata(
              AgentUpdateParams.Metadata.builder()
                  .putAdditionalProperty("team", JsonValue.from(null))
                  .build()
          )
          .multiagent(
              BetaManagedAgentsMultiagent20261001Params.builder()
                  .workflows(Optional.empty())
                  .build()
          )
          .build()
  );

  IO.println("Description: " + clearedAgent.description().orElse(null));
  ```

  ```php PHP
  // update() drops null arguments, so pass the nulls in extraBodyParams.
  $clearedAgent = $client->beta->agents->update(
      $agent->id,
      requestOptions: [
          'extraBodyParams' => [
              'description' => null,
              'metadata' => ['team' => null],
              'multiagent' => ['type' => 'multiagent_20261001', 'workflows' => null],
          ],
      ],
  );

  echo 'Description: ' . json_encode($clearedAgent->description) . "\n";
  ```

  ```ruby Ruby
  cleared_agent = client.beta.agents.update(
    agent.id,
    description: nil,
    metadata: {team: nil},
    multiagent: {type: :multiagent_20261001, workflows: nil}
  )

  puts "Description: #{cleared_agent.description.inspect}"
  ```

  ```rust Rust
  let params = AgentUpdateParams::new(&agent.id)
      .description(Nullable::Null)
      .metadata([("team", None)])
      .multiagent(BetaManagedAgentsMultiagent20261001Params::new().workflows(Nullable::Null));
  let cleared_agent = client.beta().agents().update(params).await?;

  println!("Description: {:?}", cleared_agent.description);
  ```
</CodeGroup>

## Agent lifecycle

| Operation | Behavior |
| ----- | ----- |
| **Update** | Generates a new agent version when the configuration changes. |
| **List versions** | Returns the full version history so you can track changes over time. |
| **Archive** | Makes the agent read-only. New sessions cannot reference it, but existing sessions continue to run. |

### List versions

Fetch the full version history to track how an agent has changed over time. Results are paginated, and the SDK can fetch every page for you.

<CodeGroup>
  ```bash cURL
  curl -fsSL "https://api.anthropic.com/v1/agents/$AGENT_ID/versions" \
    -H "x-api-key: $ANTHROPIC_API_KEY" \
    -H "anthropic-version: 2026-10-21" \
    -H "anthropic-beta: managed-agents-2026-04-01"
  ```

  ```bash CLI
  ant beta:agents:versions list --agent-id "$AGENT_ID"
  ```

  ```python Python
  for version in client.beta.agents.versions.list(agent.id):
      print(f"Version {version.version}: {version.updated_at.isoformat()}")
  ```

  ```typescript TypeScript
  for await (const version of client.beta.agents.versions.list(agent.id)) {
    console.log(`Version ${version.version}: ${version.updated_at}`);
  }
  ```

  ```csharp C#
  var versions = await client.Beta.Agents.Versions.List(agent.ID);
  await foreach (var version in versions.Paginate())
  {
      Console.WriteLine($"Version {version.Version}: {version.UpdatedAt:O}");
  }
  ```

  ```go Go
  iter := client.Beta.Agents.Versions.ListAutoPaging(ctx, agent.ID, anthropic.BetaAgentVersionListParams{})
  for iter.Next() {
  	version := iter.Current()
  	fmt.Printf("Version %d: %s\n", version.Version, version.UpdatedAt.Format(time.RFC3339))
  }
  if err := iter.Err(); err != nil {
  	panic(err)
  }
  ```

  ```java Java
  for (var version : client.beta().agents().versions().list(agent.id()).autoPager()) {
      IO.println("Version " + version.version() + ": " + version.updatedAt());
  }
  ```

  ```php PHP
  foreach ($client->beta->agents->versions->list($agent->id)->pagingEachItem() as $version) {
      echo "Version {$version->version}: {$version->updatedAt->format(\DateTimeInterface::ATOM)}\n";
  }
  ```

  ```ruby Ruby
  client.beta.agents.versions.list(agent.id).auto_paging_each do |agent_version|
    puts "Version #{agent_version.version}: #{agent_version.updated_at.iso8601}"
  end
  ```

  ```rust Rust
  let mut versions = client
      .beta()
      .agents()
      .versions()
      .list(&agent.id)
      .auto_pager();
  while let Some(version) = versions.try_next().await? {
      println!("Version {}: {}", version.version, version.updated_at);
  }
  ```
</CodeGroup>

### Archive an agent

Archiving makes the agent read-only and cannot be undone. Existing sessions continue to run, but new sessions cannot reference the agent. The response sets `archived_at` (java, php: `archivedAt`; csharp, go: `ArchivedAt`) to the archive timestamp.

<CodeGroup>
  ```bash cURL
  curl -fsSL -X POST "https://api.anthropic.com/v1/agents/$AGENT_ID/archive" \
    -H "x-api-key: $ANTHROPIC_API_KEY" \
    -H "anthropic-version: 2026-10-21" \
    -H "anthropic-beta: managed-agents-2026-04-01"
  ```

  ```bash CLI
  ant beta:agents archive --agent-id "$AGENT_ID"
  ```

  ```python Python
  archived = client.beta.agents.archive(agent.id)

  print(f"Archived at: {archived.archived_at.isoformat()}")
  ```

  ```typescript TypeScript
  const archived = await client.beta.agents.archive(agent.id);
  console.log(`Archived at: ${archived.archived_at}`);
  ```

  ```csharp C#
  var archived = await client.Beta.Agents.Archive(agent.ID);
  Console.WriteLine($"Archived at: {archived.ArchivedAt:O}");
  ```

  ```go Go
  archived, err := client.Beta.Agents.Archive(ctx, agent.ID, anthropic.BetaAgentArchiveParams{})
  if err != nil {
  	panic(err)
  }
  fmt.Printf("Archived at: %s\n", archived.ArchivedAt.Format(time.RFC3339))
  ```

  ```java Java
  var archived = client.beta().agents().archive(agent.id());
  IO.println("Archived at: " + archived.archivedAt().orElseThrow());
  ```

  ```php PHP
  $archived = $client->beta->agents->archive($agent->id);

  echo "Archived at: {$archived->archivedAt->format(\DateTimeInterface::ATOM)}\n";
  ```

  ```ruby Ruby
  archived = client.beta.agents.archive(agent.id)
  puts "Archived at: #{archived.archived_at.iso8601}"
  ```

  ```rust Rust
  let archived = client.beta().agents().archive(&agent.id).await?;

  if let Some(archived_at) = archived.archived_at {
      println!("Archived at: {archived_at}");
  }
  ```
</CodeGroup>

## Next steps

<CardGroup cols={2}>
  <Card title="Tools" icon="tool" href="https://platform.claude.com/docs/en/managed-agents/tools">
    Configure tools available to your agent.
  </Card>

  <Card title="Skills" icon="graduation-cap" href="https://platform.claude.com/docs/en/managed-agents/skills">
    Attach reusable, filesystem-based expertise to your agent for domain-specific workflows.
  </Card>

  <Card title="Start a session" icon="play" href="https://platform.claude.com/docs/en/managed-agents/sessions">
    Create a session to start running tasks with your agent.
  </Card>

  <Card title="Reference" icon="book" href="https://platform.claude.com/docs/en/managed-agents/reference">
    Event types, self-hosted worker CLI flags, supported MCP server types, rate limits, and branding guidelines for Claude Managed Agents.
  </Card>
</CardGroup>

## Availability

Agent configurations are in beta on every model.

### API support

#### Claude API, [Amazon Bedrock](https://platform.claude.com/docs/en/build-with-claude/claude-in-amazon-bedrock), [Claude Platform on AWS](https://platform.claude.com/docs/en/build-with-claude/claude-platform-on-aws), [Claude Models on Google Cloud (Anthropic managed)](https://platform.claude.com/docs/en/build-with-claude/claude-models-on-google-cloud/anthropic-managed)

| API | Status | Models |
| ----- | ----- | ----- |
| [Managed Agents](https://platform.claude.com/docs/en/managed-agents/overview) | Beta | [All models](https://platform.claude.com/docs/en/models/overview) |

### Required beta headers

[Beta headers overview](https://platform.claude.com/docs/en/api/beta-headers)

Beta headers allow you to access experimental features and new model capabilities before they become part of the standard API.

* `managed-agents-2026-04-01`

### Data handling

[Data handling overview](https://platform.claude.com/docs/en/manage-claude/api-and-data-retention#feature-eligibility)

| Item | Zero data retention | HIPAA |
| ----- | ----- | ----- |
| Status | Not eligible | Not eligible |
| Details | Not eligible for ZDR, except for self-hosted Managed Agents under Legacy ZDR. Sessions are stateful resources; transcripts persist until you delete them. [Learn more](https://platform.claude.com/docs/en/managed-agents/self-hosted-data-and-access#how-long-data-is-kept) | Not eligible for HIPAA. Applies to all Managed Agents sub-features. |

Applicable endpoints:

* `/v1/agents`
* `/v1/sessions`
* `/v1/environments`