---
title: MCP connector
url: https://platform.claude.com/docs/en/managed-agents/mcp-connector
description: Connect MCP servers to your agents for access to external tools and data sources.
featureMetadata:
  topic:
    title: Managed Agents
    url: https://platform.claude.com/docs/en/managed-agents/overview
  status: beta
  betaHeader: managed-agents-2026-04-01
  zdr:
    eligibility: not-eligible
    note: Not eligible for ZDR, except for self-hosted Managed Agents under Legacy ZDR. Sessions are stateful resources; transcripts persist until you delete them.
  supportedModels:
    - claude-fable-5-2
    - claude-mythos-5-2
    - claude-fable-5-1
    - claude-mythos-5-1
    - claude-fable-5
    - claude-mythos-5
    - claude-mythos-preview
    - claude-opus-5-6
    - claude-opus-5-5
    - claude-opus-5
    - claude-sonnet-5-6
    - claude-sonnet-5-5
    - claude-sonnet-5
    - claude-haiku-5-5
    - claude-haiku-4-5-20251001
    - claude-opus-4-8
    - claude-opus-4-7
    - claude-opus-4-6
    - claude-sonnet-4-6
    - claude-opus-4-5-20251101
  supportedPlatforms:
    Claude API: beta
    Amazon Bedrock: beta
    Claude Platform on AWS: beta
    Claude Models on Google Cloud (Anthropic managed): beta
---

Claude Managed Agents supports connecting [Model Context Protocol (MCP)](https://modelcontextprotocol.io) servers to your agents. This gives the agent access to external tools, data sources, and services through a standardized protocol.

MCP configuration is split across two steps:

1. **Agent creation** declares which MCP servers the agent connects to, by name and URL.
2. **Session creation** supplies authentication for those servers by referencing a preregistered vault (see [Authenticate with vaults](https://platform.claude.com/docs/en/managed-agents/vaults)).

This separation keeps secrets out of reusable agent definitions while letting each session authenticate with its own credentials.

On Amazon Bedrock, AgentCore Gateways replace server URLs and the default permission policy differs, so read [Claude Managed Agents for Amazon Bedrock](https://platform.claude.com/docs/en/managed-agents/amazon-bedrock#what-differs-from-the-other-guides) first.

## Declare MCP servers on the agent

Specify MCP servers in the `mcp_servers` (java, php: `mcpServers`; csharp: `McpServers`; go: `MCPServers`) array when creating an agent. Each server has a `type` (csharp, go: `Type`) of `url`, a unique `name` (csharp, go: `Name`), and a `url` (csharp: `Url`; go: `URL`). You don’t provide authentication tokens at this stage.

Each declared server also needs a matching `mcp_toolset` entry in the `tools` (csharp, go: `Tools`) array. The toolset’s `mcp_server_name` (java, php: `mcpServerName`; csharp: `McpServerName`; go: `MCPServerName`) must match the server’s `name` (csharp, go: `Name`).

<CodeGroup defaultLanguage="CLI">
  ```bash cURL
  curl -sS --fail-with-body https://api.anthropic.com/v1/agents \
    -H "x-api-key: $ANTHROPIC_API_KEY" \
    -H "anthropic-version: 2026-10-21" \
    -H "anthropic-beta: managed-agents-2026-04-01" \
    -H "content-type: application/json" \
    -d '{
      "name": "GitHub Assistant",
      "model": "claude-opus-5-6",
      "mcp_servers": [
        {
          "type": "url",
          "name": "github",
          "url": "https://api.githubcopilot.com/mcp/"
        }
      ],
      "tools": [
        {"type": "agent_toolset_20260401"},
        {"type": "mcp_toolset", "mcp_server_name": "github"}
      ]
    }'
  ```

  <CodeGroupItem>
    ```bash CLI
    ant apply github-assistant.md
    ```

    <File filename="github-assistant.md">
      ```markdown
      ---
      name: GitHub Assistant
      model: claude-opus-5-6
      mcp_servers:
        - type: url
          name: github
          url: https://api.githubcopilot.com/mcp/
      tools:
        - type: agent_toolset_20260401
        - type: mcp_toolset
          mcp_server_name: github
      ---
      ```
    </File>
  </CodeGroupItem>

  ```python Python
  agent = client.beta.agents.create(
      name="GitHub Assistant",
      model="claude-opus-5-6",
      mcp_servers=[
          {
              "type": "url",
              "name": "github",
              "url": "https://api.githubcopilot.com/mcp/",
          },
      ],
      tools=[
          {"type": "agent_toolset_20260401"},
          {"type": "mcp_toolset", "mcp_server_name": "github"},
      ],
  )
  ```

  ```typescript TypeScript
  const agent = await client.beta.agents.create({
    name: "GitHub Assistant",
    model: "claude-opus-5-6",
    mcp_servers: [
      {
        type: "url",
        name: "github",
        url: "https://api.githubcopilot.com/mcp/"
      }
    ],
    tools: [
      { type: "agent_toolset_20260401" },
      { type: "mcp_toolset", mcp_server_name: "github" }
    ]
  });
  ```

  ```csharp C#
  var agent = await client.Beta.Agents.Create(new()
  {
      Name = "GitHub Assistant",
      Model = BetaManagedAgentsModel.ClaudeOpus5_6,
      McpServers =
      [
          new() { Name = "github", Url = "https://api.githubcopilot.com/mcp/" },
      ],
      Tools =
      [
          new BetaManagedAgentsAgentToolset20260401Params(),
          new BetaManagedAgentsMcpToolsetParams { McpServerName = "github" },
      ],
  });
  ```

  ```go Go
  agent, err := client.Beta.Agents.New(ctx, anthropic.BetaAgentNewParams{
  	Name: "GitHub Assistant",
  	Model: anthropic.BetaManagedAgentsModelConfigParams{
  		ID: anthropic.BetaManagedAgentsModelClaudeOpus5_6,
  	},
  	MCPServers: []anthropic.BetaManagedAgentsURLMCPServerParams{{
  		Name: "github",
  		URL:  "https://api.githubcopilot.com/mcp/",
  	}},
  	Tools: []anthropic.BetaAgentNewParamsToolUnion{
  		{
  			OfAgentToolset20260401: &anthropic.BetaManagedAgentsAgentToolset20260401Params{},
  		},
  		{
  			OfMCPToolset: &anthropic.BetaManagedAgentsMCPToolsetParams{
  				MCPServerName: "github",
  			},
  		},
  	},
  })
  if err != nil {
  	panic(err)
  }
  ```

  ```java Java
  var agent = client.beta().agents().create(
      AgentCreateParams.builder()
          .name("GitHub Assistant")
          .model(BetaManagedAgentsModel.CLAUDE_OPUS_5_6)
          .addMcpServer(
              BetaManagedAgentsUrlMcpServerParams.builder()
                  .name("github")
                  .url("https://api.githubcopilot.com/mcp/")
                  .build()
          )
          .addTool(BetaManagedAgentsAgentToolset20260401Params.builder().build())
          .addTool(
              BetaManagedAgentsMcpToolsetParams.builder()
                  .mcpServerName("github")
                  .build()
          )
          .build()
  );
  ```

  ```php PHP
  $agent = $client->beta->agents->create(
      name: 'GitHub Assistant',
      model: BetaManagedAgentsModel::CLAUDE_OPUS_5_6,
      mcpServers: [
          BetaManagedAgentsURLMCPServerParams::with(
              name: 'github',
              url: 'https://api.githubcopilot.com/mcp/',
          ),
      ],
      tools: [
          BetaManagedAgentsAgentToolset20260401Params::with(),
          BetaManagedAgentsMCPToolsetParams::with(
              mcpServerName: 'github',
          ),
      ],
  );
  ```

  ```ruby Ruby
  agent = client.beta.agents.create(
    name: "GitHub Assistant",
    model: "claude-opus-5-6",
    mcp_servers: [
      {
        type: "url",
        name: "github",
        url: "https://api.githubcopilot.com/mcp/"
      }
    ],
    tools: [
      {type: "agent_toolset_20260401"},
      {type: "mcp_toolset", mcp_server_name: "github"}
    ]
  )
  ```

  ```rust Rust
  let server = BetaManagedAgentsUrlMcpServerParams::builder()
      .name("github")
      .url("https://api.githubcopilot.com/mcp/")
      .build();
  let params = AgentCreateParams::builder()
      .name("GitHub Assistant")
      .model(BetaManagedAgentsModel::ClaudeOpus5_6)
      .add_mcp_server(server)
      .add_tool(BetaManagedAgentsAgentToolParams::agent_toolset_20260401())
      .add_tool(BetaManagedAgentsAgentToolParams::mcp_toolset("github"))
      .build();
  let agent = client.beta().agents().create(params).await?;
  ```

  ```hcl Terraform
  resource "anthropic_beta_agent" "github_assistant" {
    name  = "GitHub Assistant"
    model = { id = "claude-opus-5-6" }
    mcp_servers = [
      { url = { name = "github", url = "https://api.githubcopilot.com/mcp/" } },
    ]
    tools = [
      { agent_toolset_20260401 = {} },
      {
        mcp_toolset = {
          mcp_server_name = "github"
        }
      },
    ]
  }
  ```
</CodeGroup>

<Tip>
  The MCP toolset defaults to a permission policy of `always_ask`, which requires user approval before each tool call. See [Permission policies](https://platform.claude.com/docs/en/managed-agents/permission-policies) to configure this behavior.
</Tip>

### `mcp_servers` field reference

Each entry in the `mcp_servers` (java, php: `mcpServers`; csharp: `McpServers`; go: `MCPServers`) array defines one connection.

| Field | Description |
| ----- | ----- |
| `type` (csharp, go: `Type`) | Required. Must be `"url"`. |
| `name` (csharp, go: `Name`) | Required. A unique name for this server within the agent (1–255 characters). Used as the `mcp_server_name` (java, php: `mcpServerName`; csharp: `McpServerName`; go: `MCPServerName`) in the `tools` (csharp, go: `Tools`) array and surfaced on MCP tool events in the [session event stream](https://platform.claude.com/docs/en/managed-agents/events-and-streaming). |
| `url` (csharp: `Url`; go: `URL`) | Required. The endpoint of the remote MCP server (up to 2,048 characters). See [Supported MCP server types](https://platform.claude.com/docs/en/managed-agents/reference#supported-mcp-server-types) for transport requirements. |

Constraints:

* An agent can declare up to 20 MCP servers. Server names must be unique within the array.
* Every `mcp_servers` (java, php: `mcpServers`; csharp: `McpServers`; go: `MCPServers`) entry must be referenced by an `mcp_toolset` in the `tools` (csharp, go: `Tools`) array, and every `mcp_toolset` must reference a declared server. The API rejects agent definitions with unreferenced servers or dangling toolsets.

## Configure which MCP tools are available

The `mcp_toolset` entry supports a `default_config` (java, php: `defaultConfig`; csharp, go: `DefaultConfig`) object and a `configs` (csharp, go: `Configs`) array, applied to the tools the MCP server exposes. Each `configs` (csharp, go: `Configs`) entry accepts only `name` (csharp, go: `Name`), `enabled` (csharp, go: `Enabled`), and `permission_policy` (java, php: `permissionPolicy`; csharp, go: `PermissionPolicy`). Unlike entries in the built-in agent toolset, MCP tool entries do not take a `type` (csharp, go: `Type`) field, and the [web settings](https://platform.claude.com/docs/en/managed-agents/tools-web-restrictions#settings) available on `web_search` and `web_fetch` do not apply to MCP tools. The `name` (csharp, go: `Name`) in each `configs` (csharp, go: `Configs`) entry is the bare tool name as reported by the server.

By default, all tools that the MCP server exposes are enabled. To enable only specific tools, set `default_config.enabled` (java, php: `defaultConfig.enabled`; csharp, go: `DefaultConfig.Enabled`) to `false` and explicitly enable the tools you want:

```json
{
  "type": "mcp_toolset",
  "mcp_server_name": "github",
  "default_config": { "enabled": false },
  "configs": [
    { "name": "get_issue", "enabled": true },
    { "name": "list_issues", "enabled": true },
    { "name": "add_issue_comment", "enabled": true }
  ]
}
```

With the Terraform provider, this entry goes in the `tools` argument of an `anthropic_beta_agent` resource:

```hcl
tools = [
  {
    mcp_toolset = {
      mcp_server_name = "github"
      default_config  = { enabled = false }
      configs = [
        { name = "get_issue", enabled = true },
        { name = "list_issues", enabled = true },
        { name = "add_issue_comment", enabled = true },
      ]
    }
  },
]
```

This pattern is useful when a server exposes many tools but the agent only needs a few, or when you want tools added by the server operator to stay off until you review them.

To disable specific tools while keeping the rest enabled, omit `default_config` (java, php: `defaultConfig`; csharp, go: `DefaultConfig`) and set `enabled: false` on individual entries:

```json
{
  "type": "mcp_toolset",
  "mcp_server_name": "github",
  "configs": [{ "name": "delete_repository", "enabled": false }]
}
```

With the Terraform provider, this entry goes in the `tools` argument of an `anthropic_beta_agent` resource:

```hcl
tools = [
  {
    mcp_toolset = {
      mcp_server_name = "github"
      configs = [
        { name = "delete_repository", enabled = false },
      ]
    }
  },
]
```

See [Configuring the toolset](https://platform.claude.com/docs/en/managed-agents/tools#configuring-the-toolset) for the general `default_config` (java, php: `defaultConfig`; csharp, go: `DefaultConfig`) / `configs` (csharp, go: `Configs`) pattern, and [MCP toolset permissions](https://platform.claude.com/docs/en/managed-agents/permission-policies#mcp-toolset-permissions) for setting `permission_policy` (java, php: `permissionPolicy`; csharp, go: `PermissionPolicy`) on MCP tools and handling confirmation requests.

### MCP tool output handling

When an MCP tool output exceeds 100,000 characters (about 25,000 tokens), it is automatically written to a file in the sandbox. The model receives a truncated preview with the file path and can read the full content from there.

## Provide authentication at session creation

When starting a session, pass `vault_ids` (java: `vaultIds`; php: `vaultIDs`; csharp: `VaultIds`; go: `VaultIDs`) to provide credentials for your MCP servers. Vaults are collections of credentials that you register once and reference by ID. See [Authenticate with vaults](https://platform.claude.com/docs/en/managed-agents/vaults) for how to create vaults and manage credentials.

With `limited` networking, session creation fails with a 400 error when the agent declares an MCP server whose host is not in `allowed_hosts` (java, php: `allowedHosts`; csharp, go: `AllowedHosts`). Setting `allow_mcp_servers` (java: `allowMcpServers`; php: `allowMCPServers`; csharp: `AllowMcpServers`; go: `AllowMCPServers`) to `true` in the environment’s networking turns this check off. See [Networking](https://platform.claude.com/docs/en/managed-agents/environments#networking) in Cloud environment setup.

<CodeGroup>
  ```bash cURL
  curl -sS --fail-with-body https://api.anthropic.com/v1/sessions \
    -H "x-api-key: $ANTHROPIC_API_KEY" \
    -H "anthropic-version: 2026-10-21" \
    -H "anthropic-beta: managed-agents-2026-04-01" \
    -H "content-type: application/json" \
    -d '{
      "agent": "'"$agent_id"'",
      "environment_id": "'"$environment_id"'",
      "vault_ids": ["'"$vault_id"'"]
    }'
  ```

  ```bash CLI
  ant beta:sessions create \
    --agent "$AGENT_ID" \
    --environment-id "$ENVIRONMENT_ID" \
    --vault-id "$VAULT_ID"
  ```

  ```python Python
  session = client.beta.sessions.create(
      agent=agent.id,
      environment_id=environment.id,
      vault_ids=[vault.id],
  )
  ```

  ```typescript TypeScript
  const session = await client.beta.sessions.create({
    agent: agent.id,
    environment_id: environment.id,
    vault_ids: [vault.id]
  });
  ```

  ```csharp C#
  var session = await client.Beta.Sessions.Create(new()
  {
      Agent = agent.ID,
      EnvironmentID = environment.ID,
      VaultIds = [vault.ID],
  });
  ```

  ```go Go
  session, err := client.Beta.Sessions.New(ctx, anthropic.BetaSessionNewParams{
  	Agent:         anthropic.BetaSessionNewParamsAgentUnion{OfString: anthropic.String(agent.ID)},
  	EnvironmentID: environment.ID,
  	VaultIDs:      []string{vault.ID},
  })
  if err != nil {
  	panic(err)
  }
  ```

  ```java Java
  var session = client.beta().sessions().create(
      SessionCreateParams.builder()
          .agent(agent.id())
          .environmentId(environment.id())
          .addVaultId(vault.id())
          .build()
  );
  ```

  ```php PHP
  $session = $client->beta->sessions->create(
      agent: $agent->id,
      environmentID: $environment->id,
      vaultIDs: [$vault->id],
  );
  ```

  ```ruby Ruby
  session = client.beta.sessions.create(
    agent: agent.id,
    environment_id: environment.id,
    vault_ids: [vault.id]
  )
  ```

  ```rust Rust
  let params = SessionCreateParams::builder()
      .agent(&agent.id)
      .environment_id(&environment.id)
      .add_vault_id(&vault.id)
      .build();
  let session = client.beta().sessions().create(params).await?;
  ```
</CodeGroup>

Credentials are matched by URL, so the vault must contain a credential whose `mcp_server_url` (java: `mcpServerUrl`; php: `mcpServerURL`; csharp: `McpServerUrl`; go: `MCPServerURL`) refers to the same server as the `url` (csharp: `Url`; go: `URL`) declared in `mcp_servers` (java, php: `mcpServers`; csharp: `McpServers`; go: `MCPServers`). Both URLs are normalized before matching (scheme and host lowercased, default ports and trailing slashes stripped), so differences in host casing, a default port, or a trailing slash don’t prevent a match; a different path, subdomain, or non-default port does. If none matches, the connection is attempted unauthenticated. See [Add a credential](https://platform.claude.com/docs/en/managed-agents/vaults#add-a-credential) for the `static_bearer` and `mcp_oauth` credential types.

### Handle connection and authentication failures

Session creation does not validate MCP connectivity or credentials. It does check each declared server’s host against the environment’s networking. With `limited` networking, session creation fails with a 400 error when a host is not allowed, as described under [Provide authentication at session creation](https://platform.claude.com/docs/en/managed-agents/mcp-connector#provide-authentication-at-session-creation). It also fails [when your organization turns off the MCP connector](https://platform.claude.com/docs/en/managed-agents/mcp-connector#when-your-organization-turns-off-the-mcp-connector). If an MCP server is unreachable or rejects the supplied credential, the session still starts, and you can still interact with it. The session emits a [`session.error`](https://platform.claude.com/docs/en/managed-agents/reference#event-types) event with the `mcp_server_name` (java, php: `mcpServerName`; csharp: `McpServerName`; go: `MCPServerName`) of the affected server and a `retry_status` (java, php: `retryStatus`; csharp, go: `RetryStatus`):

| Error type | Meaning |
| ----- | ----- |
| `mcp_connection_failed_error` | The MCP server could not be reached (network error, timeout, or non-authentication HTTP failure), or [your organization turned off the MCP connector](https://platform.claude.com/docs/en/managed-agents/mcp-connector#when-your-organization-turns-off-the-mcp-connector). |
| `mcp_authentication_failed_error` | Authentication with the MCP server failed: the server rejected the credential from the attached vault, the server required authentication when no matching credential was configured, or an OAuth token refresh failed. |

You can decide whether to block further interaction on this error, trigger a credential rotation, or let the session continue without the affected server’s tools. The connection is retried on the next `session.status_idle` to `session.status_running` transition.

## When your organization turns off the MCP connector

An organization admin can [turn off the MCP connector](https://platform.claude.com/docs/en/agents-and-tools/mcp-connector#turn-off-the-mcp-connector-for-your-organization) in the Claude Console. With it off:

* Creating a session whose agent has MCP servers fails.
* [Updating a session](https://platform.claude.com/docs/en/managed-agents/session-operations#updating-the-agent-configuration) to add an MCP server fails.
* Existing sessions continue without their MCP tools. At the start of each turn, the session emits an `mcp_connection_failed_error` for each MCP server.
* [Validating an MCP OAuth credential](https://platform.claude.com/docs/en/managed-agents/vaults#diagnose-an-o-auth-refresh-failure) in a vault fails.

This Console setting is not available on Amazon Bedrock.

## Next steps

<CardGroup cols={2}>
  <Card title="Permission policies" icon="check" href="https://platform.claude.com/docs/en/managed-agents/permission-policies">
    Control when agent and MCP tools run.
  </Card>

  <Card title="Session event stream" icon="lightning" href="https://platform.claude.com/docs/en/managed-agents/events-and-streaming">
    Send events, stream responses, and interrupt or redirect your session while it runs.
  </Card>

  <Card title="Supported MCP server types" icon="book" href="https://platform.claude.com/docs/en/managed-agents/reference#supported-mcp-server-types">
    Transport requirements for remote MCP servers.
  </Card>
</CardGroup>