---
title: Permission policies
url: https://platform.claude.com/docs/en/managed-agents/permission-policies
description: Control which agent, MCP, and custom tool calls can run.
featureMetadata:
  topic:
    title: Managed Agents
    url: https://platform.claude.com/docs/en/managed-agents/overview
  status: beta
  betaHeader: managed-agents-2026-04-01
  zdr:
    eligibility: not-eligible
    note: Not eligible for ZDR, except for self-hosted Managed Agents under Legacy ZDR. Sessions are stateful resources; transcripts persist until you delete them.
  supportedModels:
    - claude-fable-5-2
    - claude-mythos-5-2
    - claude-fable-5-1
    - claude-mythos-5-1
    - claude-fable-5
    - claude-mythos-5
    - claude-mythos-preview
    - claude-opus-5-6
    - claude-opus-5-5
    - claude-opus-5
    - claude-sonnet-5-6
    - claude-sonnet-5-5
    - claude-sonnet-5
    - claude-haiku-5-5
    - claude-haiku-4-5-20251001
    - claude-opus-4-8
    - claude-opus-4-7
    - claude-opus-4-6
    - claude-sonnet-4-6
    - claude-opus-4-5-20251101
  supportedPlatforms:
    Claude API: beta
    Amazon Bedrock:
      availability: beta
      note: On Amazon Bedrock, an agent toolset or MCP toolset that a request sends with no permission policy gets `auto`, or `always_ask` where `auto` isn't available. See [Permission policy defaults](https://platform.claude.com/docs/en/managed-agents/amazon-bedrock#permission-policy-defaults).
    Claude Platform on AWS: beta
    Claude Models on Google Cloud (Anthropic managed): beta
---

Permission policies control which tool calls can run across the agent toolset, MCP toolsets, and custom tools. Your application runs custom tools itself, so check each call’s outcome before you run it.

On Amazon Bedrock, some of what this page describes works differently: see [Claude Managed Agents for Amazon Bedrock](https://platform.claude.com/docs/en/managed-agents/amazon-bedrock).

## Permission policy types

Use `auto` for most tools. On Anthropic-hosted Claude Managed Agents, its checks aren’t billed.

| Policy | Behavior |
| ----- | ----- |
| `auto` | The server determines whether to allow the call, deny it, or ask you. |
| `always_ask` | Each call waits for your approval. |
| `always_allow` | Calls run without a check. |

In the API, the agent toolset and custom tools default to `always_allow`, and MCP toolsets default to `always_ask`.

A permission policy controls when an enabled tool runs. To remove a tool from the agent entirely, disable it instead. See [Disabling specific tools](https://platform.claude.com/docs/en/managed-agents/tools#disabling-specific-tools).

## Set a policy for a toolset

You set permission policies in the agent’s `tools` (csharp, go: `Tools`) configuration when you create the agent, and you can change them later by [updating the agent](https://platform.claude.com/docs/en/managed-agents/agent-setup#update-an-agent). Running sessions keep the toolset configuration you created them with. Updates apply to sessions created afterward. To change an existing session’s policies, [update that session’s tools](https://platform.claude.com/docs/en/managed-agents/session-operations#updating-the-agent-configuration).

### Agent toolset permissions

When creating an agent, you can apply a policy to every tool in `agent_toolset_20260401` using `default_config.permission_policy` (java, php: `defaultConfig.permissionPolicy`; csharp, go: `DefaultConfig.PermissionPolicy`):

<CodeGroup defaultLanguage="CLI">
  ```bash cURL
  curl -fsSL https://api.anthropic.com/v1/agents \
    -H "x-api-key: $ANTHROPIC_API_KEY" \
    -H "anthropic-version: 2026-10-21" \
    -H "anthropic-beta: managed-agents-2026-04-01" \
    -H "content-type: application/json" \
    -d '{
      "name": "Coding Assistant",
      "model": "claude-opus-5-6",
      "tools": [
        {
          "type": "agent_toolset_20260401",
          "default_config": {
            "permission_policy": {"type": "always_ask"}
          }
        }
      ]
    }'
  ```

  <CodeGroupItem>
    ```bash CLI
    ant apply agent.md
    ```

    <File filename="agent.md">
      ```markdown
      ---
      name: Coding Assistant
      model: claude-opus-5-6
      tools:
        - type: agent_toolset_20260401
          default_config:
            permission_policy:
              type: always_ask
      ---
      ```
    </File>
  </CodeGroupItem>

  ```python Python
  agent = client.beta.agents.create(
      name="Coding Assistant",
      model="claude-opus-5-6",
      tools=[
          {
              "type": "agent_toolset_20260401",
              "default_config": {
                  "permission_policy": {"type": "always_ask"},
              },
          },
      ],
  )
  ```

  ```typescript TypeScript
  const agent = await client.beta.agents.create({
    name: "Coding Assistant",
    model: "claude-opus-5-6",
    tools: [
      {
        type: "agent_toolset_20260401",
        default_config: {
          permission_policy: { type: "always_ask" }
        }
      }
    ]
  });
  ```

  ```csharp C#
  using Anthropic.Models.Beta.Agents;

  var agent = await client.Beta.Agents.Create(new()
  {
      Name = "Coding Assistant",
      Model = BetaManagedAgentsModel.ClaudeOpus5_6,
      Tools =
      [
          new BetaManagedAgentsAgentToolset20260401Params
          {
              DefaultConfig = new()
              {
                  PermissionPolicy = new BetaManagedAgentsAlwaysAskPolicy(),
              },
          },
      ],
  });
  ```

  ```go Go
  agent, err := client.Beta.Agents.New(ctx, anthropic.BetaAgentNewParams{
  	Name: "Coding Assistant",
  	Model: anthropic.BetaManagedAgentsModelConfigParams{
  		ID: anthropic.BetaManagedAgentsModelClaudeOpus5_6,
  	},
  	Tools: []anthropic.BetaAgentNewParamsToolUnion{{
  		OfAgentToolset20260401: &anthropic.BetaManagedAgentsAgentToolset20260401Params{
  			DefaultConfig: anthropic.BetaManagedAgentsAgentToolsetDefaultConfigParams{
  				PermissionPolicy: anthropic.BetaManagedAgentsAgentToolsetDefaultConfigParamsPermissionPolicyUnion{
  					OfAlwaysAsk: &anthropic.BetaManagedAgentsAlwaysAskPolicyParam{},
  				},
  			},
  		},
  	}},
  })
  if err != nil {
  	panic(err)
  }
  ```

  ```java Java
  import com.anthropic.models.beta.agents.*;

  var agent = client.beta().agents().create(
      AgentCreateParams.builder()
          .name("Coding Assistant")
          .model(BetaManagedAgentsModel.CLAUDE_OPUS_5_6)
          .addTool(
              BetaManagedAgentsAgentToolset20260401Params.builder()
                  .defaultConfig(
                      BetaManagedAgentsAgentToolsetDefaultConfigParams.builder()
                          .permissionPolicy(BetaManagedAgentsAlwaysAskPolicy.builder().build())
                          .build()
                  )
                  .build()
          )
          .build()
  );
  ```

  ```php PHP
  use Anthropic\Beta\Agents\BetaManagedAgentsAgentToolset20260401Params;
  use Anthropic\Beta\Agents\BetaManagedAgentsAgentToolsetDefaultConfigParams;
  use Anthropic\Beta\Agents\BetaManagedAgentsAlwaysAskPolicy;

  $agent = $client->beta->agents->create(
      name: 'Coding Assistant',
      model: 'claude-opus-5-6',
      tools: [
          BetaManagedAgentsAgentToolset20260401Params::with(
              defaultConfig: BetaManagedAgentsAgentToolsetDefaultConfigParams::with(
                  permissionPolicy: BetaManagedAgentsAlwaysAskPolicy::with(),
              ),
          ),
      ],
  );
  ```

  ```ruby Ruby
  agent = client.beta.agents.create(
    name: "Coding Assistant",
    model: "claude-opus-5-6",
    tools: [
      {
        type: "agent_toolset_20260401",
        default_config: {
          permission_policy: {type: "always_ask"}
        }
      }
    ]
  )
  ```

  ```rust Rust
  use anthropic::{
      Client,
      types::beta::agents::{
          AgentCreateParams, BetaManagedAgentsAgentToolset20260401Params,
          BetaManagedAgentsAgentToolsetDefaultConfigParams, BetaManagedAgentsModel,
          BetaManagedAgentsPermissionPolicy,
      },
  };

  #[tokio::main]
  async fn main() -> anthropic::Result<()> {
      let client = Client::from_env()?;

      let defaults = BetaManagedAgentsAgentToolsetDefaultConfigParams::new()
          .permission_policy(BetaManagedAgentsPermissionPolicy::always_ask());
      let params = AgentCreateParams::builder()
          .name("Coding Assistant")
          .model(BetaManagedAgentsModel::ClaudeOpus5_6)
          .add_tool(BetaManagedAgentsAgentToolset20260401Params::new().default_config(defaults))
          .build();
      let agent = client.beta().agents().create(params).await?;
      Ok(())
  }
  ```

  ```hcl Terraform
  resource "anthropic_beta_agent" "coding_assistant" {
    name  = "Coding Assistant"
    model = { id = "claude-opus-5-6" }
    tools = [
      {
        agent_toolset_20260401 = {
          default_config = {
            permission_policy = { always_ask = {} }
          }
        }
      },
    ]
  }
  ```
</CodeGroup>

`default_config` (java, php: `defaultConfig`; csharp, go: `DefaultConfig`) is optional. If you omit it, the agent toolset is enabled with the default permission policy, `always_allow`.

### MCP toolset permissions

A policy that you set in `default_config.permission_policy` (java, php: `defaultConfig.permissionPolicy`; csharp, go: `DefaultConfig.PermissionPolicy`) on the `mcp_toolset` entry covers the MCP server’s tools, including tools that it adds later.

The `mcp_server_name` (java, php: `mcpServerName`; csharp: `McpServerName`; go: `MCPServerName`) must match the `name` (csharp, go: `Name`) of a server in the `mcp_servers` (java, php: `mcpServers`; csharp: `McpServers`; go: `MCPServers`) array.

If a person must approve each call, use `always_ask`, not the [`auto` policy](https://platform.claude.com/docs/en/managed-agents/permission-policies#let-the-server-evaluate-each-call-with-auto), which can run a call without approval. Use `always_allow` only for an MCP server that you trust.

This example connects a GitHub MCP server and allows its tools to run without confirmation:

<CodeGroup defaultLanguage="CLI">
  ```bash cURL
  curl -fsSL https://api.anthropic.com/v1/agents \
    -H "x-api-key: $ANTHROPIC_API_KEY" \
    -H "anthropic-version: 2026-10-21" \
    -H "anthropic-beta: managed-agents-2026-04-01" \
    -H "content-type: application/json" \
    -d '{
      "name": "Dev Assistant",
      "model": "claude-opus-5-6",
      "mcp_servers": [
        {"type": "url", "name": "github", "url": "https://mcp.example.com/github"}
      ],
      "tools": [
        {"type": "agent_toolset_20260401"},
        {
          "type": "mcp_toolset",
          "mcp_server_name": "github",
          "default_config": {
            "permission_policy": {"type": "always_allow"}
          }
        }
      ]
    }'
  ```

  <CodeGroupItem>
    ```bash CLI
    ant apply agent.md
    ```

    <File filename="agent.md">
      ```markdown
      ---
      name: Dev Assistant
      model: claude-opus-5-6
      mcp_servers:
        - type: url
          name: github
          url: https://mcp.example.com/github
      tools:
        - type: agent_toolset_20260401
        - type: mcp_toolset
          mcp_server_name: github
          default_config:
            permission_policy:
              type: always_allow
      ---
      ```
    </File>
  </CodeGroupItem>

  ```python Python
  agent = client.beta.agents.create(
      name="Dev Assistant",
      model="claude-opus-5-6",
      mcp_servers=[
          {"type": "url", "name": "github", "url": "https://mcp.example.com/github"},
      ],
      tools=[
          {"type": "agent_toolset_20260401"},
          {
              "type": "mcp_toolset",
              "mcp_server_name": "github",
              "default_config": {
                  "permission_policy": {"type": "always_allow"},
              },
          },
      ],
  )
  ```

  ```typescript TypeScript
  const agent = await client.beta.agents.create({
    name: "Dev Assistant",
    model: "claude-opus-5-6",
    mcp_servers: [{ type: "url", name: "github", url: "https://mcp.example.com/github" }],
    tools: [
      { type: "agent_toolset_20260401" },
      {
        type: "mcp_toolset",
        mcp_server_name: "github",
        default_config: {
          permission_policy: { type: "always_allow" }
        }
      }
    ]
  });
  ```

  ```csharp C#
  using Anthropic.Models.Beta.Agents;

  var agent = await client.Beta.Agents.Create(new()
  {
      Name = "Dev Assistant",
      Model = BetaManagedAgentsModel.ClaudeOpus5_6,
      McpServers =
      [
          new()
          {
              Name = "github",
              Url = "https://mcp.example.com/github",
          },
      ],
      Tools =
      [
          new BetaManagedAgentsAgentToolset20260401Params(),
          new BetaManagedAgentsMcpToolsetParams
          {
              McpServerName = "github",
              DefaultConfig = new()
              {
                  PermissionPolicy = new BetaManagedAgentsAlwaysAllowPolicy(),
              },
          },
      ],
  });
  ```

  ```go Go
  agent, err := client.Beta.Agents.New(ctx, anthropic.BetaAgentNewParams{
  	Name: "Dev Assistant",
  	Model: anthropic.BetaManagedAgentsModelConfigParams{
  		ID: anthropic.BetaManagedAgentsModelClaudeOpus5_6,
  	},
  	MCPServers: []anthropic.BetaManagedAgentsURLMCPServerParams{{
  		Name: "github",
  		URL:  "https://mcp.example.com/github",
  	}},
  	Tools: []anthropic.BetaAgentNewParamsToolUnion{
  		{
  			OfAgentToolset20260401: &anthropic.BetaManagedAgentsAgentToolset20260401Params{},
  		},
  		{
  			OfMCPToolset: &anthropic.BetaManagedAgentsMCPToolsetParams{
  				MCPServerName: "github",
  				DefaultConfig: anthropic.BetaManagedAgentsMCPToolsetDefaultConfigParams{
  					PermissionPolicy: anthropic.BetaManagedAgentsMCPToolsetDefaultConfigParamsPermissionPolicyUnion{
  						OfAlwaysAllow: &anthropic.BetaManagedAgentsAlwaysAllowPolicyParam{},
  					},
  				},
  			},
  		},
  	},
  })
  if err != nil {
  	panic(err)
  }
  ```

  ```java Java
  import com.anthropic.models.beta.agents.*;

  var agent = client.beta().agents().create(
      AgentCreateParams.builder()
          .name("Dev Assistant")
          .model(BetaManagedAgentsModel.CLAUDE_OPUS_5_6)
          .addMcpServer(
              BetaManagedAgentsUrlMcpServerParams.builder()
                  .name("github")
                  .url("https://mcp.example.com/github")
                  .build()
          )
          .addTool(BetaManagedAgentsAgentToolset20260401Params.builder().build())
          .addTool(
              BetaManagedAgentsMcpToolsetParams.builder()
                  .mcpServerName("github")
                  .defaultConfig(
                      BetaManagedAgentsMcpToolsetDefaultConfigParams.builder()
                          .permissionPolicy(BetaManagedAgentsAlwaysAllowPolicy.builder().build())
                          .build()
                  )
                  .build()
          )
          .build()
  );
  ```

  ```php PHP
  use Anthropic\Beta\Agents\BetaManagedAgentsAgentToolset20260401Params;
  use Anthropic\Beta\Agents\BetaManagedAgentsAlwaysAllowPolicy;
  use Anthropic\Beta\Agents\BetaManagedAgentsMCPToolsetDefaultConfigParams;
  use Anthropic\Beta\Agents\BetaManagedAgentsMCPToolsetParams;
  use Anthropic\Beta\Agents\BetaManagedAgentsURLMCPServerParams;

  $agent = $client->beta->agents->create(
      name: 'Dev Assistant',
      model: 'claude-opus-5-6',
      mcpServers: [
          BetaManagedAgentsURLMCPServerParams::with(
              name: 'github',
              url: 'https://mcp.example.com/github',
          ),
      ],
      tools: [
          BetaManagedAgentsAgentToolset20260401Params::with(),
          BetaManagedAgentsMCPToolsetParams::with(
              mcpServerName: 'github',
              defaultConfig: BetaManagedAgentsMCPToolsetDefaultConfigParams::with(
                  permissionPolicy: BetaManagedAgentsAlwaysAllowPolicy::with(),
              ),
          ),
      ],
  );
  ```

  ```ruby Ruby
  agent = client.beta.agents.create(
    name: "Dev Assistant",
    model: "claude-opus-5-6",
    mcp_servers: [
      {type: "url", name: "github", url: "https://mcp.example.com/github"}
    ],
    tools: [
      {type: "agent_toolset_20260401"},
      {
        type: "mcp_toolset",
        mcp_server_name: "github",
        default_config: {
          permission_policy: {type: "always_allow"}
        }
      }
    ]
  )
  ```

  ```rust Rust
  use anthropic::{
      Client,
      types::beta::agents::{
          AgentCreateParams, BetaManagedAgentsAgentToolset20260401Params,
          BetaManagedAgentsMcpToolsetDefaultConfigParams, BetaManagedAgentsMcpToolsetParams,
          BetaManagedAgentsModel, BetaManagedAgentsPermissionPolicy,
          BetaManagedAgentsUrlMcpServerParams,
      },
  };

  #[tokio::main]
  async fn main() -> anthropic::Result<()> {
      let client = Client::from_env()?;

      let server = BetaManagedAgentsUrlMcpServerParams::builder()
          .name("github")
          .url("https://mcp.example.com/github")
          .build();
      let defaults = BetaManagedAgentsMcpToolsetDefaultConfigParams::new()
          .permission_policy(BetaManagedAgentsPermissionPolicy::always_allow());

      let params = AgentCreateParams::builder()
          .name("Dev Assistant")
          .model(BetaManagedAgentsModel::ClaudeOpus5_6)
          .add_mcp_server(server)
          .add_tool(BetaManagedAgentsAgentToolset20260401Params::new())
          .add_tool(BetaManagedAgentsMcpToolsetParams::new("github").default_config(defaults))
          .build();
      let agent = client.beta().agents().create(params).await?;
      Ok(())
  }
  ```

  ```hcl Terraform
  resource "anthropic_beta_agent" "dev_assistant" {
    name  = "Dev Assistant"
    model = { id = "claude-opus-5-6" }
    mcp_servers = [
      { url = { name = "github", url = "https://mcp.example.com/github" } },
    ]
    tools = [
      { agent_toolset_20260401 = {} },
      {
        mcp_toolset = {
          mcp_server_name = "github"
          default_config = {
            permission_policy = { always_allow = {} }
          }
        }
      },
    ]
  }
  ```
</CodeGroup>

## Override an individual tool policy

Use the `configs` (csharp, go: `Configs`) array to override the default for individual tools. The `name` (csharp, go: `Name`) values for the agent toolset are listed in [Available tools](https://platform.claude.com/docs/en/managed-agents/tools#available-tools). This example allows the full agent toolset by default but requires confirmation before any bash command runs:

<CodeGroup defaultLanguage="CLI">
  ```bash cURL
  curl -fsSL https://api.anthropic.com/v1/agents \
    -H "x-api-key: $ANTHROPIC_API_KEY" \
    -H "anthropic-version: 2026-10-21" \
    -H "anthropic-beta: managed-agents-2026-04-01" \
    -H "content-type: application/json" \
    -d '{
      "name": "Coding Assistant",
      "model": "claude-opus-5-6",
      "tools": [
        {
          "type": "agent_toolset_20260401",
          "default_config": {
            "permission_policy": {"type": "always_allow"}
          },
          "configs": [
            {
              "name": "bash",
              "permission_policy": {"type": "always_ask"}
            }
          ]
        }
      ]
    }'
  ```

  <CodeGroupItem>
    ```bash CLI
    ant apply agent.md
    ```

    <File filename="agent.md">
      ```markdown
      ---
      name: Coding Assistant
      model: claude-opus-5-6
      tools:
        - type: agent_toolset_20260401
          default_config:
            permission_policy:
              type: always_allow
          configs:
            - name: bash
              permission_policy:
                type: always_ask
      ---
      ```
    </File>
  </CodeGroupItem>

  ```python Python
  tools = [
      {
          "type": "agent_toolset_20260401",
          "default_config": {
              "permission_policy": {"type": "always_allow"},
          },
          "configs": [
              {
                  "name": "bash",
                  "permission_policy": {"type": "always_ask"},
              },
          ],
      },
  ]
  ```

  ```typescript TypeScript
  const tools = [
    {
      type: "agent_toolset_20260401",
      default_config: {
        permission_policy: { type: "always_allow" }
      },
      configs: [
        {
          name: "bash",
          permission_policy: { type: "always_ask" }
        }
      ]
    }
  ] satisfies Anthropic.Beta.AgentCreateParams["tools"];
  ```

  ```csharp C#
  using Anthropic.Models.Beta.Agents;
  using Tool = Anthropic.Models.Beta.Agents.Tool;

  Tool[] tools =
  [
      new BetaManagedAgentsAgentToolset20260401Params
      {
          DefaultConfig = new()
          {
              PermissionPolicy = new BetaManagedAgentsAlwaysAllowPolicy(),
          },
          Configs =
          [
              new BetaManagedAgentsBashToolConfigParams
              {
                  PermissionPolicy = new BetaManagedAgentsAlwaysAskPolicy(),
              },
          ],
      },
  ];
  ```

  ```go Go
  tools := []anthropic.BetaAgentNewParamsToolUnion{{
  	OfAgentToolset20260401: &anthropic.BetaManagedAgentsAgentToolset20260401Params{
  		DefaultConfig: anthropic.BetaManagedAgentsAgentToolsetDefaultConfigParams{
  			PermissionPolicy: anthropic.BetaManagedAgentsAgentToolsetDefaultConfigParamsPermissionPolicyUnion{
  				OfAlwaysAllow: &anthropic.BetaManagedAgentsAlwaysAllowPolicyParam{},
  			},
  		},
  		Configs: []anthropic.BetaManagedAgentsAgentToolConfigParamsUnion{{
  			OfBash: &anthropic.BetaManagedAgentsBashToolConfigParams{
  				PermissionPolicy: anthropic.BetaManagedAgentsBashToolConfigParamsPermissionPolicyUnion{
  					OfAlwaysAsk: &anthropic.BetaManagedAgentsAlwaysAskPolicyParam{},
  				},
  			},
  		}},
  	},
  }}
  ```

  ```java Java
  import com.anthropic.models.beta.agents.*;
  import java.util.List;

  var tools = List.of(
      AgentCreateParams.Tool.ofAgentToolset20260401(
          BetaManagedAgentsAgentToolset20260401Params.builder()
              .defaultConfig(
                  BetaManagedAgentsAgentToolsetDefaultConfigParams.builder()
                      .permissionPolicy(BetaManagedAgentsAlwaysAllowPolicy.builder().build())
                      .build()
              )
              .addConfig(
                  BetaManagedAgentsBashToolConfigParams.builder()
                      .permissionPolicy(BetaManagedAgentsAlwaysAskPolicy.builder().build())
                      .build()
              )
              .build()
      )
  );
  ```

  ```php PHP
  use Anthropic\Beta\Agents\BetaManagedAgentsBashToolConfigParams;
  use Anthropic\Beta\Agents\BetaManagedAgentsAgentToolset20260401Params;
  use Anthropic\Beta\Agents\BetaManagedAgentsAgentToolsetDefaultConfigParams;
  use Anthropic\Beta\Agents\BetaManagedAgentsAlwaysAllowPolicy;
  use Anthropic\Beta\Agents\BetaManagedAgentsAlwaysAskPolicy;

  $tools = [
      BetaManagedAgentsAgentToolset20260401Params::with(
          defaultConfig: BetaManagedAgentsAgentToolsetDefaultConfigParams::with(
              permissionPolicy: BetaManagedAgentsAlwaysAllowPolicy::with(),
          ),
          configs: [
              BetaManagedAgentsBashToolConfigParams::with(
                  permissionPolicy: BetaManagedAgentsAlwaysAskPolicy::with(),
              ),
          ],
      ),
  ];
  ```

  ```ruby Ruby
  tools = [
    {
      type: "agent_toolset_20260401",
      default_config: {
        permission_policy: {type: "always_allow"}
      },
      configs: [
        {
          name: "bash",
          permission_policy: {type: "always_ask"}
        }
      ]
    }
  ]
  ```

  ```rust Rust
  use anthropic::types::beta::agents::{
      BetaManagedAgentsAgentToolset20260401Params, BetaManagedAgentsAgentToolsetDefaultConfigParams,
      BetaManagedAgentsBashToolConfigParams, BetaManagedAgentsPermissionPolicy,
  };

  #[tokio::main]
  async fn main() -> anthropic::Result<()> {
      let defaults = BetaManagedAgentsAgentToolsetDefaultConfigParams::new()
          .permission_policy(BetaManagedAgentsPermissionPolicy::always_allow());
      let bash = BetaManagedAgentsBashToolConfigParams::new()
          .permission_policy(BetaManagedAgentsPermissionPolicy::always_ask());
      let toolset = BetaManagedAgentsAgentToolset20260401Params::new()
          .default_config(defaults)
          .add_config(bash);
      Ok(())
  }
  ```

  ```hcl Terraform
  resource "anthropic_beta_agent" "bash_review_assistant" {
    name  = "Coding Assistant"
    model = { id = "claude-opus-5-6" }
    tools = [
      {
        agent_toolset_20260401 = {
          default_config = {
            permission_policy = { always_allow = {} }
          }
          configs = [
            { bash = { permission_policy = { always_ask = {} } } },
          ]
        }
      },
    ]
  }
  ```
</CodeGroup>

Pass this `tools` (csharp, go: `Tools`) configuration when you create the agent. MCP toolsets support the same per-tool overrides, with `name` (csharp, go: `Name`) set to the tool name reported by the MCP server. See [Configure which MCP tools are available](https://platform.claude.com/docs/en/managed-agents/mcp-connector#configure-which-mcp-tools-are-available).

## Let the server evaluate each call with `auto`

With the `auto` permission policy, the server evaluates each call before it runs. The evaluation considers context such as the tool, the call’s input, the agent’s earlier calls, and your intent, meaning what you have asked for. As a result, the server can treat two calls to the same tool differently. Each call has one of three outcomes:

* **The call is allowed.** When the server determines that the call is safe, it allows the call as it would under `always_allow`.
* **The call is denied.** When the server evaluates the call as high-risk, it denies the call. The agent receives an error tool result with the content `Permission to use {tool_name} has been denied.` and `is_error` (java, php: `isError`; csharp, go: `IsError`) set to `true`. The session keeps running, and your client cannot override the denial.
* **The call pauses for your approval.** When the server reaches no determination, the call waits as it does under `always_ask`. See [Respond to confirmation requests](https://platform.claude.com/docs/en/managed-agents/permission-policies#respond-to-confirmation-requests).

To turn on `auto`, set `permission_policy` (java, php: `permissionPolicy`; csharp, go: `PermissionPolicy`) to `{"type": "auto"}`. It goes in the same places as the other policies: a [toolset’s `default_config` (java, php: `defaultConfig`; csharp, go: `DefaultConfig`)](https://platform.claude.com/docs/en/managed-agents/permission-policies#set-a-policy-for-a-toolset) for the whole toolset or a [`configs` (csharp, go: `Configs`) entry](https://platform.claude.com/docs/en/managed-agents/permission-policies#override-an-individual-tool-policy) for one tool. The agent toolset and MCP toolsets both accept it. A custom tool takes it in its definition: see [Custom tools](https://platform.claude.com/docs/en/managed-agents/permission-policies#custom-tools). No toolset uses `auto` by default in the API.

The following example sets `auto` as the default for the agent toolset and for the `github` MCP toolset, and overrides `bash` to `always_ask`:

<CodeGroup defaultLanguage="CLI">
  ```bash cURL
  curl -fsSL https://api.anthropic.com/v1/agents \
    -H "x-api-key: $ANTHROPIC_API_KEY" \
    -H "anthropic-version: 2026-10-21" \
    -H "anthropic-beta: managed-agents-2026-04-01" \
    -H "content-type: application/json" \
    -d '{
      "name": "Ops Agent",
      "model": "claude-opus-5-6",
      "mcp_servers": [
        {"type": "url", "name": "github", "url": "https://mcp.example.com/github"}
      ],
      "tools": [
        {
          "type": "agent_toolset_20260401",
          "default_config": {
            "permission_policy": {"type": "auto"}
          },
          "configs": [
            {"name": "bash", "permission_policy": {"type": "always_ask"}}
          ]
        },
        {
          "type": "mcp_toolset",
          "mcp_server_name": "github",
          "default_config": {
            "permission_policy": {"type": "auto"}
          }
        }
      ]
    }'
  ```

  <CodeGroupItem>
    ```bash CLI
    ant apply agent.md
    ```

    <File filename="agent.md">
      ```markdown
      ---
      name: Ops Agent
      model: claude-opus-5-6
      mcp_servers:
        - type: url
          name: github
          url: https://mcp.example.com/github
      tools:
        - type: agent_toolset_20260401
          default_config:
            permission_policy:
              type: auto
          configs:
            - name: bash
              permission_policy:
                type: always_ask
        - type: mcp_toolset
          mcp_server_name: github
          default_config:
            permission_policy:
              type: auto
      ---
      ```
    </File>
  </CodeGroupItem>

  ```python Python
  agent = client.beta.agents.create(
      name="Ops Agent",
      model="claude-opus-5-6",
      mcp_servers=[
          {"type": "url", "name": "github", "url": "https://mcp.example.com/github"},
      ],
      tools=[
          {
              "type": "agent_toolset_20260401",
              "default_config": {
                  "permission_policy": {"type": "auto"},
              },
              "configs": [
                  {"name": "bash", "permission_policy": {"type": "always_ask"}},
              ],
          },
          {
              "type": "mcp_toolset",
              "mcp_server_name": "github",
              "default_config": {
                  "permission_policy": {"type": "auto"},
              },
          },
      ],
  )
  ```

  ```typescript TypeScript
  const agent = await client.beta.agents.create({
    name: "Ops Agent",
    model: "claude-opus-5-6",
    mcp_servers: [{ type: "url", name: "github", url: "https://mcp.example.com/github" }],
    tools: [
      {
        type: "agent_toolset_20260401",
        default_config: {
          permission_policy: { type: "auto" }
        },
        configs: [{ name: "bash", permission_policy: { type: "always_ask" } }]
      },
      {
        type: "mcp_toolset",
        mcp_server_name: "github",
        default_config: {
          permission_policy: { type: "auto" }
        }
      }
    ]
  });
  ```

  ```csharp C#
  using Anthropic.Models.Beta.Agents;

  var agent = await client.Beta.Agents.Create(new()
  {
      Name = "Ops Agent",
      Model = BetaManagedAgentsModel.ClaudeOpus5_6,
      McpServers =
      [
          new()
          {
              Name = "github",
              Url = "https://mcp.example.com/github",
          },
      ],
      Tools =
      [
          new BetaManagedAgentsAgentToolset20260401Params
          {
              DefaultConfig = new()
              {
                  PermissionPolicy = new BetaManagedAgentsAutoPolicy(),
              },
              Configs =
              [
                  new BetaManagedAgentsBashToolConfigParams
                  {
                      PermissionPolicy = new BetaManagedAgentsAlwaysAskPolicy(),
                  },
              ],
          },
          new BetaManagedAgentsMcpToolsetParams
          {
              McpServerName = "github",
              DefaultConfig = new()
              {
                  PermissionPolicy = new BetaManagedAgentsAutoPolicy(),
              },
          },
      ],
  });
  ```

  ```go Go
  agent, err := client.Beta.Agents.New(ctx, anthropic.BetaAgentNewParams{
  	Name: "Ops Agent",
  	Model: anthropic.BetaManagedAgentsModelConfigParams{
  		ID: anthropic.BetaManagedAgentsModelClaudeOpus5_6,
  	},
  	MCPServers: []anthropic.BetaManagedAgentsURLMCPServerParams{{
  		Name: "github",
  		URL:  "https://mcp.example.com/github",
  	}},
  	Tools: []anthropic.BetaAgentNewParamsToolUnion{
  		{
  			OfAgentToolset20260401: &anthropic.BetaManagedAgentsAgentToolset20260401Params{
  				DefaultConfig: anthropic.BetaManagedAgentsAgentToolsetDefaultConfigParams{
  					PermissionPolicy: anthropic.BetaManagedAgentsAgentToolsetDefaultConfigParamsPermissionPolicyUnion{
  						OfAuto: &anthropic.BetaManagedAgentsAutoPolicyParam{},
  					},
  				},
  				Configs: []anthropic.BetaManagedAgentsAgentToolConfigParamsUnion{{
  					OfBash: &anthropic.BetaManagedAgentsBashToolConfigParams{
  						PermissionPolicy: anthropic.BetaManagedAgentsBashToolConfigParamsPermissionPolicyUnion{
  							OfAlwaysAsk: &anthropic.BetaManagedAgentsAlwaysAskPolicyParam{},
  						},
  					},
  				}},
  			},
  		},
  		{
  			OfMCPToolset: &anthropic.BetaManagedAgentsMCPToolsetParams{
  				MCPServerName: "github",
  				DefaultConfig: anthropic.BetaManagedAgentsMCPToolsetDefaultConfigParams{
  					PermissionPolicy: anthropic.BetaManagedAgentsMCPToolsetDefaultConfigParamsPermissionPolicyUnion{
  						OfAuto: &anthropic.BetaManagedAgentsAutoPolicyParam{},
  					},
  				},
  			},
  		},
  	},
  })
  if err != nil {
  	panic(err)
  }
  ```

  ```java Java
  import com.anthropic.models.beta.agents.*;

  var agent = client.beta().agents().create(
      AgentCreateParams.builder()
          .name("Ops Agent")
          .model(BetaManagedAgentsModel.CLAUDE_OPUS_5_6)
          .addMcpServer(
              BetaManagedAgentsUrlMcpServerParams.builder()
                  .name("github")
                  .url("https://mcp.example.com/github")
                  .build()
          )
          .addTool(
              BetaManagedAgentsAgentToolset20260401Params.builder()
                  .defaultConfig(
                      BetaManagedAgentsAgentToolsetDefaultConfigParams.builder()
                          .permissionPolicy(BetaManagedAgentsAutoPolicy.builder().build())
                          .build()
                  )
                  .addConfig(
                      BetaManagedAgentsBashToolConfigParams.builder()
                          .permissionPolicy(BetaManagedAgentsAlwaysAskPolicy.builder().build())
                          .build()
                  )
                  .build()
          )
          .addTool(
              BetaManagedAgentsMcpToolsetParams.builder()
                  .mcpServerName("github")
                  .defaultConfig(
                      BetaManagedAgentsMcpToolsetDefaultConfigParams.builder()
                          .permissionPolicy(BetaManagedAgentsAutoPolicy.builder().build())
                          .build()
                  )
                  .build()
          )
          .build()
  );
  ```

  ```php PHP
  use Anthropic\Beta\Agents\BetaManagedAgentsAgentToolset20260401Params;
  use Anthropic\Beta\Agents\BetaManagedAgentsAgentToolsetDefaultConfigParams;
  use Anthropic\Beta\Agents\BetaManagedAgentsAlwaysAskPolicy;
  use Anthropic\Beta\Agents\BetaManagedAgentsAutoPolicy;
  use Anthropic\Beta\Agents\BetaManagedAgentsBashToolConfigParams;
  use Anthropic\Beta\Agents\BetaManagedAgentsMCPToolsetDefaultConfigParams;
  use Anthropic\Beta\Agents\BetaManagedAgentsMCPToolsetParams;
  use Anthropic\Beta\Agents\BetaManagedAgentsURLMCPServerParams;

  $agent = $client->beta->agents->create(
      name: 'Ops Agent',
      model: 'claude-opus-5-6',
      mcpServers: [
          BetaManagedAgentsURLMCPServerParams::with(
              name: 'github',
              url: 'https://mcp.example.com/github',
          ),
      ],
      tools: [
          BetaManagedAgentsAgentToolset20260401Params::with(
              defaultConfig: BetaManagedAgentsAgentToolsetDefaultConfigParams::with(
                  permissionPolicy: BetaManagedAgentsAutoPolicy::with(),
              ),
              configs: [
                  BetaManagedAgentsBashToolConfigParams::with(
                      permissionPolicy: BetaManagedAgentsAlwaysAskPolicy::with(),
                  ),
              ],
          ),
          BetaManagedAgentsMCPToolsetParams::with(
              mcpServerName: 'github',
              defaultConfig: BetaManagedAgentsMCPToolsetDefaultConfigParams::with(
                  permissionPolicy: BetaManagedAgentsAutoPolicy::with(),
              ),
          ),
      ],
  );
  ```

  ```ruby Ruby
  agent = client.beta.agents.create(
    name: "Ops Agent",
    model: "claude-opus-5-6",
    mcp_servers: [
      {type: "url", name: "github", url: "https://mcp.example.com/github"}
    ],
    tools: [
      {
        type: "agent_toolset_20260401",
        default_config: {
          permission_policy: {type: "auto"}
        },
        configs: [
          {name: "bash", permission_policy: {type: "always_ask"}}
        ]
      },
      {
        type: "mcp_toolset",
        mcp_server_name: "github",
        default_config: {
          permission_policy: {type: "auto"}
        }
      }
    ]
  )
  ```

  ```rust Rust
  use anthropic::{
      Client,
      types::beta::agents::{
          AgentCreateParams, BetaManagedAgentsAgentToolset20260401Params,
          BetaManagedAgentsAgentToolsetDefaultConfigParams, BetaManagedAgentsBashToolConfigParams,
          BetaManagedAgentsMcpToolsetDefaultConfigParams, BetaManagedAgentsMcpToolsetParams,
          BetaManagedAgentsModel, BetaManagedAgentsPermissionPolicy,
          BetaManagedAgentsUrlMcpServerParams,
      },
  };

  #[tokio::main]
  async fn main() -> anthropic::Result<()> {
      let client = Client::from_env()?;

      let server = BetaManagedAgentsUrlMcpServerParams::builder()
          .name("github")
          .url("https://mcp.example.com/github")
          .build();

      let defaults = BetaManagedAgentsAgentToolsetDefaultConfigParams::new()
          .permission_policy(BetaManagedAgentsPermissionPolicy::auto());
      let bash = BetaManagedAgentsBashToolConfigParams::new()
          .permission_policy(BetaManagedAgentsPermissionPolicy::always_ask());
      let toolset = BetaManagedAgentsAgentToolset20260401Params::new()
          .default_config(defaults)
          .add_config(bash);

      let mcp_defaults = BetaManagedAgentsMcpToolsetDefaultConfigParams::new()
          .permission_policy(BetaManagedAgentsPermissionPolicy::auto());
      let mcp_toolset = BetaManagedAgentsMcpToolsetParams::new("github").default_config(mcp_defaults);

      let params = AgentCreateParams::builder()
          .name("Ops Agent")
          .model(BetaManagedAgentsModel::ClaudeOpus5_6)
          .add_mcp_server(server)
          .add_tool(toolset)
          .add_tool(mcp_toolset)
          .build();
      let agent = client.beta().agents().create(params).await?;
      Ok(())
  }
  ```

  ```hcl Terraform
  resource "anthropic_beta_agent" "ops_agent" {
    name  = "Ops Agent"
    model = { id = "claude-opus-5-6" }
    mcp_servers = [
      { url = { name = "github", url = "https://mcp.example.com/github" } },
    ]
    tools = [
      {
        agent_toolset_20260401 = {
          default_config = {
            permission_policy = { auto = {} }
          }
          configs = [
            { bash = { permission_policy = { always_ask = {} } } },
          ]
        }
      },
      {
        mcp_toolset = {
          mcp_server_name = "github"
          default_config = {
            permission_policy = { auto = {} }
          }
        }
      },
    ]
  }
  ```
</CodeGroup>

What you post in `user.message` events counts as your intent, and it can lead the server to allow a call it would otherwise deny. The server doesn’t count a tool result, a fetched webpage, an MCP server’s response, or a message between [session threads](https://platform.claude.com/docs/en/managed-agents/session-threads#tool-permissions-and-custom-tools) as your intent. The server can still read them as part of the session, and what they say can influence a later decision. The server evaluates some calls as high-risk no matter who asks.

Untrusted end-user input that you relay in `user.message` events also counts as your intent, so it can lead the server to allow a call. Configure `always_ask` on the tools you would not let that end user run without review.

If a `user.message` event sets a condition for a call, a tool result can still count as evidence that the condition is met. A false result can lead the server to allow the call.

<Warning>
  `auto` is not a human checkpoint. No person reviews a call that the server allows, and its effects might not be reversible. If a person must review a tool’s calls before they run, configure `always_ask` on that tool. See [Approve risky actions](https://platform.claude.com/docs/en/managed-agents/secure-deployment#approve-risky-actions).
</Warning>

## See how each call was evaluated

Under any permission policy, each `agent.tool_use`, `agent.mcp_tool_use`, and `agent.custom_tool_use` event records the call’s permission check in two fields:

* **`evaluated_permission` (java, php: `evaluatedPermission`; csharp, go: `EvaluatedPermission`):** The outcome, which is `"allow"`, `"ask"`, or `"deny"`.
* **`evaluation` (csharp, go: `Evaluation`):** An object whose `type` (csharp, go: `Type`) names the policy that produced the outcome. Under `auto`, it also records the server’s determination plus a `reason_code` (java, php: `reasonCode`; csharp, go: `ReasonCode`) when the outcome is `ask` or `deny`.

For example, when `bash` is under `auto` and the server evaluates a call as high-risk, the denied call appears on the event stream as follows:

```json
{
  "type": "agent.tool_use",
  "id": "sevt_01pqr...",
  "name": "bash",
  "input": {
    "command": "rm -rf /workspace/reports"
  },
  "evaluated_permission": "deny",
  "evaluation": {
    "type": "auto",
    "evaluated_permission": {
      "type": "deny",
      "reason_code": "high_risk"
    }
  },
  "processed_at": "2026-03-25T14:05:12Z"
}
```

The `evaluation` object takes one of the forms in the following table.

| `evaluation` | Top-level `evaluated_permission` | Meaning |
| ----- | ----- | ----- |
| `{"type": "always_allow"}` | `"allow"` | The resolved policy is `always_allow`, so it allowed the call. |
| `{"type": "always_ask"}` | `"ask"` | The resolved policy is `always_ask`, so the call paused for your approval. |
| `{"type": "auto", "evaluated_permission": {"type": "allow"}}` | `"allow"` | Under `auto`, the server allowed the call. |
| `{"type": "auto", "evaluated_permission": {"type": "ask", "reason_code": "indeterminate"}}` | `"ask"` | Under `auto`, the server reached no determination, so the call paused for your approval. |
| `{"type": "auto", "evaluated_permission": {"type": "deny", "reason_code": "high_risk"}}` | `"deny"` | Under `auto`, the server evaluated the call as high-risk and denied it. |
| `{"type": "auto", "evaluated_permission": {"type": "deny", "reason_code": "indeterminate"}}` | `"deny"` | Under `auto`, the server denied the call without a determination, such as when the organization is out of credits or at a spend limit. |

When `evaluation.type` is `"auto"`, its nested `evaluated_permission.type` repeats the event’s top-level `evaluated_permission`, so you can read the outcome from either field. A `reason_code` is a value for your client to branch on and keep in audit records, not text to display to end users.

`evaluation` is absent in two cases. When the agent names a tool that is not enabled in the session, the server denies the call without evaluating a policy: the event carries `evaluated_permission: "deny"` and no `evaluation`. Events recorded before `evaluation` was introduced also omit it: read those as `always_allow` when `evaluated_permission` is `"allow"` and as `always_ask` when it is `"ask"`. In a session with async tools, see [How scripts run](https://platform.claude.com/docs/en/managed-agents/async-tools-rules#how-scripts-run) for which calls to a tool that is not enabled have an event.

On [Amazon Bedrock](https://platform.claude.com/docs/en/managed-agents/amazon-bedrock#permission-policy-defaults), an `agent.custom_tool_use` event has `evaluated_permission` (java, php: `evaluatedPermission`; csharp, go: `EvaluatedPermission`) only if one of the agent’s custom tools sets a `permission_policy` (java, php: `permissionPolicy`; csharp, go: `PermissionPolicy`).

Write your client to tolerate a `type` (csharp, go: `Type`) in `evaluation` (csharp, go: `Evaluation`) or a `reason_code` (java, php: `reasonCode`; csharp, go: `ReasonCode`) it does not recognize.

## Respond to confirmation requests

A tool call evaluates to `ask` under an `always_ask` policy, or under `auto` when the server reaches no determination. When that occurs:

1. The session emits an `agent.tool_use`, `agent.mcp_tool_use`, or `agent.custom_tool_use` event.
2. Send a `user.tool_confirmation` for each call whose `evaluated_permission` (java, php: `evaluatedPermission`; csharp, go: `EvaluatedPermission`) is `"ask"`, passing the event ID in the `tool_use_id` (java: `toolUseId`; php: `toolUseID`; csharp, go: `ToolUseID`) parameter. Set `result` (csharp, go: `Result`) to `"allow"` or `"deny"`. Use `deny_message` (java, php: `denyMessage`; csharp, go: `DenyMessage`) to explain a denial. You can send several confirmations in a single `events` request.
3. Allowed tools run, and your application runs allowed custom tools and sends their results. Denied tools do not run, and the agent receives a tool result saying the call was rejected, including your `deny_message` (java, php: `denyMessage`; csharp, go: `DenyMessage`). Once you resolve all blocking calls, the session continues.

If a call is still waiting when the session has nothing else to do, the session emits a `session.status_idle` event whose `stop_reason.type` is `requires_action`. Its `stop_reason.event_ids` lists the calls still waiting on you, including custom tool calls that need a [custom tool result](https://platform.claude.com/docs/en/managed-agents/events-and-streaming#return-a-custom-tool-result).

For example, a `bash` call paused under an `always_ask` policy appears on the stream as follows:

```json
{
  "type": "agent.tool_use",
  "id": "sevt_01def...",
  "name": "bash",
  "input": {
    "command": "pip install -r requirements.txt"
  },
  "evaluated_permission": "ask",
  "evaluation": {
    "type": "always_ask"
  },
  "processed_at": "2026-03-25T14:01:45Z"
}
```

If you send a `user.tool_confirmation` for an event whose `evaluated_permission` (java, php: `evaluatedPermission`; csharp, go: `EvaluatedPermission`) is not `ask`, the API rejects it with a 400 error. That includes calls the server denied under `auto`: your client cannot override them.

To answer interactively instead, use `ant beta:sessions connect`, which shows the waiting call and sends this event when you allow or deny it. See [Connect to a Managed Agents session from your terminal](https://platform.claude.com/docs/en/cli-sdks-libraries/cli/sessions-connect#follow-and-steer-the-session).

In a session with async tools, the agent’s other work can continue while a call waits for confirmation. A call that you allow can start while an earlier call still waits. The `session.status_idle` event might never come. When the call’s tool-use event arrives, answer the call with that event’s ID. See [how approvals work with async tools](https://platform.claude.com/docs/en/managed-agents/async-tools-safety#approvals-hold-one-call).

In the following examples, the tool-use event IDs come from the `stop_reason.event_ids` array of the `session.status_idle` event for calls whose `evaluated_permission` (java, php: `evaluatedPermission`; csharp, go: `EvaluatedPermission`) is `ask`. Learn more about [receiving events](https://platform.claude.com/docs/en/managed-agents/events-and-streaming#stream-events) in the Session event stream guide, or [subscribe to webhooks](https://platform.claude.com/docs/en/managed-agents/webhooks) to receive a notification when a session pauses for input.

<CodeGroup>
  ```bash cURL
  # Allow the tool to run
  curl -fsSL https://api.anthropic.com/v1/sessions/sesn_011CZkZAtmR3yMPDzynEDxu7/events \
    -H "x-api-key: $ANTHROPIC_API_KEY" \
    -H "anthropic-version: 2026-10-21" \
    -H "anthropic-beta: managed-agents-2026-04-01" \
    -H "content-type: application/json" \
    -d '{
      "events": [
        {
          "type": "user.tool_confirmation",
          "tool_use_id": "sevt_011CZkZbMpR8aS3Wtv5Yq2Ln",
          "result": "allow"
        }
      ]
    }'

  # Deny another call with an explanation
  curl -fsSL https://api.anthropic.com/v1/sessions/sesn_011CZkZAtmR3yMPDzynEDxu7/events \
    -H "x-api-key: $ANTHROPIC_API_KEY" \
    -H "anthropic-version: 2026-10-21" \
    -H "anthropic-beta: managed-agents-2026-04-01" \
    -H "content-type: application/json" \
    -d '{
      "events": [
        {
          "type": "user.tool_confirmation",
          "tool_use_id": "sevt_011CZkZcNqT9bT4Xuw6Zr3Mo",
          "result": "deny",
          "deny_message": "Do not create issues in the production project. Use the staging project."
        }
      ]
    }'
  ```

  ```bash CLI
  # Allow the tool to run
  ant beta:sessions:events send \
    --session-id sesn_011CZkZAtmR3yMPDzynEDxu7 \
    --event '{type: user.tool_confirmation, tool_use_id: sevt_011CZkZbMpR8aS3Wtv5Yq2Ln, result: allow}'

  # Deny another call with an explanation
  ant beta:sessions:events send \
    --session-id sesn_011CZkZAtmR3yMPDzynEDxu7 \
    --event '{type: user.tool_confirmation, tool_use_id: sevt_011CZkZcNqT9bT4Xuw6Zr3Mo, result: deny, deny_message: "Do not create issues in the production project. Use the staging project."}'
  ```

  ```python Python
  # Allow the tool to run
  client.beta.sessions.events.send(
      "sesn_011CZkZAtmR3yMPDzynEDxu7",
      events=[
          {
              "type": "user.tool_confirmation",
              "tool_use_id": "sevt_011CZkZbMpR8aS3Wtv5Yq2Ln",
              "result": "allow",
          },
      ],
  )

  # Deny another call with an explanation
  client.beta.sessions.events.send(
      "sesn_011CZkZAtmR3yMPDzynEDxu7",
      events=[
          {
              "type": "user.tool_confirmation",
              "tool_use_id": "sevt_011CZkZcNqT9bT4Xuw6Zr3Mo",
              "result": "deny",
              "deny_message": "Do not create issues in the production project. Use the staging project.",
          },
      ],
  )
  ```

  ```typescript TypeScript
  // Allow the tool to run
  await client.beta.sessions.events.send("sesn_011CZkZAtmR3yMPDzynEDxu7", {
    events: [
      {
        type: "user.tool_confirmation",
        tool_use_id: "sevt_011CZkZbMpR8aS3Wtv5Yq2Ln",
        result: "allow"
      }
    ]
  });

  // Deny another call with an explanation
  await client.beta.sessions.events.send("sesn_011CZkZAtmR3yMPDzynEDxu7", {
    events: [
      {
        type: "user.tool_confirmation",
        tool_use_id: "sevt_011CZkZcNqT9bT4Xuw6Zr3Mo",
        result: "deny",
        deny_message: "Do not create issues in the production project. Use the staging project."
      }
    ]
  });
  ```

  ```csharp C#
  using Anthropic.Models.Beta.Sessions.Events;

  // Allow the tool to run
  await client.Beta.Sessions.Events.Send("sesn_011CZkZAtmR3yMPDzynEDxu7", new()
  {
      Events =
      [
          new BetaManagedAgentsUserToolConfirmationEventParams
          {
              ToolUseID = "sevt_011CZkZbMpR8aS3Wtv5Yq2Ln",
              Result = "allow",
          },
      ],
  });

  // Deny another call with an explanation
  await client.Beta.Sessions.Events.Send("sesn_011CZkZAtmR3yMPDzynEDxu7", new()
  {
      Events =
      [
          new BetaManagedAgentsUserToolConfirmationEventParams
          {
              ToolUseID = "sevt_011CZkZcNqT9bT4Xuw6Zr3Mo",
              Result = "deny",
              DenyMessage = "Do not create issues in the production project. Use the staging project.",
          },
      ],
  });
  ```

  ```go Go
  // Allow the tool to run
  _, err := client.Beta.Sessions.Events.Send(ctx, "sesn_011CZkZAtmR3yMPDzynEDxu7", anthropic.BetaSessionEventSendParams{
  	Events: []anthropic.BetaManagedAgentsEventParamsUnion{{
  		OfUserToolConfirmation: &anthropic.BetaManagedAgentsUserToolConfirmationEventParams{
  			ToolUseID: "sevt_011CZkZbMpR8aS3Wtv5Yq2Ln",
  			Result:    anthropic.BetaManagedAgentsUserToolConfirmationEventParamsResultAllow,
  		},
  	}},
  })
  if err != nil {
  	panic(err)
  }

  // Deny another call with an explanation
  _, err = client.Beta.Sessions.Events.Send(ctx, "sesn_011CZkZAtmR3yMPDzynEDxu7", anthropic.BetaSessionEventSendParams{
  	Events: []anthropic.BetaManagedAgentsEventParamsUnion{{
  		OfUserToolConfirmation: &anthropic.BetaManagedAgentsUserToolConfirmationEventParams{
  			ToolUseID:   "sevt_011CZkZcNqT9bT4Xuw6Zr3Mo",
  			Result:      anthropic.BetaManagedAgentsUserToolConfirmationEventParamsResultDeny,
  			DenyMessage: anthropic.String("Do not create issues in the production project. Use the staging project."),
  		},
  	}},
  })
  if err != nil {
  	panic(err)
  }
  ```

  ```java Java
  import com.anthropic.models.beta.sessions.events.BetaManagedAgentsUserToolConfirmationEventParams;
  import com.anthropic.models.beta.sessions.events.EventSendParams;

  // Allow the tool to run
  client.beta().sessions().events().send(
      "sesn_011CZkZAtmR3yMPDzynEDxu7",
      EventSendParams.builder()
          .addEvent(
              BetaManagedAgentsUserToolConfirmationEventParams.builder()
                  .toolUseId("sevt_011CZkZbMpR8aS3Wtv5Yq2Ln")
                  .result(BetaManagedAgentsUserToolConfirmationEventParams.Result.ALLOW)
                  .build()
          )
          .build()
  );

  // Deny another call with an explanation
  client.beta().sessions().events().send(
      "sesn_011CZkZAtmR3yMPDzynEDxu7",
      EventSendParams.builder()
          .addEvent(
              BetaManagedAgentsUserToolConfirmationEventParams.builder()
                  .toolUseId("sevt_011CZkZcNqT9bT4Xuw6Zr3Mo")
                  .result(BetaManagedAgentsUserToolConfirmationEventParams.Result.DENY)
                  .denyMessage("Do not create issues in the production project. Use the staging project.")
                  .build()
          )
          .build()
  );
  ```

  ```php PHP
  use Anthropic\Beta\Sessions\Events\ManagedAgentsUserToolConfirmationEventParams;

  // Allow the tool to run
  $client->beta->sessions->events->send(
      'sesn_011CZkZAtmR3yMPDzynEDxu7',
      events: [
          ManagedAgentsUserToolConfirmationEventParams::with(
              toolUseID: 'sevt_011CZkZbMpR8aS3Wtv5Yq2Ln',
              result: 'allow',
          ),
      ],
  );

  // Deny another call with an explanation
  $client->beta->sessions->events->send(
      'sesn_011CZkZAtmR3yMPDzynEDxu7',
      events: [
          ManagedAgentsUserToolConfirmationEventParams::with(
              toolUseID: 'sevt_011CZkZcNqT9bT4Xuw6Zr3Mo',
              result: 'deny',
              denyMessage: 'Do not create issues in the production project. Use the staging project.',
          ),
      ],
  );
  ```

  ```ruby Ruby
  # Allow the tool to run
  client.beta.sessions.events.send_(
    "sesn_011CZkZAtmR3yMPDzynEDxu7",
    events: [
      {
        type: "user.tool_confirmation",
        tool_use_id: "sevt_011CZkZbMpR8aS3Wtv5Yq2Ln",
        result: "allow"
      }
    ]
  )

  # Deny another call with an explanation
  client.beta.sessions.events.send_(
    "sesn_011CZkZAtmR3yMPDzynEDxu7",
    events: [
      {
        type: "user.tool_confirmation",
        tool_use_id: "sevt_011CZkZcNqT9bT4Xuw6Zr3Mo",
        result: "deny",
        deny_message: "Do not create issues in the production project. Use the staging project."
      }
    ]
  )
  ```

  ```rust Rust
  use anthropic::{
      Client,
      types::beta::sessions::events::{
          BetaManagedAgentsUserToolConfirmationEventParams,
          BetaManagedAgentsUserToolConfirmationResult, EventSendParams,
      },
  };

  #[tokio::main]
  async fn main() -> anthropic::Result<()> {
      let client = Client::from_env()?;

      // Allow the tool to run
      let allow = BetaManagedAgentsUserToolConfirmationEventParams::builder()
          .tool_use_id("sevt_011CZkZbMpR8aS3Wtv5Yq2Ln")
          .result(BetaManagedAgentsUserToolConfirmationResult::Allow)
          .build();
      let params = EventSendParams::builder()
          .session_id("sesn_011CZkZAtmR3yMPDzynEDxu7")
          .add_event(allow)
          .build();
      client.beta().sessions().events().send(params).await?;

      // Deny another call with an explanation
      let deny = BetaManagedAgentsUserToolConfirmationEventParams::builder()
          .tool_use_id("sevt_011CZkZcNqT9bT4Xuw6Zr3Mo")
          .result(BetaManagedAgentsUserToolConfirmationResult::Deny)
          .deny_message("Do not create issues in the production project. Use the staging project.")
          .build();
      let params = EventSendParams::builder()
          .session_id("sesn_011CZkZAtmR3yMPDzynEDxu7")
          .add_event(deny)
          .build();
      client.beta().sessions().events().send(params).await?;
      Ok(())
  }
  ```
</CodeGroup>

## Custom tools

Before you set a policy on a custom tool, make sure your application acts on each call’s outcome. Otherwise, it can run denied calls or calls that are waiting for approval. Older tool runners and environment workers can run denied calls too, so update to the latest SDK version first.

To set the policy, add `permission_policy` (java, php: `permissionPolicy`; csharp, go: `PermissionPolicy`) to the [custom tool definition](https://platform.claude.com/docs/en/managed-agents/tools#custom-tools). With `auto`, the server relies on the tool’s name and description, so describe what the tool changes.

The following example sets `auto` on a tool that adds a note to a support ticket:

<CodeGroup defaultLanguage="CLI">
  ```bash cURL
  curl -fsSL https://api.anthropic.com/v1/agents \
    -H "x-api-key: $ANTHROPIC_API_KEY" \
    -H "anthropic-version: 2026-10-21" \
    -H "anthropic-beta: managed-agents-2026-04-01" \
    -H "content-type: application/json" \
    -d '{
      "name": "Support Agent",
      "model": "claude-opus-5-6",
      "tools": [
        {
          "type": "custom",
          "name": "add_ticket_note",
          "description": "Add an internal note to one support ticket and return the note ID.",
          "input_schema": {
            "type": "object",
            "properties": {
              "ticket_id": {"type": "string", "description": "The ticket ID"},
              "note": {"type": "string", "description": "The text of the note"}
            },
            "required": ["ticket_id", "note"]
          },
          "permission_policy": {"type": "auto"}
        }
      ]
    }'
  ```

  <CodeGroupItem>
    ```bash CLI
    ant apply agent.md
    ```

    <File filename="agent.md">
      ```markdown
      ---
      name: Support Agent
      model: claude-opus-5-6
      tools:
        - type: custom
          name: add_ticket_note
          description: Add an internal note to one support ticket and return the note ID.
          input_schema:
            type: object
            properties:
              ticket_id:
                type: string
                description: The ticket ID
              note:
                type: string
                description: The text of the note
            required:
              - ticket_id
              - note
          permission_policy:
            type: auto
      ---
      ```
    </File>
  </CodeGroupItem>

  ```python Python
  agent = client.beta.agents.create(
      name="Support Agent",
      model="claude-opus-5-6",
      tools=[
          {
              "type": "custom",
              "name": "add_ticket_note",
              "description": "Add an internal note to one support ticket and return the note ID.",
              "input_schema": {
                  "type": "object",
                  "properties": {
                      "ticket_id": {"type": "string", "description": "The ticket ID"},
                      "note": {"type": "string", "description": "The text of the note"},
                  },
                  "required": ["ticket_id", "note"],
              },
              "permission_policy": {"type": "auto"},
          },
      ],
  )
  ```

  ```typescript TypeScript
  const agent = await client.beta.agents.create({
    name: "Support Agent",
    model: "claude-opus-5-6",
    tools: [
      {
        type: "custom",
        name: "add_ticket_note",
        description: "Add an internal note to one support ticket and return the note ID.",
        input_schema: {
          type: "object",
          properties: {
            ticket_id: { type: "string", description: "The ticket ID" },
            note: { type: "string", description: "The text of the note" }
          },
          required: ["ticket_id", "note"]
        },
        permission_policy: { type: "auto" }
      }
    ]
  });
  ```

  ```csharp C#
  using System.Collections.Generic;
  using System.Text.Json;
  using Anthropic.Models.Beta.Agents;

  var agent = await client.Beta.Agents.Create(new()
  {
      Name = "Support Agent",
      Model = BetaManagedAgentsModel.ClaudeOpus5_6,
      Tools =
      [
          new BetaManagedAgentsCustomToolParams
          {
              Name = "add_ticket_note",
              Description = "Add an internal note to one support ticket and return the note ID.",
              InputSchema = new()
              {
                  Properties = new Dictionary<string, JsonElement>
                  {
                      ["ticket_id"] = JsonSerializer.SerializeToElement(
                          new { type = "string", description = "The ticket ID" }
                      ),
                      ["note"] = JsonSerializer.SerializeToElement(
                          new { type = "string", description = "The text of the note" }
                      ),
                  },
                  Required = ["ticket_id", "note"],
              },
              PermissionPolicy = new BetaManagedAgentsAutoPolicy(),
          },
      ],
  });
  ```

  ```go Go
  agent, err := client.Beta.Agents.New(ctx, anthropic.BetaAgentNewParams{
  	Name: "Support Agent",
  	Model: anthropic.BetaManagedAgentsModelConfigParams{
  		ID: anthropic.BetaManagedAgentsModelClaudeOpus5_6,
  	},
  	Tools: []anthropic.BetaAgentNewParamsToolUnion{{
  		OfCustom: &anthropic.BetaManagedAgentsCustomToolParams{
  			Name:        "add_ticket_note",
  			Description: "Add an internal note to one support ticket and return the note ID.",
  			InputSchema: anthropic.BetaManagedAgentsCustomToolInputSchemaParam{
  				Properties: map[string]any{
  					"ticket_id": map[string]any{
  						"type":        "string",
  						"description": "The ticket ID",
  					},
  					"note": map[string]any{
  						"type":        "string",
  						"description": "The text of the note",
  					},
  				},
  				Required: []string{"ticket_id", "note"},
  			},
  			PermissionPolicy: anthropic.BetaManagedAgentsCustomToolParamsPermissionPolicyUnion{
  				OfAuto: &anthropic.BetaManagedAgentsAutoPolicyParam{},
  			},
  		},
  	}},
  })
  if err != nil {
  	panic(err)
  }
  ```

  ```java Java
  import com.anthropic.core.JsonValue;
  import com.anthropic.models.beta.agents.*;
  import java.util.Map;

  void main() {
      // ...
      var agent = client.beta().agents().create(
          AgentCreateParams.builder()
              .name("Support Agent")
              .model(BetaManagedAgentsModel.CLAUDE_OPUS_5_6)
              .addTool(
                  BetaManagedAgentsCustomToolParams.builder()
                      .name("add_ticket_note")
                      .description("Add an internal note to one support ticket and return the note ID.")
                      .inputSchema(
                          BetaManagedAgentsCustomToolInputSchema.builder()
                              .properties(
                                  BetaManagedAgentsCustomToolInputSchema.Properties.builder()
                                      .putAdditionalProperty(
                                          "ticket_id",
                                          JsonValue.from(Map.of("type", "string", "description", "The ticket ID"))
                                      )
                                      .putAdditionalProperty(
                                          "note",
                                          JsonValue.from(Map.of("type", "string", "description", "The text of the note"))
                                      )
                                      .build()
                              )
                              .addRequired("ticket_id")
                              .addRequired("note")
                              .build()
                      )
                      .permissionPolicy(BetaManagedAgentsAutoPolicy.builder().build())
                      .build()
              )
              .build()
      );
  }
  ```

  ```php PHP
  use Anthropic\Beta\Agents\BetaManagedAgentsAutoPolicy;
  use Anthropic\Beta\Agents\BetaManagedAgentsCustomToolInputSchema;
  use Anthropic\Beta\Agents\BetaManagedAgentsCustomToolParams;
  use Anthropic\Beta\Agents\BetaManagedAgentsModel;

  $agent = $client->beta->agents->create(
      name: 'Support Agent',
      model: BetaManagedAgentsModel::CLAUDE_OPUS_5_6,
      tools: [
          BetaManagedAgentsCustomToolParams::with(
              name: 'add_ticket_note',
              description: 'Add an internal note to one support ticket and return the note ID.',
              inputSchema: BetaManagedAgentsCustomToolInputSchema::with(
                  properties: [
                      'ticket_id' => ['type' => 'string', 'description' => 'The ticket ID'],
                      'note' => ['type' => 'string', 'description' => 'The text of the note'],
                  ],
                  required: ['ticket_id', 'note'],
              ),
              permissionPolicy: BetaManagedAgentsAutoPolicy::with(),
          ),
      ],
  );
  ```

  ```ruby Ruby
  agent = client.beta.agents.create(
    name: "Support Agent",
    model: Anthropic::Beta::BetaManagedAgentsModel::CLAUDE_OPUS_5_6,
    tools: [
      {
        type: "custom",
        name: "add_ticket_note",
        description: "Add an internal note to one support ticket and return the note ID.",
        input_schema: {
          type: "object",
          properties: {
            ticket_id: { type: "string", description: "The ticket ID" },
            note: { type: "string", description: "The text of the note" }
          },
          required: ["ticket_id", "note"]
        },
        permission_policy: { type: "auto" }
      }
    ]
  )
  ```

  ```rust Rust
  use anthropic::{
      Client,
      types::beta::agents::{
          AgentCreateParams, BetaManagedAgentsCustomToolInputSchema,
          BetaManagedAgentsCustomToolParams, BetaManagedAgentsModel,
          BetaManagedAgentsPermissionPolicy,
      },
  };
  use serde_json::json;

  #[tokio::main]
  async fn main() -> anthropic::Result<()> {
      let client = Client::from_env()?;

      let schema = BetaManagedAgentsCustomToolInputSchema::try_from(json!({
          "type": "object",
          "properties": {
              "ticket_id": { "type": "string", "description": "The ticket ID" },
              "note": { "type": "string", "description": "The text of the note" },
          },
          "required": ["ticket_id", "note"],
      }))?;
      let tool = BetaManagedAgentsCustomToolParams::builder()
          .name("add_ticket_note")
          .description("Add an internal note to one support ticket and return the note ID.")
          .input_schema(schema)
          .permission_policy(BetaManagedAgentsPermissionPolicy::auto())
          .build();

      let params = AgentCreateParams::builder()
          .name("Support Agent")
          .model(BetaManagedAgentsModel::ClaudeOpus5_6)
          .add_tool(tool)
          .build();
      let agent = client.beta().agents().create(params).await?;
      Ok(())
  }
  ```
</CodeGroup>

### Act on the outcome of each call

In your application, check the [`evaluated_permission` (java, php: `evaluatedPermission`; csharp, go: `EvaluatedPermission`) value](https://platform.claude.com/docs/en/managed-agents/permission-policies#see-how-each-call-was-evaluated) on each call before you run it:

* **`allow`:** Run the tool and [send the result](https://platform.claude.com/docs/en/managed-agents/events-and-streaming#return-a-custom-tool-result).
* **`ask`:** [Approve or deny the call](https://platform.claude.com/docs/en/managed-agents/permission-policies#respond-to-confirmation-requests) first, and run it only if you approved it.
* **`deny`:** Skip the call. The agent receives a tool result saying the call was denied.

Skip any call that closed before you ran it, such as after an interrupt. See [Return a custom tool result](https://platform.claude.com/docs/en/managed-agents/events-and-streaming#return-a-custom-tool-result).

You can use the [tool runners](https://platform.claude.com/docs/en/managed-agents/self-hosted-sandboxes-reference#session-tool-runner) in Python SDK 2.16.0, TypeScript SDK 1.16.0, Go SDK 2.17.0, and later versions to handle this logic for you. [Environment workers](https://platform.claude.com/docs/en/managed-agents/self-hosted-sandboxes-reference#sdk-helpers) in those versions handle it too. Your application still sends the confirmation for an `ask` call.

## Next steps

<CardGroup cols={2}>
  <Card title="Skills" icon="books" href="https://platform.claude.com/docs/en/managed-agents/skills">
    Attach reusable, filesystem-based expertise to your agent for domain-specific workflows.
  </Card>

  <Card title="Session event stream" icon="lightning" href="https://platform.claude.com/docs/en/managed-agents/events-and-streaming">
    Send events, stream responses, and interrupt or redirect your session while it runs.
  </Card>
</CardGroup>

## Availability

Permission policies are in beta on every model.

### API support

* **[Managed Agents](https://platform.claude.com/docs/en/managed-agents/overview)**: Always on.

#### Claude API, [Claude Platform on AWS](https://platform.claude.com/docs/en/build-with-claude/claude-platform-on-aws), [Claude Models on Google Cloud (Anthropic managed)](https://platform.claude.com/docs/en/build-with-claude/claude-models-on-google-cloud/anthropic-managed)

| API | Status | Models |
| ----- | ----- | ----- |
| [Managed Agents](https://platform.claude.com/docs/en/managed-agents/overview) | Beta | [All models](https://platform.claude.com/docs/en/models/overview) |

#### [Amazon Bedrock](https://platform.claude.com/docs/en/build-with-claude/claude-in-amazon-bedrock)

| API | Status | Models |
| ----- | ----- | ----- |
| [Managed Agents](https://platform.claude.com/docs/en/managed-agents/overview) | Beta<sup>1</sup> | All models |

1. On Amazon Bedrock, an agent toolset or MCP toolset that a request sends with no permission policy gets `auto`, or `always_ask` where `auto` isn’t available. See [Permission policy defaults](https://platform.claude.com/docs/en/managed-agents/amazon-bedrock#permission-policy-defaults).

### Required beta headers

[Beta headers overview](https://platform.claude.com/docs/en/api/beta-headers)

Beta headers allow you to access experimental features and new model capabilities before they become part of the standard API.

* `managed-agents-2026-04-01`

### Data handling

[Data handling overview](https://platform.claude.com/docs/en/manage-claude/api-and-data-retention#feature-eligibility)

| Item | Zero data retention | HIPAA |
| ----- | ----- | ----- |
| Status | Not eligible | Not eligible |
| Details | Not eligible for ZDR, except for self-hosted Managed Agents under Legacy ZDR. Sessions are stateful resources; transcripts persist until you delete them. [Learn more](https://platform.claude.com/docs/en/managed-agents/self-hosted-data-and-access#how-long-data-is-kept) | Not eligible for HIPAA. Applies to all Managed Agents sub-features. |

Applicable endpoints:

* `/v1/agents`
* `/v1/sessions`
* `/v1/environments`