---
title: Restrict web search and web fetch domains
url: https://platform.claude.com/docs/en/managed-agents/tools-web-restrictions
description: Control which sites an agent's web search and web fetch tools can reach, cap fetched content, and localize search results.
featureMetadata:
  topic:
    title: Managed Agents
    url: https://platform.claude.com/docs/en/managed-agents/overview
  betaHeader: managed-agents-2026-04-01
  supportedModels:
    - claude-fable-5-2
    - claude-mythos-5-2
    - claude-fable-5-1
    - claude-mythos-5-1
    - claude-fable-5
    - claude-mythos-5
    - claude-mythos-preview
    - claude-opus-5-6
    - claude-opus-5-5
    - claude-opus-5
    - claude-sonnet-5-6
    - claude-sonnet-5-5
    - claude-sonnet-5
    - claude-haiku-5-5
    - claude-haiku-4-5-20251001
    - claude-opus-4-8
    - claude-opus-4-7
    - claude-opus-4-6
    - claude-sonnet-4-6
    - claude-opus-4-5-20251101
  supportedPlatforms:
    Claude API: stable
    Claude Platform on AWS: stable
    Claude Models on Google Cloud (Anthropic managed): stable
    Claude Models on Google Cloud (Google managed): stable
    Microsoft Foundry: stable
---

**API support**: Usage differs by product.

* **Messages API**: Set `allowed_domains` or `blocked_domains` on the `web_search` or `web_fetch` tool in the request.
* **Managed Agents**: Set the same fields on the agent toolset; each list holds at most 64 domains.

To control which sites the agent’s web tools can reach, set a domain list on the `web_search` and `web_fetch` entries of the [agent toolset](https://platform.claude.com/docs/en/managed-agents/tools#configuring-the-toolset). Each of these `configs` (csharp, go: `Configs`) entries takes one of two lists:

* **`allowed_domains` (java, php: `allowedDomains`; csharp, go: `AllowedDomains`):** The tool can reach only these hosts.
* **`blocked_domains` (java, php: `blockedDomains`; csharp, go: `BlockedDomains`):** The tool can never reach these hosts.

Each tool carries its own list, so `web_search` and `web_fetch` can have different restrictions.

<Note>
  `web_search` and `web_fetch` run on Anthropic’s servers, not in the sandbox. A cloud environment with `limited` [networking](https://platform.claude.com/docs/en/managed-agents/environments#networking) also applies its `allowed_hosts` (java, php: `allowedHosts`; csharp, go: `AllowedHosts`) to them; see [Set domain lists on an agent](https://platform.claude.com/docs/en/managed-agents/tools-web-restrictions#set-domain-lists-on-an-agent). `unrestricted` networking and self-hosted environments do not limit them. The per-tool lists restrict these tools further.
</Note>

Your organization’s web search settings on the [**Capabilities**](https://platform.claude.com/settings/capabilities) page of the Claude Console also apply to `web_search` in a session. If an administrator disables web search, `web_search` calls return an error result to the agent, and the session continues. If the organization restricts web search domains, the agent receives only the search results that both the organization’s domain restrictions and the agent’s per-tool lists allow.

Your organization’s web fetch settings on the same page also apply to `web_fetch` in a session. If an administrator turns off web fetch, `web_fetch` calls return an error result to the agent, and the session continues. If the organization sets allowed or blocked domains for web fetch, a URL must pass the organization’s list and the agent’s per-tool lists, and so must any URL a redirect leads to. A `web_fetch` call for a URL that any of them excludes also returns an error result to the agent.

## Set domain lists on an agent

The following example creates an agent that limits `web_search` to two sites and blocks one host for `web_fetch`. It also sets `user_location` (java, php: `userLocation`; csharp, go: `UserLocation`) and `max_content_tokens` (java, php: `maxContentTokens`; csharp, go: `MaxContentTokens`). [Settings](https://platform.claude.com/docs/en/managed-agents/tools-web-restrictions#settings) describes both.

<CodeGroup defaultLanguage="CLI">
  ```bash cURL
  curl -fsSL https://api.anthropic.com/v1/agents \
    -H "x-api-key: $ANTHROPIC_API_KEY" \
    -H "anthropic-version: 2026-10-21" \
    -H "anthropic-beta: managed-agents-2026-04-01" \
    -H "content-type: application/json" \
    -d '{
      "name": "Research Agent",
      "model": "claude-opus-5-6",
      "tools": [
        {
          "type": "agent_toolset_20260401",
          "configs": [
            {
              "type": "web_search",
              "name": "web_search",
              "allowed_domains": ["docs.example.com", "arxiv.org"],
              "user_location": {
                "type": "approximate",
                "country": "US",
                "timezone": "America/Los_Angeles"
              }
            },
            {
              "type": "web_fetch",
              "name": "web_fetch",
              "blocked_domains": ["ads.example.com"],
              "max_content_tokens": 50000
            }
          ]
        }
      ]
    }'
  ```

  <CodeGroupItem>
    ```bash CLI
    ant apply agent.md
    ```

    <File filename="agent.md">
      ```markdown
      ---
      name: Research Agent
      model: claude-opus-5-6
      tools:
        - type: agent_toolset_20260401
          configs:
            - type: web_search
              name: web_search
              allowed_domains: [docs.example.com, arxiv.org]
              user_location:
                type: approximate
                country: US
                timezone: America/Los_Angeles
            - type: web_fetch
              name: web_fetch
              blocked_domains: [ads.example.com]
              max_content_tokens: 50000
      ---
      ```
    </File>

    [`ant apply`](https://platform.claude.com/docs/en/cli-sdks-libraries/cli/apply) creates the agent and prints its ID.
  </CodeGroupItem>

  ```python Python
  client = Anthropic()

  agent = client.beta.agents.create(
      name="Research Agent",
      model="claude-opus-5-6",
      tools=[
          {
              "type": "agent_toolset_20260401",
              "configs": [
                  {
                      "name": "web_search",
                      "allowed_domains": ["docs.example.com", "arxiv.org"],
                      "user_location": {
                          "type": "approximate",
                          "country": "US",
                          "timezone": "America/Los_Angeles",
                      },
                  },
                  {
                      "name": "web_fetch",
                      "blocked_domains": ["ads.example.com"],
                      "max_content_tokens": 50_000,
                  },
              ],
          }
      ],
  )

  for tool in agent.tools:
      if tool.type == "agent_toolset_20260401":
          print(json.dumps([config.to_dict() for config in tool.configs], indent=2))
  ```

  ```typescript TypeScript
  const client = new Anthropic();

  const agent = await client.beta.agents.create({
    name: "Research Agent",
    model: "claude-opus-5-6",
    tools: [
      {
        type: "agent_toolset_20260401",
        configs: [
          {
            name: "web_search",
            allowed_domains: ["docs.example.com", "arxiv.org"],
            user_location: {
              type: "approximate",
              country: "US",
              timezone: "America/Los_Angeles"
            }
          },
          {
            name: "web_fetch",
            blocked_domains: ["ads.example.com"],
            max_content_tokens: 50_000
          }
        ]
      }
    ]
  });

  for (const tool of agent.tools) {
    if (tool.type === "agent_toolset_20260401") {
      console.log(JSON.stringify(tool.configs, null, 2));
    }
  }
  ```

  ```csharp C#
  using Anthropic.Models.Beta.Agents;

  AnthropicClient client = new();

  var agent = await client.Beta.Agents.Create(new()
  {
      Name = "Research Agent",
      Model = BetaManagedAgentsModel.ClaudeOpus5_6,
      Tools =
      [
          new BetaManagedAgentsAgentToolset20260401Params
          {
              Configs =
              [
                  new BetaManagedAgentsWebSearchToolConfigParams
                  {
                      AllowedDomains = ["docs.example.com", "arxiv.org"],
                      UserLocation = new()
                      {
                          Country = "US",
                          Timezone = "America/Los_Angeles",
                      },
                  },
                  new BetaManagedAgentsWebFetchToolConfigParams
                  {
                      BlockedDomains = ["ads.example.com"],
                      MaxContentTokens = 50_000,
                  },
              ],
          },
      ],
  });

  JsonSerializerOptions jsonOptions = new() { WriteIndented = true };
  foreach (var tool in agent.Tools)
  {
      if (tool.TryPickBetaManagedAgentsAgentToolset20260401(out var toolset))
      {
          Console.WriteLine(JsonSerializer.Serialize(toolset.Configs, jsonOptions));
      }
  }
  ```

  ```go Go
  client := anthropic.NewClient()
  ctx := context.Background()

  agent, err := client.Beta.Agents.New(ctx, anthropic.BetaAgentNewParams{
  	Name: "Research Agent",
  	Model: anthropic.BetaManagedAgentsModelConfigParams{
  		ID: anthropic.BetaManagedAgentsModelClaudeOpus5_6,
  	},
  	Tools: []anthropic.BetaAgentNewParamsToolUnion{{
  		OfAgentToolset20260401: &anthropic.BetaManagedAgentsAgentToolset20260401Params{
  			Configs: []anthropic.BetaManagedAgentsAgentToolConfigParamsUnion{
  				{OfWebSearch: &anthropic.BetaManagedAgentsWebSearchToolConfigParams{
  					AllowedDomains: []string{"docs.example.com", "arxiv.org"},
  					UserLocation: anthropic.BetaManagedAgentsUserLocationParam{
  						Country:  anthropic.String("US"),
  						Timezone: anthropic.String("America/Los_Angeles"),
  					},
  				}},
  				{OfWebFetch: &anthropic.BetaManagedAgentsWebFetchToolConfigParams{
  					BlockedDomains:   []string{"ads.example.com"},
  					MaxContentTokens: anthropic.Int(50000),
  				}},
  			},
  		},
  	}},
  })
  if err != nil {
  	panic(err)
  }

  for _, tool := range agent.Tools {
  	switch toolset := tool.AsAny().(type) {
  	case anthropic.BetaManagedAgentsAgentToolset20260401:
  		configs := make([]json.RawMessage, len(toolset.Configs))
  		for i, config := range toolset.Configs {
  			configs[i] = json.RawMessage(config.RawJSON())
  		}
  		output, err := json.MarshalIndent(configs, "", "  ")
  		if err != nil {
  			panic(err)
  		}
  		fmt.Println(string(output))
  	}
  }
  ```

  ```java Java
  import com.anthropic.models.beta.agents.AgentCreateParams;
  import com.anthropic.models.beta.agents.BetaManagedAgentsAgentToolset20260401Params;
  import com.anthropic.models.beta.agents.BetaManagedAgentsModel;
  import com.anthropic.models.beta.agents.BetaManagedAgentsUserLocation;
  import com.anthropic.models.beta.agents.BetaManagedAgentsWebFetchToolConfigParams;
  import com.anthropic.models.beta.agents.BetaManagedAgentsWebSearchToolConfigParams;

  void main() {
      var client = AnthropicOkHttpClient.fromEnv();

      var agent = client.beta().agents().create(AgentCreateParams.builder()
          .name("Research Agent")
          .model(BetaManagedAgentsModel.CLAUDE_OPUS_5_6)
          .addTool(BetaManagedAgentsAgentToolset20260401Params.builder()
              .addConfig(BetaManagedAgentsWebSearchToolConfigParams.builder()
                  .allowedDomains(List.of("docs.example.com", "arxiv.org"))
                  .userLocation(BetaManagedAgentsUserLocation.builder()
                      .country("US")
                      .timezone("America/Los_Angeles")
                      .build())
                  .build())
              .addConfig(BetaManagedAgentsWebFetchToolConfigParams.builder()
                  .blockedDomains(List.of("ads.example.com"))
                  .maxContentTokens(50_000)
                  .build())
              .build())
          .build());

      for (var tool : agent.tools()) {
          if (tool.isAgentToolset20260401()) {
              var configs = tool.asAgentToolset20260401().configs();
              IO.println(ObjectMappers.jsonMapper().valueToTree(configs));
          }
      }
  }
  ```

  ```php PHP
  use Anthropic\Beta\Agents\BetaManagedAgentsAgentToolset20260401;
  use Anthropic\Beta\Agents\BetaManagedAgentsAgentToolset20260401Params;
  use Anthropic\Beta\Agents\BetaManagedAgentsModel;
  use Anthropic\Beta\Agents\BetaManagedAgentsUserLocation;
  use Anthropic\Beta\Agents\BetaManagedAgentsWebFetchToolConfigParams;
  use Anthropic\Beta\Agents\BetaManagedAgentsWebSearchToolConfigParams;
  // ...

  $client = new Client();

  $agent = $client->beta->agents->create(
      name: 'Research Agent',
      model: BetaManagedAgentsModel::CLAUDE_OPUS_5_6,
      tools: [
          BetaManagedAgentsAgentToolset20260401Params::with(
              configs: [
                  BetaManagedAgentsWebSearchToolConfigParams::with(
                      allowedDomains: ['docs.example.com', 'arxiv.org'],
                      userLocation: BetaManagedAgentsUserLocation::with(
                          country: 'US',
                          timezone: 'America/Los_Angeles',
                      ),
                  ),
                  BetaManagedAgentsWebFetchToolConfigParams::with(
                      blockedDomains: ['ads.example.com'],
                      maxContentTokens: 50_000,
                  ),
              ],
          ),
      ],
  );

  foreach ($agent->tools as $tool) {
      if ($tool instanceof BetaManagedAgentsAgentToolset20260401) {
          echo json_encode($tool->configs, JSON_PRETTY_PRINT | JSON_UNESCAPED_SLASHES), PHP_EOL;
      }
  }
  ```

  ```ruby Ruby
  client = Anthropic::Client.new

  agent = client.beta.agents.create(
    name: "Research Agent",
    model: Anthropic::Beta::BetaManagedAgentsModel::CLAUDE_OPUS_5_6,
    tools: [
      {
        type: :agent_toolset_20260401,
        configs: [
          {
            name: :web_search,
            allowed_domains: ["docs.example.com", "arxiv.org"],
            user_location: {type: :approximate, country: "US", timezone: "America/Los_Angeles"}
          },
          {
            name: :web_fetch,
            blocked_domains: ["ads.example.com"],
            max_content_tokens: 50_000
          }
        ]
      }
    ]
  )

  agent.tools.each do |tool|
    if tool.is_a?(Anthropic::Beta::BetaManagedAgentsAgentToolset20260401)
      puts JSON.pretty_generate(tool.configs.map(&:to_h))
    end
  end
  ```

  ```rust Rust
  use anthropic::{
      Client,
      types::beta::agents::{
          AgentCreateParams, BetaManagedAgentsAgentTool, BetaManagedAgentsAgentToolset20260401Params,
          BetaManagedAgentsModel, BetaManagedAgentsUserLocation,
          BetaManagedAgentsWebFetchToolConfigParams, BetaManagedAgentsWebSearchToolConfigParams,
      },
  };

  #[tokio::main]
  async fn main() -> anthropic::Result<()> {
      let client = Client::from_env()?;

      let location = BetaManagedAgentsUserLocation::new()
          .country("US")
          .timezone("America/Los_Angeles");
      let web_search = BetaManagedAgentsWebSearchToolConfigParams::new()
          .allowed_domains(["docs.example.com", "arxiv.org"])
          .user_location(location);
      let web_fetch = BetaManagedAgentsWebFetchToolConfigParams::new()
          .blocked_domains(["ads.example.com"])
          .max_content_tokens(50_000);
      let toolset = BetaManagedAgentsAgentToolset20260401Params::new()
          .add_config(web_search)
          .add_config(web_fetch);

      let params = AgentCreateParams::builder()
          .name("Research Agent")
          .model(BetaManagedAgentsModel::ClaudeOpus5_6)
          .add_tool(toolset)
          .build();
      let agent = client.beta().agents().create(params).await?;

      for tool in &agent.tools {
          if let BetaManagedAgentsAgentTool::AgentToolset20260401(toolset) = tool {
              println!("{}", serde_json::to_string_pretty(&toolset.configs)?);
          }
      }
      Ok(())
  }
  ```

  ```hcl Terraform
  resource "anthropic_beta_agent" "research_agent" {
    name  = "Research Agent"
    model = { id = "claude-opus-5-6" }
    tools = [
      {
        agent_toolset_20260401 = {
          configs = [
            {
              web_search = {
                allowed_domains = ["docs.example.com", "arxiv.org"]
                user_location = {
                  country  = "US"
                  timezone = "America/Los_Angeles"
                }
              }
            },
            {
              web_fetch = {
                blocked_domains    = ["ads.example.com"]
                max_content_tokens = 50000
              }
            },
          ]
        }
      },
    ]
  }
  ```
</CodeGroup>

In a cloud environment with `limited` [networking](https://platform.claude.com/docs/en/managed-agents/environments#networking), the environment’s `allowed_hosts` (java, php: `allowedHosts`; csharp, go: `AllowedHosts`) also applies to `web_search` and `web_fetch`. Creating a session fails with a 400 error when an enabled web tool’s `allowed_domains` (java, php: `allowedDomains`; csharp, go: `AllowedDomains`) has an entry that is not within `allowed_hosts` (java, php: `allowedHosts`; csharp, go: `AllowedHosts`). So does a session update that adds such an entry. To fix it, add the host to `allowed_hosts` (java, php: `allowedHosts`; csharp, go: `AllowedHosts`) or remove the entry from `allowed_domains` (java, php: `allowedDomains`; csharp, go: `AllowedDomains`). At runtime, a `web_fetch` call for a URL on a host that `allowed_hosts` (java, php: `allowedHosts`; csharp, go: `AllowedHosts`) does not match returns a `url_not_allowed` error result. `web_search` omits results from such hosts. The two lists match differently: a tool’s entry covers its subdomains, but an `allowed_hosts` (java, php: `allowedHosts`; csharp, go: `AllowedHosts`) entry matches one exact host unless it starts with `*.`. For example, the tool entry `docs.example.com` is not within an `allowed_hosts` (java, php: `allowedHosts`; csharp, go: `AllowedHosts`) of `["example.com"]`, but it is within `["docs.example.com"]` or `["*.example.com"]`.

In the Claude Console, set allowed or blocked domains from the `web_search` and `web_fetch` rows of the **Built-in tools** card on the agent form. Set `max_content_tokens` and `user_location` in the **Raw** view of the agent’s configuration.

## Settings

In addition to `enabled` (csharp, go: `Enabled`) and `permission_policy` (java, php: `permissionPolicy`; csharp, go: `PermissionPolicy`), the web tool entries accept the following settings:

| Setting | Applies to | Description |
| ----- | ----- | ----- |
| `allowed_domains` (java, php: `allowedDomains`; csharp, go: `AllowedDomains`) | `web_search`, `web_fetch` | The only hosts the tool can reach. See [Domain list rules](https://platform.claude.com/docs/en/managed-agents/tools-web-restrictions#domain-list-rules). |
| `blocked_domains` (java, php: `blockedDomains`; csharp, go: `BlockedDomains`) | `web_search`, `web_fetch` | Hosts the tool cannot reach. See [Domain list rules](https://platform.claude.com/docs/en/managed-agents/tools-web-restrictions#domain-list-rules). |
| `max_content_tokens` (java, php: `maxContentTokens`; csharp, go: `MaxContentTokens`) | `web_fetch` | Caps the amount of fetched page content included in the context. Must be a positive integer. See [content limits](https://platform.claude.com/docs/en/agents-and-tools/tool-use/web-fetch-tool#content-limits). |
| `user_location` (java, php: `userLocation`; csharp, go: `UserLocation`) | `web_search` | Localizes search results. An object with the same fields as the Messages API [`user_location`](https://platform.claude.com/docs/en/agents-and-tools/tool-use/web-search-tool#localization) parameter. |

For the types the SDK uses for these entries, see [Config entry types in the SDKs](https://platform.claude.com/docs/en/managed-agents/tools#config-entry-types-in-the-sdks).

## When a domain is not allowed

`web_search` omits results that its domain list does not allow. A `web_fetch` call for a URL that its domain list does not allow returns an error result to the agent. The `agent.tool_result` event has `is_error: true`, and its content names the error code `url_not_allowed`.

## Domain list rules

These rules apply to `allowed_domains` (java, php: `allowedDomains`; csharp, go: `AllowedDomains`) and `blocked_domains` (java, php: `blockedDomains`; csharp, go: `BlockedDomains`) alike. The API rejects a request that breaks any of these rules, as [Validation errors](https://platform.claude.com/docs/en/managed-agents/tools-web-restrictions#validation-errors) describes.

* **At most one list on an entry:** Set either `allowed_domains` (java, php: `allowedDomains`; csharp, go: `AllowedDomains`) or `blocked_domains` (java, php: `blockedDomains`; csharp, go: `BlockedDomains`) on an entry, not both.
* **List size:** Each list holds 1 to 64 domains, each 1 to 255 characters.
* **No empty lists:** To apply no restriction, omit the field or send `null`.
* **No duplicates:** A domain can appear only once in a list. `www.example.com` and `example.com` count as different domains.

### What a listed domain matches

A listed domain matches that host and all of its subdomains. `example.com` covers `docs.example.com`, but `docs.example.com` does not cover `example.com` or `api.example.com`.

A leading `www.` is a subdomain like any other, so `www.example.com` does not cover `example.com`. List the bare domain to cover both.

Hostnames are compared without regard to case.

### Domain format

Each domain is a registrable domain name, or a subdomain of one, written as a plain hostname. It can contain ASCII letters, digits, hyphens, underscores, and dots. A single trailing `/` is ignored. A `web_search` domain can also carry a path, as [Path suffixes on web search domains](https://platform.claude.com/docs/en/managed-agents/tools-web-restrictions#path-suffixes-on-web-search-domains) describes.

| Not accepted | Example | Use instead |
| ----- | ----- | ----- |
| A scheme | `https://example.com` | `example.com` |
| A port | `example.com:443` | `example.com` |
| A wildcard | `*.example.com` | `example.com` |
| A path on a `web_fetch` domain | `example.com/*` | `example.com` |
| An IP address in any form, whether IPv4, IPv6, bracketed, or numeric shorthand | `127.1` | The site’s domain name |
| A bare top-level domain or registry suffix | `com`, `co.uk`, `gov.uk` | A full domain such as `example.co.uk` |
| A single-label name | `intranet` | A full domain such as `example.co.uk` |
| Non-ASCII characters, as in an internationalized domain name |  | The `xn--` (Punycode) form |

The API also rejects a domain that contains credentials or whitespace, or that has a label starting or ending with a hyphen. It rejects `localhost` and hosts ending in `.localhost`, `.local`, `.internal`, `.localdomain`, or `.invalid` too.

### Path suffixes on web search domains

A `web_search` domain can carry a path suffix, such as `example.com/blog`. The path cannot contain spaces, `?`, `#`, or any of the characters `$ , | ^ !`.

Prefer plain hostnames for `web_search` too. The search provider matches path suffixes as URL patterns rather than as strict host rules.

## Validation errors

The API validates these settings when you [create an agent](https://platform.claude.com/docs/en/managed-agents/agent-setup#create-an-agent) or [update an agent](https://platform.claude.com/docs/en/managed-agents/agent-setup#update-an-agent). It also validates them when you create or update a session that supplies `tools` (csharp, go: `Tools`).

The API rejects format and limit violations with a 400 `invalid_request_error`:

| Violation | Error message |
| ----- | ----- |
| An entry sets both lists. | Includes `Only one of allowed_domains or blocked_domains may be set.` |
| A list is empty. | Includes `allowed_domains: Empty list of domains is ambiguous. Provide at least one domain or null.` |
| A domain breaks a format rule. | Names the domain’s list and zero-based position, as in `allowed_domains.0: IP addresses are not supported; provide a plain hostname like "example.com"` |

On the same requests, the API also rejects three settings that depend on the search and fetch providers:

* A domain in `allowed_domains` (java, php: `allowedDomains`; csharp, go: `AllowedDomains`) that Anthropic’s crawler is not allowed to access.
* A `user_location.country` (java, php: `userLocation.country`; csharp, go: `UserLocation.Country`) that the search provider does not support. The message ends in `user_location.country: not a country the search provider supports`.
* A `user_location.timezone` (java, php: `userLocation.timezone`; csharp, go: `UserLocation.Timezone`) that is not a valid IANA time zone name.

In a cloud environment with `limited` [networking](https://platform.claude.com/docs/en/managed-agents/environments#networking), session create and update also check `allowed_domains` (java, php: `allowedDomains`; csharp, go: `AllowedDomains`) against the environment’s `allowed_hosts` (java, php: `allowedHosts`; csharp, go: `AllowedHosts`). See the rule in [Set domain lists on an agent](https://platform.claude.com/docs/en/managed-agents/tools-web-restrictions#set-domain-lists-on-an-agent).

### When an accepted setting is no longer valid

The session checks the configuration again when it first initializes the tool. If a setting that was accepted earlier is no longer valid at that point, the session emits a [`session.error`](https://platform.claude.com/docs/en/managed-agents/events-and-streaming) event. It then returns to `idle` without retrying.

To continue the session:

1. Fix the setting by [updating the session’s tools](https://platform.claude.com/docs/en/managed-agents/session-operations#updating-the-agent-configuration).
2. Update the agent as well, so that new sessions start with the corrected configuration.
3. Send a new `user.message`.

## Multiagent and outcome-driven sessions

In a [multiagent session](https://platform.claude.com/docs/en/managed-agents/multiagent-orchestration), every domain list that applies to a thread is enforced at the same time. An agent listed in the `predefined_agents` (java, php: `predefinedAgents`; csharp, go: `PredefinedAgents`) list of `subagents` (csharp, go: `Subagents`) is bound by three sets of per-tool lists:

* Its own `allowed_domains` (java, php: `allowedDomains`; csharp, go: `AllowedDomains`) and `blocked_domains` (java, php: `blockedDomains`; csharp, go: `BlockedDomains`)
* Those of any agent that called it
* The current lists of the agent that the session runs

The settings combine as follows:

| Setting | How it combines |
| ----- | ----- |
| `allowed_domains` | The tool can reach a host only if every list covers it. |
| `blocked_domains` | The lists add together. |
| `max_content_tokens`, `user_location` | Not combined. A thread uses the value from its own tool configuration if set. Otherwise it uses the value from the agent that called it, and otherwise the current configuration of the session’s agent. |

A listed agent can therefore narrow what a tool reaches but never widen it:

* A listed agent that sets `blocked_domains` (java, php: `blockedDomains`; csharp, go: `BlockedDomains`) keeps the `allowed_domains` (java, php: `allowedDomains`; csharp, go: `AllowedDomains`) of the session’s agent and blocks those hosts within it.
* A listed agent that sets its own `allowed_domains` (java, php: `allowedDomains`; csharp, go: `AllowedDomains`) can reach only the hosts that both its list and the list of the session’s agent cover.

A `{"type": "self"}` entry in the `predefined_agents` (java, php: `predefinedAgents`; csharp, go: `PredefinedAgents`) list of `subagents` (csharp, go: `Subagents`) has no web settings of its own and follows the current settings of the session’s agent.

If the combined `allowed_domains` (java, php: `allowedDomains`; csharp, go: `AllowedDomains`) lists have no domain in common, the tool stays available to that agent, but every call fails. Each call returns a `url_not_allowed` error whose text includes `no domain is permitted`. The tool description tells the model the same. To avoid this, keep each listed agent’s `allowed_domains` (java, php: `allowedDomains`; csharp, go: `AllowedDomains`) inside the `allowed_domains` (java, php: `allowedDomains`; csharp, go: `AllowedDomains`) of the session’s agent.

The grader in [outcome-driven sessions](https://platform.claude.com/docs/en/managed-agents/define-outcomes) runs without `web_search` and `web_fetch`, regardless of these settings.

## Change the lists mid-session

You can change the lists on an idle session by [updating its tools](https://platform.claude.com/docs/en/managed-agents/session-operations#updating-the-agent-configuration). The new lists apply to the rest of the session.

In a multiagent session, every thread applies the new lists from its next turn. For an agent listed in the `predefined_agents` (java, php: `predefinedAgents`; csharp, go: `PredefinedAgents`) list of `subagents` (csharp, go: `Subagents`), the update does not change the agent’s own lists. Those stay as the agent’s definition set them when the session was created.

## Differences from the Messages API tools

These settings use the same `allowed_domains` (java, php: `allowedDomains`; csharp, go: `AllowedDomains`) and `blocked_domains` (java, php: `blockedDomains`; csharp, go: `BlockedDomains`) fields as [domain filtering](https://platform.claude.com/docs/en/agents-and-tools/tool-use/server-tools#domain-filtering) on the Messages API server tools. Managed Agents differs in four ways:

* Each list is [capped at 64 domains](https://platform.claude.com/docs/en/managed-agents/tools-web-restrictions#domain-list-rules).
* Domains listed for `web_fetch` [cannot include a path](https://platform.claude.com/docs/en/managed-agents/tools-web-restrictions#domain-format).
* Domains [must be ASCII](https://platform.claude.com/docs/en/managed-agents/tools-web-restrictions#domain-format). The Messages API accepts Unicode entries, though it recommends against them.
* `max_uses` (java, php: `maxUses`; csharp, go: `MaxUses`), `citations` (csharp, go: `Citations`), and `cache_control` (java, php: `cacheControl`; csharp, go: `CacheControl`) are not available on the toolset.

## Next steps

<CardGroup cols={2}>
  <Card title="Tools" icon="tool" href="https://platform.claude.com/docs/en/managed-agents/tools">
    See the built-in tools, enable or disable them, and define custom tools.
  </Card>

  <Card title="Permission policies" icon="lock" href="https://platform.claude.com/docs/en/managed-agents/permission-policies">
    Control when agent and MCP tools run.
  </Card>

  <Card title="Cloud environment setup" icon="settings" href="https://platform.claude.com/docs/en/managed-agents/environments">
    Control the sandbox’s own outbound network access.
  </Card>

  <Card title="Multiagent orchestration" icon="sitemap" href="https://platform.claude.com/docs/en/managed-agents/multiagent-orchestration">
    Coordinate multiple agents within a single session.
  </Card>
</CardGroup>

## Availability

Web domain restrictions are available or in beta, depending on the API.

### API support

* **[Messages API](https://platform.claude.com/docs/en/build-with-claude/working-with-messages)**: Set `allowed_domains` or `blocked_domains` on the `web_search` or `web_fetch` tool in the request.
* **[Managed Agents](https://platform.claude.com/docs/en/managed-agents/overview)**: Set the same fields on the `web_search` and `web_fetch` entries of the agent toolset. Unlike the Messages API, each list holds at most 64 ASCII domains, and `web_fetch` domains cannot include a path.

#### Claude API, [Claude Platform on AWS](https://platform.claude.com/docs/en/build-with-claude/claude-platform-on-aws), [Claude Models on Google Cloud (Anthropic managed)](https://platform.claude.com/docs/en/build-with-claude/claude-models-on-google-cloud/anthropic-managed)

| API | Status | Models |
| ----- | ----- | ----- |
| [Messages API](https://platform.claude.com/docs/en/build-with-claude/working-with-messages) | Available | [All models](https://platform.claude.com/docs/en/models/overview) |
| [Managed Agents](https://platform.claude.com/docs/en/managed-agents/overview) | Beta | All models |

#### [Claude Models on Google Cloud (Google managed)](https://platform.claude.com/docs/en/build-with-claude/claude-models-on-google-cloud/google-managed), [Microsoft Foundry](https://platform.claude.com/docs/en/build-with-claude/claude-in-microsoft-foundry)

| API | Status | Models |
| ----- | ----- | ----- |
| [Messages API](https://platform.claude.com/docs/en/build-with-claude/working-with-messages) | Available | All models |

### Required beta headers

[Beta headers overview](https://platform.claude.com/docs/en/api/beta-headers)

Beta headers allow you to access experimental features and new model capabilities before they become part of the standard API.

| Header | APIs |
| ----- | ----- |
| `managed-agents-2026-04-01` | [Managed Agents](https://platform.claude.com/docs/en/managed-agents/overview) |