---
title: Skills
url: https://platform.claude.com/docs/en/managed-agents/skills
description: Attach pre-built or custom skills to an agent in Claude Managed Agents to give it reusable, filesystem-based expertise for domain-specific workflows.
featureMetadata:
  topic:
    title: Managed Agents
    url: https://platform.claude.com/docs/en/managed-agents/overview
  status: beta
  betaHeader: managed-agents-2026-04-01
  zdr:
    eligibility: not-eligible
    note: Not eligible for ZDR, except for self-hosted Managed Agents under Legacy ZDR. Sessions are stateful resources; transcripts persist until you delete them.
  supportedModels:
    - claude-fable-5-2
    - claude-mythos-5-2
    - claude-fable-5-1
    - claude-mythos-5-1
    - claude-fable-5
    - claude-mythos-5
    - claude-mythos-preview
    - claude-opus-5-6
    - claude-opus-5-5
    - claude-opus-5
    - claude-sonnet-5-6
    - claude-sonnet-5-5
    - claude-sonnet-5
    - claude-haiku-5-5
    - claude-haiku-4-5-20251001
    - claude-opus-4-8
    - claude-opus-4-7
    - claude-opus-4-6
    - claude-sonnet-4-6
    - claude-opus-4-5-20251101
  supportedPlatforms:
    Claude API: beta
    Amazon Bedrock: beta
    Claude Platform on AWS: beta
    Claude Models on Google Cloud (Anthropic managed): beta
---

Skills are reusable, filesystem-based resources that give your agent domain-specific expertise: workflows, context, and best practices that turn a general-purpose agent into a specialist. Each skill you add incurs a modest cost on the session’s context window, adding instructions and metadata that help the model use the skill. Learn more in the [Agent Skills](https://platform.claude.com/docs/en/agents-and-tools/agent-skills/overview) overview.

Skills reach your agent in two ways: attach them through the agent’s `skills` (csharp, go: `Skills`) array, or [load them from a GitHub repository](https://platform.claude.com/docs/en/managed-agents/skills#load-skills-from-a-github-repository) mounted on the session. Attached skills come in two types. All skills work the same way: your agent uses them automatically when they are relevant to the task.

* **Pre-built Anthropic skills:** Common document tasks such as PowerPoint, Excel, Word, and PDF handling (`pptx`, `xlsx`, `docx`, `pdf`).
* **Custom skills:** Skills you author and upload to your workspace.

To learn how to author custom skills, see [Agent Skills](https://platform.claude.com/docs/en/agents-and-tools/agent-skills/overview) and [Skill authoring best practices](https://platform.claude.com/docs/en/agents-and-tools/agent-skills/best-practices). To upload a custom skill to your workspace, see [Create a custom skill](https://platform.claude.com/docs/en/managed-agents/skills#create-a-custom-skill).

On Amazon Bedrock, agents get skills from folders, without the Skills API or a GitHub repository, as [Claude Managed Agents for Amazon Bedrock](https://platform.claude.com/docs/en/managed-agents/amazon-bedrock#what-differs-from-the-other-guides) explains.

## Create a custom skill

A custom skill is a directory containing a `SKILL.md` file plus any supporting files, uploaded to your workspace as a zip archive or as individual files. Creating the skill returns the `skill_*` ID you reference when attaching it to an agent. Anthropic pre-built skills are already available in every workspace and don’t require this step. To use only pre-built skills, skip to [Attach skills to an agent](https://platform.claude.com/docs/en/managed-agents/skills#attach-skills-to-an-agent).

These examples omit the optional `display_name` (java, php: `displayName`; csharp, go: `DisplayName`) field, so the skill’s display name comes from the `name` field in `SKILL.md`. An explicit `display_name` (java, php: `displayName`; csharp, go: `DisplayName`) can be up to 255 characters and doesn’t need to be unique within your workspace.

<CodeGroup defaultLanguage="CLI">
  ```bash cURL
  curl -X POST "https://api.anthropic.com/v1/skills" \
    -H "x-api-key: $ANTHROPIC_API_KEY" \
    -H "anthropic-version: 2026-10-21" \
    -F "files[]=@example_skill.zip"
  ```

  <CodeGroupItem>
    ```bash CLI
    ant apply skills/pr-summary
    ```

    <File filename="skills/pr-summary/SKILL.md">
      ```markdown
      ---
      name: pr-summary
      description: Summarize a pull request's changes and risks in the team's review format.
      ---

      # PR summary

      List what changed, why, and anything a reviewer should look at closely, in three short sections.
      ```
    </File>

    [`ant apply`](https://platform.claude.com/docs/en/cli-sdks-libraries/cli/apply) uploads the `skills/pr-summary` directory, prints the new skill’s ID, and records it in `claude-lock.json`. Commit `claude-lock.json` so the next `ant apply` uploads your edits as a new version instead of creating a second skill.
  </CodeGroupItem>

  ```python Python
  import anthropic
  from anthropic.lib import files_from_dir

  client = anthropic.Anthropic()

  skill = client.skills.create(
      files=files_from_dir("example_skill"),
  )

  print(f"Created skill: {skill.id}")
  print(f"Latest version: {skill.latest_version_id}")
  ```

  ```typescript TypeScript
  import Anthropic from "@anthropic-ai/sdk";
  import { toFile } from "@anthropic-ai/sdk";
  import fs from "node:fs";

  const client = new Anthropic();

  const skill = await client.skills.create({
    files: [await toFile(fs.createReadStream("example_skill.zip"), "example_skill.zip")]
  });

  console.log(`Created skill: ${skill.id}`);
  console.log(`Latest version: ${skill.latest_version_id}`);
  ```

  ```csharp C#
  using System.IO;
  using Anthropic;
  using Anthropic.Models.Skills;

  AnthropicClient client = new();

  var parameters = new SkillCreateParams
  {
      Files = [
          new FileStream("example_skill.zip", FileMode.Open, FileAccess.Read)
      ],
  };

  var skill = await client.Skills.Create(parameters);

  Console.WriteLine($"Created skill: {skill.ID}");
  Console.WriteLine($"Latest version: {skill.LatestVersionID}");
  ```

  ```go Go
  package main

  import (
  	"context"
  	"fmt"
  	"io"
  	"log"
  	"os"

  	"github.com/anthropics/anthropic-sdk-go/v2"
  )

  func main() {
  	client := anthropic.NewClient()

  	zipFile, err := os.Open("example_skill.zip")
  	if err != nil {
  		log.Fatal(err)
  	}
  	defer zipFile.Close()

  	skill, err := client.Skills.New(context.TODO(), anthropic.SkillNewParams{
  		Files: []io.Reader{zipFile},
  	})
  	if err != nil {
  		log.Fatal(err)
  	}

  	fmt.Printf("Created skill: %s\n", skill.ID)
  	fmt.Printf("Latest version: %s\n", skill.LatestVersionID)
  }
  ```

  ```java Java
  import com.anthropic.client.AnthropicClient;
  import com.anthropic.client.okhttp.AnthropicOkHttpClient;
  import com.anthropic.core.MultipartField;
  import com.anthropic.models.skills.Skill;
  import com.anthropic.models.skills.SkillCreateParams;
  import java.io.IOException;
  import java.io.InputStream;
  import java.nio.file.Files;
  import java.nio.file.Path;

  void main() throws IOException {
      AnthropicClient client = AnthropicOkHttpClient.fromEnv();

      SkillCreateParams params = SkillCreateParams.builder()
          .addFile(MultipartField.<InputStream>builder()
              .value(Files.newInputStream(Path.of("example_skill.zip")))
              .filename("example_skill.zip")
              .contentType("application/zip")
              .build())
          .build();

      Skill skill = client.skills().create(params);

      IO.println("Created skill: " + skill.id());
      IO.println("Latest version: " + skill.latestVersionId());
  }
  ```

  ```php PHP
  use Anthropic\Client;
  use Anthropic\Core\FileParam;

  $client = new Client();

  $skill = $client->skills->create(
      files: [
          FileParam::fromResource(fopen('example_skill.zip', 'r')),
      ],
  );

  echo "Created skill: {$skill->id}\n";
  echo "Latest version: {$skill->latestVersionID}\n";
  ```

  ```ruby Ruby
  require "anthropic"

  client = Anthropic::Client.new

  skill = client.skills.create(
    files: [
      File.open("example_skill.zip", "rb")
    ]
  )

  puts "Created skill: #{skill.id}"
  puts "Latest version: #{skill.latest_version_id}"
  ```

  ```rust Rust
  use anthropic::{Client, Upload};

  #[tokio::main]
  async fn main() -> anthropic::Result<()> {
      let client = Client::from_env()?;

      let files = Upload::from_dir("example_skill").await?;
      let skill = client.skills().create(files).await?;

      println!("Created skill: {}", skill.id);
      println!("Latest version: {}", skill.latest_version_id);
      Ok(())
  }
  ```

  ```hcl Terraform
  # Publishes skills/pr-summary/ (SKILL.md at its root) as one skill.
  # Paths are relative to skills/, so the skill's top-level directory
  # is pr-summary/, matching the `name` in SKILL.md's frontmatter.
  resource "anthropic_skill" "pr_summary" {
    # ...
    dynamic "file" {
      for_each = fileset("${path.module}/skills", "pr-summary/**")
      content {
        path   = file.value
        source = "${path.module}/skills/${file.value}"
      }
    }
  }
  ```
</CodeGroup>

To list, retrieve, delete, and version custom skills, see [Managing custom skills](https://platform.claude.com/docs/en/build-with-claude/skills-guide#managing-custom-skills). For the full request and response schemas, see the [Create Skill](https://platform.claude.com/docs/en/api/skills/create) API reference. Skill bundles upload directly to the Skills API rather than through the [Files API](https://platform.claude.com/docs/en/build-with-claude/files).

## Attach skills to an agent

Attach skills when creating an agent. Each [session](https://platform.claude.com/docs/en/managed-agents/sessions) supports up to 500 skills, counted as the deduplicated set across every agent in the session (see [Multiagent orchestration](https://platform.claude.com/docs/en/managed-agents/multiagent-orchestration)).

<Note>
  Mounting more skills increases the time it takes for the session’s sandbox to start. Attach only the skills each agent needs for its task.
</Note>

Each entry in the `skills` (csharp, go: `Skills`) array uses the following fields:

| Field | Description |
| ----- | ----- |
| `type` (csharp, go: `Type`) | Either `anthropic` for pre-built skills or `custom` for workspace-authored skills. |
| `skill_id` (java: `skillId`; php: `skillID`; csharp, go: `SkillID`) | The skill identifier. For Anthropic skills, use the short name (for example, `xlsx`). For custom skills, use the `skill_*` ID returned at creation (see [Create a custom skill](https://platform.claude.com/docs/en/managed-agents/skills#create-a-custom-skill)). |
| `version` (csharp, go: `Version`) | Pin to a specific version or use `latest`. Optional. Defaults to `latest` when omitted. Applies to both Anthropic and custom skills. |

<CodeGroup defaultLanguage="CLI">
  ```bash cURL
  curl -sS https://api.anthropic.com/v1/agents \
    -H "x-api-key: $ANTHROPIC_API_KEY" \
    -H "anthropic-version: 2026-10-21" \
    -H "anthropic-beta: managed-agents-2026-04-01" \
    --json '{
      "name": "Financial Analyst",
      "model": "claude-opus-5-6",
      "system": "You are a financial analysis agent.",
      "skills": [
        {"type": "anthropic", "skill_id": "xlsx"},
        {"type": "custom", "skill_id": "skill_01AbCdEfGhIjKlMnOpQrStUv", "version": "latest"}
      ]
    }'
  ```

  <CodeGroupItem>
    ```bash CLI
    ant apply agent.md
    ```

    <File filename="agent.md">
      ```markdown
      ---
      name: Financial Analyst
      model: claude-opus-5-6
      skills:
        - type: anthropic
          skill_id: xlsx
        - type: custom
          skill_id: skill_01AbCdEfGhIjKlMnOpQrStUv
          version: latest
      ---

      You are a financial analysis agent.
      ```
    </File>
  </CodeGroupItem>

  ```python Python
  agent = client.beta.agents.create(
      name="Financial Analyst",
      model="claude-opus-5-6",
      system="You are a financial analysis agent.",
      skills=[
          {
              "type": "anthropic",
              "skill_id": "xlsx",
          },
          {
              "type": "custom",
              "skill_id": "skill_01AbCdEfGhIjKlMnOpQrStUv",
              "version": "latest",
          },
      ],
  )
  ```

  ```typescript TypeScript
  const agent = await client.beta.agents.create({
    name: "Financial Analyst",
    model: "claude-opus-5-6",
    system: "You are a financial analysis agent.",
    skills: [
      {
        type: "anthropic",
        skill_id: "xlsx"
      },
      {
        type: "custom",
        skill_id: "skill_01AbCdEfGhIjKlMnOpQrStUv",
        version: "latest"
      }
    ]
  });
  ```

  ```csharp C#
  using Anthropic.Models.Beta.Agents;

  var agent = await client.Beta.Agents.Create(new()
  {
      Name = "Financial Analyst",
      Model = BetaManagedAgentsModel.ClaudeOpus5_6,
      System = "You are a financial analysis agent.",
      Skills =
      [
          new BetaManagedAgentsAnthropicSkillParams { SkillID = "xlsx" },
          new BetaManagedAgentsCustomSkillParams { SkillID = "skill_01AbCdEfGhIjKlMnOpQrStUv", Version = "latest" },
      ],
  });
  ```

  ```go Go
  agent, err := client.Beta.Agents.New(ctx, anthropic.BetaAgentNewParams{
  	Name: "Financial Analyst",
  	Model: anthropic.BetaManagedAgentsModelConfigParams{
  		ID: anthropic.BetaManagedAgentsModelClaudeOpus5_6,
  	},
  	System: anthropic.String("You are a financial analysis agent."),
  	Skills: []anthropic.BetaManagedAgentsSkillParamsUnion{
  		{OfAnthropic: &anthropic.BetaManagedAgentsAnthropicSkillParams{
  			SkillID: "xlsx",
  		}},
  		{OfCustom: &anthropic.BetaManagedAgentsCustomSkillParams{
  			SkillID: "skill_01AbCdEfGhIjKlMnOpQrStUv",
  			Version: anthropic.String("latest"),
  		}},
  	},
  })
  if err != nil {
  	panic(err)
  }
  ```

  ```java Java
  import com.anthropic.models.beta.agents.*;

  var agent = client.beta().agents().create(
      AgentCreateParams.builder()
          .name("Financial Analyst")
          .model(BetaManagedAgentsModel.CLAUDE_OPUS_5_6)
          .system("You are a financial analysis agent.")
          .addSkill(
              BetaManagedAgentsAnthropicSkillParams.builder()
                  .skillId("xlsx")
                  .build()
          )
          .addSkill(
              BetaManagedAgentsCustomSkillParams.builder()
                  .skillId("skill_01AbCdEfGhIjKlMnOpQrStUv")
                  .version("latest")
                  .build()
          )
          .build()
  );
  ```

  ```php PHP
  use Anthropic\Beta\Agents\BetaManagedAgentsModel;

  $agent = $client->beta->agents->create(
      name: 'Financial Analyst',
      model: BetaManagedAgentsModel::CLAUDE_OPUS_5_6,
      system: 'You are a financial analysis agent.',
      skills: [
          ['type' => 'anthropic', 'skillID' => 'xlsx'],
          ['type' => 'custom', 'skillID' => 'skill_01AbCdEfGhIjKlMnOpQrStUv', 'version' => 'latest'],
      ],
  );
  ```

  ```ruby Ruby
  agent = client.beta.agents.create(
    name: "Financial Analyst",
    model: Anthropic::Beta::BetaManagedAgentsModel::CLAUDE_OPUS_5_6,
    system_: "You are a financial analysis agent.",
    skills: [
      {type: "anthropic", skill_id: "xlsx"},
      {type: "custom", skill_id: "skill_01AbCdEfGhIjKlMnOpQrStUv", version: "latest"}
    ]
  )
  ```

  ```rust Rust
  use anthropic::{
      Client,
      types::beta::agents::{
          AgentCreateParams, BetaManagedAgentsAnthropicSkillParams,
          BetaManagedAgentsCustomSkillParams, BetaManagedAgentsModel,
      },
  };

  #[tokio::main]
  async fn main() -> anthropic::Result<()> {
      let client = Client::from_env()?;

      let custom_skill =
          BetaManagedAgentsCustomSkillParams::new("skill_01AbCdEfGhIjKlMnOpQrStUv").version("latest");
      let params = AgentCreateParams::builder()
          .name("Financial Analyst")
          .model(BetaManagedAgentsModel::ClaudeOpus5_6)
          .system("You are a financial analysis agent.")
          .add_skill(BetaManagedAgentsAnthropicSkillParams::new("xlsx"))
          .add_skill(custom_skill)
          .build();
      let agent = client.beta().agents().create(params).await?;
      Ok(())
  }
  ```

  ```hcl Terraform
  resource "anthropic_beta_agent" "financial_analyst" {
    name  = "Financial Analyst"
    model = { id = "claude-opus-5-6" }
    skills = [
      {
        anthropic = {
          skill_id = "xlsx"
        }
      },
      {
        custom = {
          skill_id = "skill_01AbCdEfGhIjKlMnOpQrStUv" # or anthropic_skill.pr_summary.id
          version  = "latest"
        }
      },
    ]
    system = "You are a financial analysis agent."
  }
  ```
</CodeGroup>

## Load skills from a GitHub repository

Skills can also live in your code base. When a session mounts a repository through the [`github_repository` resource](https://platform.claude.com/docs/en/managed-agents/github), a scan of the repository’s root `.claude/skills` directory runs at session start. Each skill found there becomes available to the agent. You don’t need to upload these skills or add them to the agent’s `skills` (csharp, go: `Skills`) array. The agent receives each discovered skill’s name, description, and path in the sandbox. When a task matches, the agent reads the skill’s `SKILL.md`, including any scripts and resources the skill ships. Discovery relies on the agent’s `read` tool from the [agent toolset](https://platform.claude.com/docs/en/managed-agents/tools), which is enabled by default; an agent with `read` disabled doesn’t load repository skills.

<Warning>
  Repository skills are agent instructions, so a mounted repository is part of your agent’s trust boundary. Anyone who can commit to the repository (a merged external pull request, a compromised dependency, a contributor) can add or change a skill. The platform loads that skill at session start without a review step, and session tools such as `bash` and `web_fetch` give its instructions real reach. Mount only repositories you trust, and review `.claude/skills` before mounting a repository that accepts outside contributions.
</Warning>

<Note>
  Repository skill discovery runs in cloud sandboxes. [Self-hosted sandboxes](https://platform.claude.com/docs/en/managed-agents/self-hosted-sandboxes) don’t support GitHub repository resources.
</Note>

Discovery finds skills at exactly `.claude/skills/<skill-name>/SKILL.md`, one directory level deep at the repository root:

* `your-repo/`

  * `.claude/`

    * `skills/`

      * `code-review/`
        * `SKILL.md`

      * `release-process/`

        * `SKILL.md`
        * `scripts/`
          * `run_checks.sh`

  * `src/`

Locations that don’t match this layout aren’t discovered at session start:

* `.claude/skills/SKILL.md`: a `SKILL.md` with no skill directory around it
* `.claude/skills/tools/code-review/SKILL.md`: nested more than one directory level deep
* `skills/code-review/SKILL.md`: a `skills` directory outside `.claude`

A `.claude/skills` directory elsewhere in the repository, such as inside a package subdirectory, isn’t announced at session start; those skills can still surface when the agent reads files under that subtree.

Repository skills use the same `SKILL.md` format as the custom skills you upload. For the format and authoring guidance, see [Agent Skills](https://platform.claude.com/docs/en/agents-and-tools/agent-skills/overview) and [Skill authoring best practices](https://platform.claude.com/docs/en/agents-and-tools/agent-skills/best-practices).

To load skills from a repository, create a session that mounts it. This is the same request shown in [Accessing GitHub](https://platform.claude.com/docs/en/managed-agents/github); `mount_path` (java, php: `mountPath`; csharp, go: `MountPath`) is optional and defaults to `/workspace/<repo-name>`:

<CodeGroup>
  ```bash cURL
  curl -fsS https://api.anthropic.com/v1/sessions \
    -H "x-api-key: $ANTHROPIC_API_KEY" \
    -H "anthropic-version: 2026-10-21" \
    -H "anthropic-beta: managed-agents-2026-04-01" \
    -H "content-type: application/json" \
    -d @- <<JSON
  {
    "agent": "$agent_id",
    "environment_id": "$environment_id",
    "resources": [
      {
        "type": "github_repository",
        "url": "https://github.com/org/repo",
        "mount_path": "/workspace/repo",
        "authorization_token": "ghp_your_github_token"
      }
    ]
  }
  JSON
  ```

  ```bash CLI
  ant beta:sessions create \
    --agent "$AGENT_ID" \
    --environment-id "$ENVIRONMENT_ID" <<'EOF'
  resources:
    - type: github_repository
      url: https://github.com/org/repo
      mount_path: /workspace/repo
      authorization_token: ghp_your_github_token
  EOF
  ```

  ```python Python
  session = client.beta.sessions.create(
      agent=agent.id,
      environment_id=environment.id,
      resources=[
          {
              "type": "github_repository",
              "url": "https://github.com/org/repo",
              "mount_path": "/workspace/repo",
              "authorization_token": "ghp_your_github_token",
          },
      ],
  )
  ```

  ```typescript TypeScript
  const session = await client.beta.sessions.create({
    agent: agent.id,
    environment_id: environment.id,
    resources: [
      {
        type: "github_repository",
        url: "https://github.com/org/repo",
        mount_path: "/workspace/repo",
        authorization_token: "ghp_your_github_token"
      }
    ]
  });
  ```

  ```csharp C#
  var session = await client.Beta.Sessions.Create(new()
  {
      Agent = agent.ID,
      EnvironmentID = environment.ID,
      Resources =
      [
          new BetaManagedAgentsGitHubRepositoryResourceParams
          {
              Url = "https://github.com/org/repo",
              MountPath = "/workspace/repo",
              AuthorizationToken = "ghp_your_github_token",
          },
      ],
  });
  ```

  ```go Go
  session, err := client.Beta.Sessions.New(ctx, anthropic.BetaSessionNewParams{
  	Agent:         anthropic.BetaSessionNewParamsAgentUnion{OfString: anthropic.String(agent.ID)},
  	EnvironmentID: environment.ID,
  	Resources: []anthropic.BetaSessionNewParamsResourceUnion{
  		{
  			OfGitHubRepository: &anthropic.BetaManagedAgentsGitHubRepositoryResourceParams{
  				URL:                "https://github.com/org/repo",
  				MountPath:          anthropic.String("/workspace/repo"),
  				AuthorizationToken: "ghp_your_github_token",
  			},
  		},
  	},
  })
  if err != nil {
  	panic(err)
  }
  ```

  ```java Java
  var session = client.beta().sessions().create(SessionCreateParams.builder()
      .agent(agent.id())
      .environmentId(environment.id())
      .addResource(BetaManagedAgentsGitHubRepositoryResourceParams.builder()
          .url("https://github.com/org/repo")
          .mountPath("/workspace/repo")
          .authorizationToken("ghp_your_github_token")
          .build())
      .build());
  ```

  ```php PHP
  $session = $client->beta->sessions->create(
      agent: $agent->id,
      environmentID: $environment->id,
      resources: [
          [
              'type' => 'github_repository',
              'url' => 'https://github.com/org/repo',
              'mountPath' => '/workspace/repo',
              'authorizationToken' => 'ghp_your_github_token',
          ],
      ],
  );
  ```

  ```ruby Ruby
  session = client.beta.sessions.create(
    agent: agent.id,
    environment_id: environment.id,
    resources: [
      {
        type: "github_repository",
        url: "https://github.com/org/repo",
        mount_path: "/workspace/repo",
        authorization_token: "ghp_your_github_token"
      }
    ]
  )
  ```

  ```rust Rust
  let repo = BetaManagedAgentsGitHubRepositoryResourceParams::new("https://github.com/org/repo")
      .mount_path("/workspace/repo")
      .authorization_token("ghp_your_github_token");
  let params = SessionCreateParams::builder()
      .agent(&agent.id)
      .environment_id(&environment.id)
      .add_resource(repo)
      .build();
  let session = client.beta().sessions().create(params).await?;
  ```
</CodeGroup>

For private repositories, the resource’s `authorization_token` (java, php: `authorizationToken`; csharp, go: `AuthorizationToken`) must have access to the repository. This is the same personal access token flow used for any repository mount; see [Token permissions](https://platform.claude.com/docs/en/managed-agents/github#token-permissions).

Discovered skills follow the checked-out state of the repository: the `checkout` (csharp, go: `Checkout`) branch or commit when the resource sets one, otherwise the repository’s default branch. The scan runs once, when the session starts. Commits pushed mid-session are not picked up; to load updated skills, start a new session.

Repository skills work alongside skills attached through the agent’s `skills` (csharp, go: `Skills`) array. If a repository skill shares a name with an attached skill, or with a skill from another mounted repository, both are available. The agent receives each one with its own path.

## Next steps

<CardGroup cols={2}>
  <Card title="Cloud environment setup" icon="settings" href="https://platform.claude.com/docs/en/managed-agents/environments">
    Customize cloud sandboxes for your sessions.
  </Card>

  <Card title="Using Agent Skills with the API" icon="code" href="https://platform.claude.com/docs/en/build-with-claude/skills-guide">
    Learn how to use Agent Skills to extend Claude’s capabilities through the API.
  </Card>

  <Card title="Files API" icon="file" href="https://platform.claude.com/docs/en/build-with-claude/files">
    Upload files once and reference them across API requests.
  </Card>

  <Card title="Get started with Agent Skills in the API" icon="graduation-cap" href="https://platform.claude.com/docs/en/agents-and-tools/agent-skills/quickstart">
    Learn how to use Agent Skills to create documents with the Claude API in under 10 minutes.
  </Card>
</CardGroup>