---
title: Tools
url: https://platform.claude.com/docs/en/managed-agents/tools
description: Configure tools available to your agent.
featureMetadata:
  topic:
    title: Managed Agents
    url: https://platform.claude.com/docs/en/managed-agents/overview
  status: beta
  betaHeader: managed-agents-2026-04-01
  zdr:
    eligibility: not-eligible
    note: Not eligible for ZDR, except for self-hosted Managed Agents under Legacy ZDR. Sessions are stateful resources; transcripts persist until you delete them.
  supportedModels:
    - claude-fable-5-2
    - claude-mythos-5-2
    - claude-fable-5-1
    - claude-mythos-5-1
    - claude-fable-5
    - claude-mythos-5
    - claude-mythos-preview
    - claude-opus-5-6
    - claude-opus-5-5
    - claude-opus-5
    - claude-sonnet-5-6
    - claude-sonnet-5-5
    - claude-sonnet-5
    - claude-haiku-5-5
    - claude-haiku-4-5-20251001
    - claude-opus-4-8
    - claude-opus-4-7
    - claude-opus-4-6
    - claude-sonnet-4-6
    - claude-opus-4-5-20251101
  supportedPlatforms:
    Claude API: beta
    Amazon Bedrock:
      availability: beta
      note: "On Amazon Bedrock, the web fetch and web search tools are not available. For web search, an agent can use AWS's Web Search Tool through Amazon Bedrock AgentCore Gateway: see [Claude Managed Agents for Amazon Bedrock](https://platform.claude.com/docs/en/managed-agents/amazon-bedrock)."
    Claude Platform on AWS: beta
---

Claude Managed Agents provides a set of built-in tools that Claude can use autonomously within a [session](https://platform.claude.com/docs/en/managed-agents/sessions). You control which tools are available by specifying them in the agent configuration.

Claude Managed Agents also supports custom, user-defined tools. Your application runs these tools separately and returns the results to Claude, which uses them to continue the task. To give the agent tools from an MCP server, use the [MCP connector](https://platform.claude.com/docs/en/managed-agents/mcp-connector) instead.

## Available tools

The agent toolset includes the following tools. All are enabled by default when you include the toolset in the agent configuration.

| Tool | Name | Description |
| ----- | ----- | ----- |
| Bash | `bash` | Run bash commands in a shell session |
| Read | `read` | Read a file from the sandbox filesystem |
| Write | `write` | Write a file to the sandbox filesystem |
| Edit | `edit` | Perform string replacement in a file |
| Glob | `glob` | Perform fast file pattern matching using glob patterns |
| Grep | `grep` | Search text using regex patterns |
| Web fetch | `web_fetch` | Fetch content from a URL |
| Web search | `web_search` | Search the web for information |

When a tool output exceeds 100,000 characters (about 25,000 tokens), it is automatically written to a file in the [sandbox](https://platform.claude.com/docs/en/managed-agents/environments). The model receives a truncated preview with the file path and can read the full content from there.

In a session with [async tools](https://platform.claude.com/docs/en/managed-agents/async-tools), the agent calls its tools from scripts, and several scripts can use the shell. See [Shell commands](https://platform.claude.com/docs/en/managed-agents/async-tools-rules#shell-commands).

## Configuring the toolset

Enable the full toolset with `agent_toolset_20260401` when creating an agent. Use the `configs` (csharp, go: `Configs`) array to disable specific tools or override their settings. Each entry is identified by its `name` (csharp, go: `Name`), which takes a value from the Name column in [Available tools](https://platform.claude.com/docs/en/managed-agents/tools#available-tools). An entry also accepts an optional `type` (csharp, go: `Type`) field with the same value.

Each config entry can also set a `permission_policy` (java, php: `permissionPolicy`; csharp, go: `PermissionPolicy`). The policy controls whether the tool’s calls run without confirmation, require confirmation, or go to the server, which evaluates each call. See [Permission policies](https://platform.claude.com/docs/en/managed-agents/permission-policies) for the available policy types.

The following example enables the toolset and disables `web_fetch`:

<CodeGroup defaultLanguage="CLI">
  ```bash cURL
  curl -fsSL https://api.anthropic.com/v1/agents \
    -H "x-api-key: $ANTHROPIC_API_KEY" \
    -H "anthropic-version: 2026-10-21" \
    -H "anthropic-beta: managed-agents-2026-04-01" \
    -H "content-type: application/json" \
    -d '{
      "name": "Coding Assistant",
      "model": "claude-opus-5-6",
      "tools": [
        {
          "type": "agent_toolset_20260401",
          "configs": [
            {"name": "web_fetch", "enabled": false}
          ]
        }
      ]
    }'
  ```

  <CodeGroupItem>
    ```bash CLI
    ant apply agent.md
    ```

    <File filename="agent.md">
      ```markdown
      ---
      name: Coding Assistant
      model: claude-opus-5-6
      tools:
        - type: agent_toolset_20260401
          configs:
            - name: web_fetch
              enabled: false
      ---
      ```
    </File>
  </CodeGroupItem>

  ```python Python
  agent = client.beta.agents.create(
      name="Coding Assistant",
      model="claude-opus-5-6",
      tools=[
          {
              "type": "agent_toolset_20260401",
              "configs": [
                  {"name": "web_fetch", "enabled": False},
              ],
          },
      ],
  )
  ```

  ```typescript TypeScript
  const agent = await client.beta.agents.create({
    name: "Coding Assistant",
    model: "claude-opus-5-6",
    tools: [
      {
        type: "agent_toolset_20260401",
        configs: [{ name: "web_fetch", enabled: false }]
      }
    ]
  });
  ```

  ```csharp C#
  using Anthropic.Models.Beta.Agents;

  var agent = await client.Beta.Agents.Create(new()
  {
      Name = "Coding Assistant",
      Model = BetaManagedAgentsModel.ClaudeOpus5_6,
      Tools =
      [
          new BetaManagedAgentsAgentToolset20260401Params
          {
              Configs =
              [
                  new BetaManagedAgentsWebFetchToolConfigParams { Enabled = false },
              ],
          },
      ],
  });
  ```

  ```go Go
  agent, err := client.Beta.Agents.New(ctx, anthropic.BetaAgentNewParams{
  	Name: "Coding Assistant",
  	Model: anthropic.BetaManagedAgentsModelConfigParams{
  		ID: anthropic.BetaManagedAgentsModelClaudeOpus5_6,
  	},
  	Tools: []anthropic.BetaAgentNewParamsToolUnion{{
  		OfAgentToolset20260401: &anthropic.BetaManagedAgentsAgentToolset20260401Params{
  			Configs: []anthropic.BetaManagedAgentsAgentToolConfigParamsUnion{{
  				OfWebFetch: &anthropic.BetaManagedAgentsWebFetchToolConfigParams{
  					Enabled: anthropic.Bool(false),
  				},
  			}},
  		},
  	}},
  })
  if err != nil {
  	panic(err)
  }
  ```

  ```java Java
  import com.anthropic.models.beta.agents.*;

  var agent = client.beta().agents().create(AgentCreateParams.builder()
      .name("Coding Assistant")
      .model(BetaManagedAgentsModel.CLAUDE_OPUS_5_6)
      .addTool(BetaManagedAgentsAgentToolset20260401Params.builder()
          .addConfig(BetaManagedAgentsWebFetchToolConfigParams.builder()
              .enabled(false)
              .build())
          .build())
      .build());
  ```

  ```php PHP
  use Anthropic\Beta\Agents\BetaManagedAgentsAgentToolset20260401Params;
  use Anthropic\Beta\Agents\BetaManagedAgentsModel;
  use Anthropic\Beta\Agents\BetaManagedAgentsWebFetchToolConfigParams;

  $agent = $client->beta->agents->create(
      name: 'Coding Assistant',
      model: BetaManagedAgentsModel::CLAUDE_OPUS_5_6,
      tools: [
          BetaManagedAgentsAgentToolset20260401Params::with(
              configs: [
                  BetaManagedAgentsWebFetchToolConfigParams::with(enabled: false),
              ],
          ),
      ],
  );
  ```

  ```ruby Ruby
  agent = client.beta.agents.create(
    name: "Coding Assistant",
    model: Anthropic::Beta::BetaManagedAgentsModel::CLAUDE_OPUS_5_6,
    tools: [
      {
        type: :agent_toolset_20260401,
        configs: [
          {name: :web_fetch, enabled: false}
        ]
      }
    ]
  )
  ```

  ```rust Rust
  use anthropic::{
      Client,
      types::beta::agents::{
          AgentCreateParams, BetaManagedAgentsAgentToolset20260401Params, BetaManagedAgentsModel,
          BetaManagedAgentsWebFetchToolConfigParams,
      },
  };

  #[tokio::main]
  async fn main() -> anthropic::Result<()> {
      let client = Client::from_env()?;

      let toolset = BetaManagedAgentsAgentToolset20260401Params::new()
          .add_config(BetaManagedAgentsWebFetchToolConfigParams::new().enabled(false));
      let params = AgentCreateParams::builder()
          .name("Coding Assistant")
          .model(BetaManagedAgentsModel::ClaudeOpus5_6)
          .add_tool(toolset)
          .build();
      let agent = client.beta().agents().create(params).await?;
      Ok(())
  }
  ```

  ```hcl Terraform
  resource "anthropic_beta_agent" "coding_assistant" {
    name  = "Coding Assistant"
    model = { id = "claude-opus-5-6" }
    tools = [
      {
        agent_toolset_20260401 = {
          configs = [
            { web_fetch = { enabled = false } },
          ]
        }
      },
    ]
  }
  ```
</CodeGroup>

### Disabling specific tools

To disable a tool, set `enabled: false` in its `configs` entry:

```json
{
  "type": "agent_toolset_20260401",
  "configs": [
    { "name": "web_fetch", "enabled": false },
    { "name": "web_search", "enabled": false }
  ]
}
```

With the Terraform provider, this entry goes in the `tools` argument of an `anthropic_beta_agent` resource:

```hcl
tools = [
  {
    agent_toolset_20260401 = {
      configs = [
        { web_fetch = { enabled = false } },
        { web_search = { enabled = false } },
      ]
    }
  },
]
```

### Enabling only specific tools

The `default_config` object sets the baseline for every tool in the set, and per-tool `configs` entries override it. To start with everything off and enable only what you need, set `default_config.enabled` to `false`:

```json
{
  "type": "agent_toolset_20260401",
  "default_config": { "enabled": false },
  "configs": [
    { "name": "bash", "enabled": true },
    { "name": "read", "enabled": true },
    { "name": "write", "enabled": true }
  ]
}
```

With the Terraform provider, this entry goes in the `tools` argument of an `anthropic_beta_agent` resource:

```hcl
tools = [
  {
    agent_toolset_20260401 = {
      default_config = { enabled = false }
      configs = [
        { bash = { enabled = true } },
        { read = { enabled = true } },
        { write = { enabled = true } },
      ]
    }
  },
]
```

### Restricting web search and web fetch

The `web_search` and `web_fetch` entries also accept domain lists, a cap on fetched content, and a search location. See [Restrict web search and web fetch domains](https://platform.claude.com/docs/en/managed-agents/tools-web-restrictions).

### Config entry types in the SDKs

The SDK types each `configs` (csharp, go: `Configs`) entry by tool. The type is a union with one member for each built-in tool, discriminated by `type` (csharp, go: `Type`).

If your SDK takes typed values rather than plain dictionaries or hashes, the element type of `configs` (csharp, go: `Configs`) is the union itself. Build each entry from its per-tool member type.

You can omit `type` (csharp, go: `Type`) when you construct an entry, because the server infers it from `name` (csharp, go: `Name`). Responses always include it. This typing does not change the JSON that an entry serializes to. A request whose entries set only `name`, `enabled`, and `permission_policy` is valid with or without `type`.

## Custom tools

Custom tools are analogous to [user-defined client tools](https://platform.claude.com/docs/en/agents-and-tools/tool-use/how-tool-use-works#user-defined-tools-client-executed) in the Messages API. You specify what operations are available and what they return, and Claude determines when and how to call them.

Claude does not run a custom tool itself. It emits a structured request, your code runs the operation, and you return the result to the session.

The following example creates an agent with one custom tool, `get_weather`, and no built-in tools:

<CodeGroup defaultLanguage="CLI">
  ```bash cURL
  curl -fsSL https://api.anthropic.com/v1/agents \
    -H "x-api-key: $ANTHROPIC_API_KEY" \
    -H "anthropic-version: 2026-10-21" \
    -H "anthropic-beta: managed-agents-2026-04-01" \
    -H "content-type: application/json" \
    -d '{
      "name": "Weather Agent",
      "model": "claude-opus-5-6",
      "tools": [
        {
          "type": "custom",
          "name": "get_weather",
          "description": "Get current weather for a location",
          "input_schema": {
            "type": "object",
            "properties": {
              "location": {"type": "string", "description": "City name"}
            },
            "required": ["location"]
          }
        }
      ]
    }'
  ```

  <CodeGroupItem>
    ```bash CLI
    ant apply agent.md
    ```

    <File filename="agent.md">
      ```markdown
      ---
      name: Weather Agent
      model: claude-opus-5-6
      tools:
        - type: custom
          name: get_weather
          description: Get current weather for a location
          input_schema:
            type: object
            properties:
              location:
                type: string
                description: City name
            required:
              - location
      ---
      ```
    </File>
  </CodeGroupItem>

  ```python Python
  agent = client.beta.agents.create(
      name="Weather Agent",
      model="claude-opus-5-6",
      tools=[
          {
              "type": "custom",
              "name": "get_weather",
              "description": "Get current weather for a location",
              "input_schema": {
                  "type": "object",
                  "properties": {
                      "location": {"type": "string", "description": "City name"},
                  },
                  "required": ["location"],
              },
          },
      ],
  )
  ```

  ```typescript TypeScript
  const agent = await client.beta.agents.create({
    name: "Weather Agent",
    model: "claude-opus-5-6",
    tools: [
      {
        type: "custom",
        name: "get_weather",
        description: "Get current weather for a location",
        input_schema: {
          type: "object",
          properties: { location: { type: "string", description: "City name" } },
          required: ["location"]
        }
      }
    ]
  });
  ```

  ```csharp C#
  using System.Text.Json;
  using Anthropic.Models.Beta.Agents;

  var agent = await client.Beta.Agents.Create(new()
  {
      Name = "Weather Agent",
      Model = BetaManagedAgentsModel.ClaudeOpus5_6,
      Tools =
      [
          new BetaManagedAgentsCustomToolParams
          {
              Name = "get_weather",
              Description = "Get current weather for a location",
              InputSchema = new()
              {
                  Properties = new Dictionary<string, JsonElement>
                  {
                      ["location"] = JsonSerializer.SerializeToElement(
                          new { type = "string", description = "City name" }
                      ),
                  },
                  Required = ["location"],
              },
          },
      ],
  });
  ```

  ```go Go
  agent, err := client.Beta.Agents.New(ctx, anthropic.BetaAgentNewParams{
  	Name: "Weather Agent",
  	Model: anthropic.BetaManagedAgentsModelConfigParams{
  		ID: anthropic.BetaManagedAgentsModelClaudeOpus5_6,
  	},
  	Tools: []anthropic.BetaAgentNewParamsToolUnion{{
  		OfCustom: &anthropic.BetaManagedAgentsCustomToolParams{
  			Name:        "get_weather",
  			Description: "Get current weather for a location",
  			InputSchema: anthropic.BetaManagedAgentsCustomToolInputSchemaParam{
  				Properties: map[string]any{
  					"location": map[string]any{
  						"type":        "string",
  						"description": "City name",
  					},
  				},
  				Required: []string{"location"},
  			},
  		},
  	}},
  })
  if err != nil {
  	panic(err)
  }
  ```

  ```java Java
  import com.anthropic.core.JsonValue;
  import com.anthropic.models.beta.agents.*;
  import java.util.Map;

  var agent = client.beta().agents().create(AgentCreateParams.builder()
      .name("Weather Agent")
      .model(BetaManagedAgentsModel.CLAUDE_OPUS_5_6)
      .addTool(BetaManagedAgentsCustomToolParams.builder()
          .name("get_weather")
          .description("Get current weather for a location")
          .inputSchema(BetaManagedAgentsCustomToolInputSchema.builder()
              .properties(BetaManagedAgentsCustomToolInputSchema.Properties.builder()
                  .putAdditionalProperty("location", JsonValue.from(Map.of(
                      "type", "string",
                      "description", "City name")))
                  .build())
              .addRequired("location")
              .build())
          .build())
      .build());
  ```

  ```php PHP
  use Anthropic\Beta\Agents\BetaManagedAgentsCustomToolInputSchema;
  use Anthropic\Beta\Agents\BetaManagedAgentsCustomToolParams;
  use Anthropic\Beta\Agents\BetaManagedAgentsModel;

  $agent = $client->beta->agents->create(
      name: 'Weather Agent',
      model: BetaManagedAgentsModel::CLAUDE_OPUS_5_6,
      tools: [
          BetaManagedAgentsCustomToolParams::with(
              name: 'get_weather',
              description: 'Get current weather for a location',
              inputSchema: BetaManagedAgentsCustomToolInputSchema::with(
                  properties: ['location' => ['type' => 'string', 'description' => 'City name']],
                  required: ['location'],
              ),
          ),
      ],
  );
  ```

  ```ruby Ruby
  agent = client.beta.agents.create(
    name: "Weather Agent",
    model: Anthropic::Beta::BetaManagedAgentsModel::CLAUDE_OPUS_5_6,
    tools: [
      {
        type: :custom,
        name: "get_weather",
        description: "Get current weather for a location",
        input_schema: {
          type: :object,
          properties: {location: {type: "string", description: "City name"}},
          required: ["location"]
        }
      }
    ]
  )
  ```

  ```rust Rust
  use anthropic::{
      Client,
      types::beta::agents::{
          AgentCreateParams, BetaManagedAgentsCustomToolInputSchema,
          BetaManagedAgentsCustomToolParams, BetaManagedAgentsModel,
      },
  };
  use serde_json::json;

  #[tokio::main]
  async fn main() -> anthropic::Result<()> {
      let client = Client::from_env()?;

      let schema = BetaManagedAgentsCustomToolInputSchema::try_from(json!({
          "type": "object",
          "properties": { "location": { "type": "string", "description": "City name" } },
          "required": ["location"],
      }))?;
      let tool = BetaManagedAgentsCustomToolParams::builder()
          .name("get_weather")
          .description("Get current weather for a location")
          .input_schema(schema)
          .build();

      let params = AgentCreateParams::builder()
          .name("Weather Agent")
          .model(BetaManagedAgentsModel::ClaudeOpus5_6)
          .add_tool(tool)
          .build();
      let agent = client.beta().agents().create(params).await?;
      Ok(())
  }
  ```

  ```hcl Terraform
  resource "anthropic_beta_agent" "weather_agent" {
    name  = "Weather Agent"
    model = { id = "claude-opus-5-6" }
    tools = [
      {
        custom = {
          name        = "get_weather"
          description = "Get current weather for a location"
          input_schema = jsonencode({
            type = "object"
            properties = {
              location = {
                type        = "string"
                description = "City name"
              }
            }
            required = ["location"]
          })
        }
      },
    ]
  }
  ```
</CodeGroup>

New custom tool names can’t start with `mcp__` or `ant__`, or match the name of a built-in agent tool. A request that breaks this rule returns a 400 error. However, an existing custom tool might start with `ant__`. An agent with such a tool accepts an update only if the update sends `tools` (csharp, go: `Tools`) without that name, so rename or remove the tool in your next update. A new session is refused with a 400 error if such a tool is on its agent (after any [overrides](https://platform.claude.com/docs/en/managed-agents/sessions#override-agent-configuration-for-a-session)), on an agent in the `predefined_agents` (java, php: `predefinedAgents`; csharp, go: `PredefinedAgents`) list of `subagents` (csharp, go: `Subagents`), or on an agent in the `predefined_agents` (java, php: `predefinedAgents`; csharp, go: `PredefinedAgents`) list of `workflows` (csharp, go: `Workflows`). Sessions that already exist aren’t affected.

The agent calls its custom tools during a session. To receive the calls and return results, see [Answer tool calls that pause the session](https://platform.claude.com/docs/en/managed-agents/events-and-streaming#handling-custom-tool-calls).

To have the server check each call to a custom tool, set its `permission_policy` (java, php: `permissionPolicy`; csharp, go: `PermissionPolicy`) to `{"type": "auto"}` and [run only the calls that are allowed](https://platform.claude.com/docs/en/managed-agents/permission-policies#act-on-the-outcome-of-each-call).

For sessions that run in a self-hosted sandbox, the environment worker can [serve custom tools from the sandbox](https://platform.claude.com/docs/en/managed-agents/self-hosted-sandboxes-custom-tools). These can include tools that wrap an MCP server inside your network.

### Best practices for custom tool definitions

* **Provide extremely detailed descriptions.** This is by far the most important factor in tool performance. The more context you can give Claude about your tools, the better it is at determining when and how to use them. Aim for three to four sentences for each tool description, more if the tool is complex. Your descriptions should cover:

  * What the tool does
  * When to use it, and when not to
  * What each parameter means and how it affects the tool’s behavior
  * Any important caveats or limitations

* **Consolidate related operations into fewer tools.** Group actions such as `create_pr`, `review_pr`, and `merge_pr` into a single tool with an `action` parameter. Fewer, more capable tools reduce selection ambiguity and make your tool surface easier for Claude to navigate.

* **Use meaningful namespacing in tool names.** When your tools span multiple services or resources, prefix names with the resource (for example, `db_query` or `storage_read`). This makes tool selection unambiguous as your library grows.

* **Design tool responses to return only high-signal information.** Return semantic, stable identifiers (for example, slugs or UUIDs) rather than opaque internal references. Include only the fields Claude needs to determine its next step. Bloated responses waste context and make it harder for Claude to extract what matters.

## Next steps

<CardGroup cols={2}>
  <Card title="Restrict web search and web fetch domains" icon="shield" href="https://platform.claude.com/docs/en/managed-agents/tools-web-restrictions">
    Control which sites the web tools can reach, cap fetched content, and localize search results.
  </Card>

  <Card title="MCP connector" icon="link" href="https://platform.claude.com/docs/en/managed-agents/mcp-connector">
    Connect MCP servers to your agents for access to external tools and data sources.
  </Card>

  <Card title="Permission policies" icon="lock" href="https://platform.claude.com/docs/en/managed-agents/permission-policies">
    Control when agent and MCP tools run.
  </Card>

  <Card title="Session event stream" icon="lightning" href="https://platform.claude.com/docs/en/managed-agents/events-and-streaming">
    Send events, stream responses, and interrupt or redirect your session while it runs.
  </Card>
</CardGroup>

## Availability

Agent toolset is in beta on every model.

### API support

#### Claude API, [Claude Platform on AWS](https://platform.claude.com/docs/en/build-with-claude/claude-platform-on-aws)

| API | Status | Models |
| ----- | ----- | ----- |
| [Managed Agents](https://platform.claude.com/docs/en/managed-agents/overview) | Beta | [All models](https://platform.claude.com/docs/en/models/overview) |

#### [Amazon Bedrock](https://platform.claude.com/docs/en/build-with-claude/claude-in-amazon-bedrock)

| API | Status | Models |
| ----- | ----- | ----- |
| [Managed Agents](https://platform.claude.com/docs/en/managed-agents/overview) | Beta<sup>1</sup> | All models |

1. On Amazon Bedrock, the web fetch and web search tools are not available. For web search, an agent can use AWS’s Web Search Tool through Amazon Bedrock AgentCore Gateway: see [Claude Managed Agents for Amazon Bedrock](https://platform.claude.com/docs/en/managed-agents/amazon-bedrock).

### Required beta headers

[Beta headers overview](https://platform.claude.com/docs/en/api/beta-headers)

Beta headers allow you to access experimental features and new model capabilities before they become part of the standard API.

* `managed-agents-2026-04-01`

### Data handling

[Data handling overview](https://platform.claude.com/docs/en/manage-claude/api-and-data-retention#feature-eligibility)

| Item | Zero data retention | HIPAA |
| ----- | ----- | ----- |
| Status | Not eligible | Not eligible |
| Details | Not eligible for ZDR, except for self-hosted Managed Agents under Legacy ZDR. Sessions are stateful resources; transcripts persist until you delete them. [Learn more](https://platform.claude.com/docs/en/managed-agents/self-hosted-data-and-access#how-long-data-is-kept) | Not eligible for HIPAA. Applies to all Managed Agents sub-features. |

Applicable endpoints:

* `/v1/agents`
* `/v1/sessions`
* `/v1/environments`
