---
title: Choosing an agent environment
url: https://platform.claude.com/docs/en/managed-agents/choosing-an-environment
description: Decide whether Claude Managed Agents tools and code run in an Anthropic-managed cloud environment or a self-hosted sandbox, and see what changes if you switch.
featureMetadata:
  topic:
    title: Managed Agents
    url: https://platform.claude.com/docs/en/managed-agents/overview
  status: beta
  betaHeader: managed-agents-2026-04-01
  zdr:
    eligibility: not-eligible
    note: Not eligible for ZDR, except for self-hosted Managed Agents under Legacy ZDR. Sessions are stateful resources; transcripts persist until you delete them.
  supportedModels:
    - claude-fable-5-2
    - claude-mythos-5-2
    - claude-fable-5-1
    - claude-mythos-5-1
    - claude-fable-5
    - claude-mythos-5
    - claude-mythos-preview
    - claude-opus-5-6
    - claude-opus-5-5
    - claude-opus-5
    - claude-sonnet-5-6
    - claude-sonnet-5-5
    - claude-sonnet-5
    - claude-haiku-5-5
    - claude-haiku-4-5-20251001
    - claude-opus-4-8
    - claude-opus-4-7
    - claude-opus-4-6
    - claude-sonnet-4-6
    - claude-opus-4-5-20251101
  supportedPlatforms:
    Claude API: beta
    Amazon Bedrock: beta
    Claude Platform on AWS: beta
    Claude Models on Google Cloud (Anthropic managed): beta
---

An environment sets where your agent’s tools and code run. They run in a sandbox. A sandbox is an isolated workspace, such as a container, where the agent runs commands and works on files. You have two options:

* **Cloud environment:** Anthropic runs the sandbox for you. Each session gets its own fresh Linux container on Anthropic-managed infrastructure, with common languages, databases, and utilities already installed. You choose its network rules and any extra packages to install.
* **Self-hosted sandbox:** You run the sandbox on your own infrastructure. Claude still runs on Anthropic’s side and determines which tool to call next. A program that you run, called a worker, carries out the agent’s bash and file tool calls on your machines and sends each result back. It can also serve custom tools.

The agent definition is the same whichever you choose. You set the model, prompt, and tools on the agent, not on the environment, as [Define your agent](https://platform.claude.com/docs/en/managed-agents/agent-setup) describes.

## Start with a cloud environment

If you’re not sure which to choose or you’re new to Claude Managed Agents, start with a [cloud environment](https://platform.claude.com/docs/en/managed-agents/environments). The quickstart, [Get started with Claude Managed Agents](https://platform.claude.com/docs/en/managed-agents/quickstart), uses a cloud environment. Anthropic runs an isolated container for each session, with common languages and tools already installed, so there is nothing for you to host. Choose a self-hosted sandbox only if tools must run on infrastructure you control.

## Compare the options

The table compares the two options.

|  | [Cloud environment](https://platform.claude.com/docs/en/managed-agents/environments) (default) | [Self-hosted sandbox](https://platform.claude.com/docs/en/managed-agents/self-hosted-sandboxes) |
| ----- | ----- | ----- |
| Where tools and code run | An Anthropic-managed sandbox | Your worker, on your infrastructure |
| What reaches Anthropic | The [conversation history](https://platform.claude.com/docs/en/managed-agents/events-and-streaming#list-past-events), [tool results](https://platform.claude.com/docs/en/managed-agents/tools#available-tools), the sandbox’s files and state, skills, and memory stores | The conversation history, tool results, skills, and memory stores. The sandbox’s files and processes stay on your worker. |
| What you operate | Nothing | The worker hosts, their hardening, their network limits, and the environment key your worker authenticates with |
| Network reach | Network rules you set on the environment | Your own network policy |
| File and GitHub repository mounting | Managed by Anthropic | Managed by you |
| Memory stores | Mounted by Anthropic at `/mnt/memory/` | Downloaded to `/mnt/memory/` and synced by the worker |
| Sandbox lifecycle | Managed by Anthropic | Managed by you |
| Choose it when | The default. You don’t need tools to run on your own infrastructure. | Tools must run on infrastructure you control. |

## When to choose a self-hosted sandbox

A self-hosted sandbox fits when the agent needs to do one of the following:

* **Work on data that can’t leave your network:** The agent’s files and processes stay on your worker. What a tool returns to the model still reaches the Managed Agents service.
* **Reach internal services that aren’t publicly routable:** The agent’s bash and file tools, and any custom tools your worker serves, run inside your network. Anthropic, not your worker, connects to the agent’s MCP servers. A private one might be in front of your internal ticket system or company wiki. To reach it, you can use an [MCP tunnel](https://platform.claude.com/docs/en/agents-and-tools/mcp-tunnels/overview) with either option. MCP tunnels are in research preview and need an access request. See [Self-hosted sandboxes and MCP tunnels](https://platform.claude.com/docs/en/managed-agents/self-hosted-sandboxes#self-hosted-sandboxes-and-mcp-tunnels).
* **Run under your organization’s own compliance and audit controls:** Tools run on hosts that you configure, log, and audit.

## What a self-hosted sandbox doesn’t change

With either option, the conversation history and tool results go to the Managed Agents service, which Anthropic operates. That is how the model receives the result of each tool call. The web search and web fetch tools also run on Anthropic’s side, not in the sandbox. See [Restrict web search and web fetch domains](https://platform.claude.com/docs/en/managed-agents/tools-web-restrictions). Neither option changes the compliance coverage of Managed Agents or how long it keeps conversation history. See [API and data retention](https://platform.claude.com/docs/en/manage-claude/api-and-data-retention#feature-eligibility).

<Note>
  With [self-hosted Claude Managed Agents](https://platform.claude.com/docs/en/managed-agents/self-hosted), you run the whole Managed Agents service, not only the sandboxes. You store agents, sessions, and session history on your own infrastructure. By default, each model request still sends the conversation history and tool results to Anthropic. To request access, contact your Anthropic account team.
</Note>

## What you take on and give up with a self-hosted sandbox

A self-hosted sandbox makes you the operator of the worker hosts. You harden the sandbox image, control network egress, store and rotate the environment key, and isolate sessions from each other. The [Security model](https://platform.claude.com/docs/en/managed-agents/self-hosted-sandboxes-security) page has the detail.

You also give up these cloud environment features:

* [`file` and `github_repository` session resources](https://platform.claude.com/docs/en/managed-agents/self-hosted-sandboxes#session-resources). You [stage input files yourself](https://platform.claude.com/docs/en/managed-agents/self-hosted-sandboxes-per-session#stage-files-for-a-session), and you are responsible for mounting your own GitHub repository too.
* [Repository skill discovery](https://platform.claude.com/docs/en/managed-agents/skills#load-skills-from-a-github-repository).
* [Environment variable credentials](https://platform.claude.com/docs/en/managed-agents/vaults#add-a-credential) in vaults.
* The [preinstalled runtimes and packages](https://platform.claude.com/docs/en/managed-agents/cloud-sandboxes-reference) of a cloud sandbox. A self-hosted sandbox has whatever your worker provides.

## Differences on Amazon Bedrock

If you use Claude Managed Agents through Amazon Bedrock, AWS operates the service. The agent’s built-in tools run in your own AWS account or on your own machine. To set that up, follow AWS’s documentation. See [Claude Managed Agents for Amazon Bedrock](https://platform.claude.com/docs/en/managed-agents/amazon-bedrock).

## Differences on cloud platforms

Anthropic operates the service when you use Claude Managed Agents through the following cloud platforms. Each platform’s guide describes what differs there:

* [Claude Platform on AWS](https://platform.claude.com/docs/en/build-with-claude/claude-platform-on-aws#feature-support)
* [Claude Models on Google Cloud (Anthropic managed)](https://platform.claude.com/docs/en/build-with-claude/claude-models-on-google-cloud/anthropic-managed#feature-support)

On both platforms, these differences affect your choice:

* In a self-hosted sandbox, the worker uses the platform’s credentials instead of an environment key. See [Worker authentication on cloud platforms](https://platform.claude.com/docs/en/managed-agents/self-hosted-sandboxes#worker-authentication-on-cloud-platforms).
* Only sessions in a cloud environment can use memory stores.
* MCP tunnels are available only on the Claude API, whichever option you choose.

On Claude Models on Google Cloud (Anthropic managed), you also write your own worker instead of running a [prebuilt worker](https://platform.claude.com/docs/en/managed-agents/self-hosted-sandboxes-workers).

## Switch from a cloud environment to a self-hosted sandbox

To switch to a self-hosted sandbox, you keep the agent, create a `self_hosted` environment, and reference its ID in new sessions and deployments.

* **What carries over:** The agent definition, the credentials your application uses (an API key, AWS credentials, or Google Cloud credentials), your skills, your MCP servers, and your [memory stores](https://platform.claude.com/docs/en/managed-agents/self-hosted-sandboxes-memory).
* **What is new:** A `self_hosted` environment, an environment key that you generate in the Claude Console, and a worker that you run. The [self-hosted sandboxes quickstart](https://platform.claude.com/docs/en/managed-agents/self-hosted-sandboxes#quickstart) covers all three.
* **What stops working:** The features listed in [What you take on and give up with a self-hosted sandbox](https://platform.claude.com/docs/en/managed-agents/choosing-an-environment#what-you-take-on-and-give-up-with-a-self-hosted-sandbox).

On Claude Models on Google Cloud (Anthropic managed) and Claude Platform on AWS, memory stores don’t carry over. The worker there doesn’t use an environment key. For other differences, see [Differences on cloud platforms](https://platform.claude.com/docs/en/managed-agents/choosing-an-environment#differences-on-cloud-platforms).