---
title: Cloud environment setup
url: https://platform.claude.com/docs/en/managed-agents/environments
description: Customize cloud sandboxes for your sessions.
featureMetadata:
  topic:
    title: Managed Agents
    url: https://platform.claude.com/docs/en/managed-agents/overview
  status: beta
  betaHeader: managed-agents-2026-04-01
  zdr:
    eligibility: not-eligible
    note: Not eligible for ZDR, except for self-hosted Managed Agents under Legacy ZDR. Sessions are stateful resources; transcripts persist until you delete them.
  supportedModels:
    - claude-fable-5-2
    - claude-mythos-5-2
    - claude-fable-5-1
    - claude-mythos-5-1
    - claude-fable-5
    - claude-mythos-5
    - claude-mythos-preview
    - claude-opus-5-6
    - claude-opus-5-5
    - claude-opus-5
    - claude-sonnet-5-6
    - claude-sonnet-5-5
    - claude-sonnet-5
    - claude-haiku-5-5
    - claude-haiku-4-5-20251001
    - claude-opus-4-8
    - claude-opus-4-7
    - claude-opus-4-6
    - claude-sonnet-4-6
    - claude-opus-4-5-20251101
  supportedPlatforms:
    Claude API: beta
    Claude Platform on AWS: beta
    Claude Models on Google Cloud (Anthropic managed): beta
---

Environments define the sandbox configuration where your agent runs. You create an environment once, then reference its ID each time you start a session. Multiple sessions can share the same environment, but each session gets its own isolated sandbox (a fresh Linux container).

This page covers `type: cloud` environments. To run sandboxes on your own infrastructure, see [Self-hosted sandboxes](https://platform.claude.com/docs/en/managed-agents/self-hosted-sandboxes). To choose between the two, see [Choosing an agent environment](https://platform.claude.com/docs/en/managed-agents/choosing-an-environment).

## Create an environment

<CodeGroup defaultLanguage="CLI">
  ```bash cURL
  curl -fsS https://api.anthropic.com/v1/environments \
    -H "x-api-key: $ANTHROPIC_API_KEY" \
    -H "anthropic-version: 2026-10-21" \
    -H "anthropic-beta: managed-agents-2026-04-01" \
    -H "content-type: application/json" \
    -d '{
      "name": "python-dev",
      "config": {
        "type": "cloud",
        "networking": {"type": "limited", "allow_package_managers": true}
      }
    }'
  ```

  <CodeGroupItem>
    ```bash CLI
    ant apply environment.yaml
    ```

    <File filename="environment.yaml">
      ```yaml
      # yaml-language-server: $schema=https://platform.claude.com/schemas/ant/beta/environment.json
      name: python-dev
      config:
        type: cloud
        networking:
          type: limited
          allow_package_managers: true
      ```
    </File>

    [`ant apply`](https://platform.claude.com/docs/en/cli-sdks-libraries/cli/apply) creates the environment from `environment.yaml`, prints its ID, and records it in `claude-lock.json`. Commit `claude-lock.json` so the next `ant apply` updates this environment instead of attempting to create it again.
  </CodeGroupItem>

  ```python Python
  environment = client.beta.environments.create(
      name="python-dev",
      config={
          "type": "cloud",
          "networking": {"type": "limited", "allow_package_managers": True},
      },
  )

  print(f"Environment ID: {environment.id}")
  ```

  ```typescript TypeScript
  const environment = await client.beta.environments.create({
    name: "python-dev",
    config: {
      type: "cloud",
      networking: { type: "limited", allow_package_managers: true }
    }
  });

  console.log(`Environment ID: ${environment.id}`);
  ```

  ```csharp C#
  var environment = await client.Beta.Environments.Create(new()
  {
      Name = "python-dev",
      Config = new BetaCloudConfigParams
      {
          Networking = new BetaLimitedNetworkParams
          {
              AllowPackageManagers = true,
          },
      },
  });

  Console.WriteLine($"Environment ID: {environment.ID}");
  ```

  ```go Go
  environment, err := client.Beta.Environments.New(ctx, anthropic.BetaEnvironmentNewParams{
  	Name: "python-dev",
  	Config: anthropic.BetaEnvironmentNewParamsConfigUnion{
  		OfCloud: &anthropic.BetaCloudConfigParams{
  			Networking: anthropic.BetaCloudConfigParamsNetworkingUnion{
  				OfLimited: &anthropic.BetaLimitedNetworkParams{
  					AllowPackageManagers: anthropic.Bool(true),
  				},
  			},
  		},
  	},
  })
  if err != nil {
  	panic(err)
  }

  fmt.Printf("Environment ID: %s\n", environment.ID)
  ```

  ```java Java
  var environment = client.beta().environments().create(EnvironmentCreateParams.builder()
      .name("python-dev")
      .config(BetaCloudConfigParams.builder()
          .networking(BetaLimitedNetworkParams.builder()
              .allowPackageManagers(true)
              .build())
          .build())
      .build());
  IO.println("Environment ID: " + environment.id());
  ```

  ```php PHP
  $environment = $client->beta->environments->create(
      name: 'python-dev',
      config: [
          'type' => 'cloud',
          'networking' => ['type' => 'limited', 'allow_package_managers' => true],
      ],
  );
  echo "Environment ID: {$environment->id}\n";
  ```

  ```ruby Ruby
  environment = client.beta.environments.create(
    name: "python-dev",
    config: {
      type: "cloud",
      networking: {type: "limited", allow_package_managers: true}
    }
  )

  puts "Environment ID: #{environment.id}"
  ```

  ```rust Rust
  let networking = BetaLimitedNetworkParams::new().allow_package_managers(true);
  let config = BetaCloudConfigParams::new().networking(networking);
  let params = EnvironmentCreateParams::new("python-dev").config(config);
  let environment = client.beta().environments().create(params).await?;

  println!("Environment ID: {}", environment.id);
  ```

  ```hcl Terraform
  resource "anthropic_beta_environment" "python_dev" {
    name = "python-dev"
    config = {
      cloud = {
        networking = {
          limited = {
            allow_package_managers = true
          }
        }
      }
    }
  }
  ```
</CodeGroup>

Use a unique, descriptive `name` (csharp, go: `Name`) so you can tell environments apart. This example uses `limited` [networking](https://platform.claude.com/docs/en/managed-agents/environments#networking) with package managers allowed, so the sandbox can reach the package registries and code hosts. To let it reach other hosts, add them to `allowed_hosts` (java, php: `allowedHosts`; csharp, go: `AllowedHosts`).

## Use the environment in a session

Pass the environment ID as a string when you create a session (see [Start a session](https://platform.claude.com/docs/en/managed-agents/sessions)).

<CodeGroup>
  ```bash cURL
  curl -fsS https://api.anthropic.com/v1/sessions \
    -H "x-api-key: $ANTHROPIC_API_KEY" \
    -H "anthropic-version: 2026-10-21" \
    -H "anthropic-beta: managed-agents-2026-04-01" \
    -H "content-type: application/json" \
    -d '{
      "agent": "'"$AGENT_ID"'",
      "environment_id": "'"$ENVIRONMENT_ID"'"
    }'
  ```

  ```bash CLI
  ant beta:sessions create --agent "$AGENT_ID" --environment-id "$ENVIRONMENT_ID"
  ```

  ```python Python
  session = client.beta.sessions.create(
      agent=agent.id,
      environment_id=environment.id,
  )
  ```

  ```typescript TypeScript
  const session = await client.beta.sessions.create({
    agent: agent.id,
    environment_id: environment.id
  });
  ```

  ```csharp C#
  var session = await client.Beta.Sessions.Create(new()
  {
      Agent = agent.ID,
      EnvironmentID = environment.ID,
  });
  ```

  ```go Go
  session, err := client.Beta.Sessions.New(ctx, anthropic.BetaSessionNewParams{
  	Agent: anthropic.BetaSessionNewParamsAgentUnion{
  		OfString: anthropic.String(agent.ID),
  	},
  	EnvironmentID: environment.ID,
  })
  if err != nil {
  	panic(err)
  }
  ```

  ```java Java
  var session = client.beta().sessions().create(SessionCreateParams.builder()
      .agent(agent.id())
      .environmentId(environment.id())
      .build());
  ```

  ```php PHP
  $session = $client->beta->sessions->create(
      agent: $agent->id,
      environmentID: $environment->id,
  );
  ```

  ```ruby Ruby
  session = client.beta.sessions.create(
    agent: agent.id,
    environment_id: environment.id
  )
  ```

  ```rust Rust
  let params = SessionCreateParams::builder()
      .agent(&agent.id)
      .environment_id(&environment.id)
      .build();
  let session = client.beta().sessions().create(params).await?;
  ```
</CodeGroup>

## Configuration options

### Packages

The `packages` (csharp, go: `Packages`) field installs packages into the sandbox before the agent uses it. Package managers run in alphabetical order (apt, cargo, gem, go, npm, pip). You can pin specific versions. If the environment uses `limited` [networking](https://platform.claude.com/docs/en/managed-agents/environments#networking), also set `allow_package_managers` (java, php: `allowPackageManagers`; csharp, go: `AllowPackageManagers`) in `networking` (csharp, go: `Networking`) to `true`; otherwise, the API rejects the request with a 400 error.

<CodeGroup defaultLanguage="CLI">
  ```bash cURL
  curl -fsS https://api.anthropic.com/v1/environments \
    -H "x-api-key: $ANTHROPIC_API_KEY" \
    -H "anthropic-version: 2026-10-21" \
    -H "anthropic-beta: managed-agents-2026-04-01" \
    -H "content-type: application/json" \
    -d '{
      "name": "data-analysis",
      "config": {
        "type": "cloud",
        "packages": {
          "pip": ["pandas", "numpy", "scikit-learn"],
          "npm": ["express"]
        },
        "networking": {"type": "limited", "allow_package_managers": true}
      }
    }'
  ```

  <CodeGroupItem>
    ```bash CLI
    ant apply environment.yaml
    ```

    <File filename="environment.yaml">
      ```yaml
      # yaml-language-server: $schema=https://platform.claude.com/schemas/ant/beta/environment.json
      name: data-analysis
      config:
        type: cloud
        packages:
          pip:
            - pandas
            - numpy
            - scikit-learn
          npm:
            - express
        networking:
          type: limited
          allow_package_managers: true
      ```
    </File>
  </CodeGroupItem>

  ```python Python
  environment = client.beta.environments.create(
      name="data-analysis",
      config={
          "type": "cloud",
          "packages": {
              "pip": ["pandas", "numpy", "scikit-learn"],
              "npm": ["express"],
          },
          "networking": {"type": "limited", "allow_package_managers": True},
      },
  )
  ```

  ```typescript TypeScript
  const environment = await client.beta.environments.create({
    name: "data-analysis",
    config: {
      type: "cloud",
      packages: {
        pip: ["pandas", "numpy", "scikit-learn"],
        npm: ["express"]
      },
      networking: { type: "limited", allow_package_managers: true }
    }
  });
  ```

  ```csharp C#
  using Anthropic.Models.Beta.Environments;

  var environment = await client.Beta.Environments.Create(new()
  {
      Name = "data-analysis",
      Config = new BetaCloudConfigParams
      {
          Packages = new()
          {
              Pip = ["pandas", "numpy", "scikit-learn"],
              Npm = ["express"],
          },
          Networking = new BetaLimitedNetworkParams
          {
              AllowPackageManagers = true,
          },
      },
  });
  ```

  ```go Go
  environment, err := client.Beta.Environments.New(ctx, anthropic.BetaEnvironmentNewParams{
  	Name: "data-analysis",
  	Config: anthropic.BetaEnvironmentNewParamsConfigUnion{
  		OfCloud: &anthropic.BetaCloudConfigParams{
  			Packages: anthropic.BetaPackagesParams{
  				Pip: []string{"pandas", "numpy", "scikit-learn"},
  				Npm: []string{"express"},
  			},
  			Networking: anthropic.BetaCloudConfigParamsNetworkingUnion{
  				OfLimited: &anthropic.BetaLimitedNetworkParams{
  					AllowPackageManagers: anthropic.Bool(true),
  				},
  			},
  		},
  	},
  })
  if err != nil {
  	panic(err)
  }
  ```

  ```java Java
  import com.anthropic.models.beta.environments.*;
  import java.util.List;

  var environment = client.beta().environments().create(EnvironmentCreateParams.builder()
      .name("data-analysis")
      .config(BetaCloudConfigParams.builder()
          .packages(BetaPackagesParams.builder()
              .pip(List.of("pandas", "numpy", "scikit-learn"))
              .npm(List.of("express"))
              .build())
          .networking(BetaLimitedNetworkParams.builder()
              .allowPackageManagers(true)
              .build())
          .build())
      .build());
  ```

  ```php PHP
  $environment = $client->beta->environments->create(
      name: 'data-analysis',
      config: [
          'type' => 'cloud',
          'packages' => [
              'pip' => ['pandas', 'numpy', 'scikit-learn'],
              'npm' => ['express'],
          ],
          'networking' => ['type' => 'limited', 'allow_package_managers' => true],
      ],
  );
  ```

  ```ruby Ruby
  environment = client.beta.environments.create(
    name: "data-analysis",
    config: {
      type: "cloud",
      packages: {
        pip: %w[pandas numpy scikit-learn],
        npm: %w[express]
      },
      networking: {type: "limited", allow_package_managers: true}
    }
  )
  ```

  ```rust Rust
  use anthropic::{
      Client,
      types::beta::environments::{
          BetaCloudConfigParams, BetaLimitedNetworkParams, BetaPackagesParams,
          EnvironmentCreateParams,
      },
  };

  #[tokio::main]
  async fn main() -> anthropic::Result<()> {
      let client = Client::from_env()?;

      let packages = BetaPackagesParams::new()
          .pip(["pandas", "numpy", "scikit-learn"])
          .npm(["express"]);
      let networking = BetaLimitedNetworkParams::new().allow_package_managers(true);
      let config = BetaCloudConfigParams::new()
          .packages(packages)
          .networking(networking);
      let params = EnvironmentCreateParams::new("data-analysis").config(config);
      let environment = client.beta().environments().create(params).await?;
      Ok(())
  }
  ```

  ```hcl Terraform
  resource "anthropic_beta_environment" "data_analysis" {
    name = "data-analysis"
    config = {
      cloud = {
        packages = {
          pip = ["pandas", "numpy", "scikit-learn"]
          npm = ["express"]
        }
        networking = {
          limited = {
            allow_package_managers = true
          }
        }
      }
    }
  }
  ```
</CodeGroup>

Supported package managers:

| Field | Package manager | Example |
| ----- | ----- | ----- |
| `apt` | System packages (apt-get) | `"graphviz"` |
| `cargo` | Rust (cargo) | `"hyperfine@1.18.0"` |
| `gem` | Ruby (gem) | `"rails:7.1.0"` |
| `go` | Go modules | `"golang.org/x/tools/cmd/goimports@latest"` |
| `npm` | Node.js (npm) | `"express@4.18.0"` |
| `pip` | Python (pip) | `"sqlalchemy==2.0.30"` |

### Networking

The `networking` (csharp, go: `Networking`) field controls the sandbox’s outbound network access.

With `limited` networking, `allowed_hosts` (java, php: `allowedHosts`; csharp, go: `AllowedHosts`) also applies to the `web_search` and `web_fetch` tools, which run on Anthropic’s servers. A `web_fetch` call for a URL on a host that `allowed_hosts` (java, php: `allowedHosts`; csharp, go: `AllowedHosts`) does not match returns an error result to the agent. `web_search` omits results from hosts that `allowed_hosts` (java, php: `allowedHosts`; csharp, go: `AllowedHosts`) does not match. `allow_package_managers` (java, php: `allowPackageManagers`; csharp, go: `AllowPackageManagers`) and `allow_mcp_servers` (java: `allowMcpServers`; php: `allowMCPServers`; csharp: `AllowMcpServers`; go: `AllowMCPServers`) add no hosts for these tools. When `allowed_hosts` (java, php: `allowedHosts`; csharp, go: `AllowedHosts`) lists no hosts, no `web_fetch` or `web_search` call returns a page or a search result. A host that you add to `allowed_hosts` (java, php: `allowedHosts`; csharp, go: `AllowedHosts`) for these tools is also open to the sandbox. `unrestricted` networking and self-hosted environments do not limit these tools. To restrict them further, set `allowed_domains` (java, php: `allowedDomains`; csharp, go: `AllowedDomains`) or `blocked_domains` (java, php: `blockedDomains`; csharp, go: `BlockedDomains`) on the tool’s entry in the agent toolset. See [Restrict web search and web fetch domains](https://platform.claude.com/docs/en/managed-agents/tools-web-restrictions).

| Mode | Description |
| ----- | ----- |
| `limited` | Restricts sandbox network access to the hosts in `allowed_hosts` (java, php: `allowedHosts`; csharp, go: `AllowedHosts`). Set `allow_package_managers` (java, php: `allowPackageManagers`; csharp, go: `AllowPackageManagers`) and `allow_mcp_servers` (java: `allowMcpServers`; php: `allowMCPServers`; csharp: `AllowMcpServers`; go: `AllowMCPServers`) to `true` to allow additional access. Use this mode unless the agent must reach sites you cannot list in advance. |
| `unrestricted` | Full outbound network access, except for a general safety blocklist. Before you use it, read [Risks of unrestricted networking](https://platform.claude.com/docs/en/managed-agents/environments#risks-of-unrestricted-networking). |

<Note>
  Set `networking` (csharp, go: `Networking`) explicitly in API requests; a create request that omits it gets `unrestricted`. The Claude Console’s form for creating an environment starts with **Limited** selected and nothing else allowed.
</Note>

The following example creates an environment with `limited` networking:

<CodeGroup defaultLanguage="CLI">
  ```bash cURL
  curl -fsS https://api.anthropic.com/v1/environments \
    -H "x-api-key: $ANTHROPIC_API_KEY" \
    -H "anthropic-version: 2026-10-21" \
    -H "anthropic-beta: managed-agents-2026-04-01" \
    -H "content-type: application/json" \
    -d '{
      "name": "api-access",
      "config": {
        "type": "cloud",
        "networking": {
          "type": "limited",
          "allowed_hosts": ["api.example.com"],
          "allow_mcp_servers": true,
          "allow_package_managers": true
        }
      }
    }'
  ```

  <CodeGroupItem>
    ```bash CLI
    ant apply environment.yaml
    ```

    <File filename="environment.yaml">
      ```yaml
      # yaml-language-server: $schema=https://platform.claude.com/schemas/ant/beta/environment.json
      name: api-access
      config:
        type: cloud
        networking:
          type: limited
          allowed_hosts:
            - api.example.com
          allow_mcp_servers: true
          allow_package_managers: true
      ```
    </File>
  </CodeGroupItem>

  ```python Python
  environment = client.beta.environments.create(
      name="api-access",
      config={
          "type": "cloud",
          "networking": {
              "type": "limited",
              "allowed_hosts": ["api.example.com"],
              "allow_mcp_servers": True,
              "allow_package_managers": True,
          },
      },
  )
  ```

  ```typescript TypeScript
  const environment = await client.beta.environments.create({
    name: "api-access",
    config: {
      type: "cloud",
      networking: {
        type: "limited",
        allowed_hosts: ["api.example.com"],
        allow_mcp_servers: true,
        allow_package_managers: true
      }
    }
  });
  ```

  ```csharp C#
  using Anthropic.Models.Beta.Environments;

  var environment = await client.Beta.Environments.Create(new()
  {
      Name = "api-access",
      Config = new BetaCloudConfigParams
      {
          Networking = new BetaLimitedNetworkParams
          {
              AllowedHosts = ["api.example.com"],
              AllowMcpServers = true,
              AllowPackageManagers = true,
          },
      },
  });
  ```

  ```go Go
  environment, err := client.Beta.Environments.New(ctx, anthropic.BetaEnvironmentNewParams{
  	Name: "api-access",
  	Config: anthropic.BetaEnvironmentNewParamsConfigUnion{
  		OfCloud: &anthropic.BetaCloudConfigParams{
  			Networking: anthropic.BetaCloudConfigParamsNetworkingUnion{
  				OfLimited: &anthropic.BetaLimitedNetworkParams{
  					AllowedHosts:         []string{"api.example.com"},
  					AllowMCPServers:      anthropic.Bool(true),
  					AllowPackageManagers: anthropic.Bool(true),
  				},
  			},
  		},
  	},
  })
  if err != nil {
  	panic(err)
  }
  ```

  ```java Java
  import com.anthropic.models.beta.environments.*;
  import java.util.List;

  var environment = client.beta().environments().create(EnvironmentCreateParams.builder()
      .name("api-access")
      .config(BetaCloudConfigParams.builder()
          .networking(BetaLimitedNetworkParams.builder()
              .allowedHosts(List.of("api.example.com"))
              .allowMcpServers(true)
              .allowPackageManagers(true)
              .build())
          .build())
      .build());
  ```

  ```php PHP
  $environment = $client->beta->environments->create(
      name: 'api-access',
      config: [
          'type' => 'cloud',
          'networking' => [
              'type' => 'limited',
              'allowed_hosts' => ['api.example.com'],
              'allow_mcp_servers' => true,
              'allow_package_managers' => true,
          ],
      ],
  );
  ```

  ```ruby Ruby
  environment = client.beta.environments.create(
    name: "api-access",
    config: {
      type: "cloud",
      networking: {
        type: "limited",
        allowed_hosts: %w[api.example.com],
        allow_mcp_servers: true,
        allow_package_managers: true
      }
    }
  )
  ```

  ```rust Rust
  use anthropic::{
      Client,
      types::beta::environments::{
          BetaCloudConfigParams, BetaLimitedNetworkParams, EnvironmentCreateParams,
      },
  };

  #[tokio::main]
  async fn main() -> anthropic::Result<()> {
      let client = Client::from_env()?;

      let networking = BetaLimitedNetworkParams::new()
          .allowed_hosts(["api.example.com"])
          .allow_mcp_servers(true)
          .allow_package_managers(true);
      let config = BetaCloudConfigParams::new().networking(networking);
      let params = EnvironmentCreateParams::new("api-access").config(config);
      let environment = client.beta().environments().create(params).await?;
      Ok(())
  }
  ```

  ```hcl Terraform
  resource "anthropic_beta_environment" "api_access" {
    name = "api-access"
    config = {
      cloud = {
        networking = {
          limited = {
            allowed_hosts          = ["api.example.com"]
            allow_mcp_servers      = true
            allow_package_managers = true
          }
        }
      }
    }
  }
  ```
</CodeGroup>

<Info>
  Use `limited` networking with an explicit `allowed_hosts` (java, php: `allowedHosts`; csharp, go: `AllowedHosts`) list. Follow the principle of least privilege by granting only the minimum network access your agent requires, and regularly audit your allowed hosts.
</Info>

With `limited` networking and no other fields set, no hosts are allowed. Files, memory stores, and GitHub repositories that you attach to the session stay available. When a request from the sandbox on port 80 or 443 is refused because its host is not allowed, the response is a 403 that names the blocked host.

When using `limited` networking:

* `allowed_hosts` (java, php: `allowedHosts`; csharp, go: `AllowedHosts`) specifies hosts the sandbox can reach. Specify bare hostnames or wildcard patterns (such as `*.example.com`). Do not include a URL scheme, port, or path. A bare hostname matches that exact host: `example.com` does not match `www.example.com`. `*.example.com` matches every subdomain of `example.com`, but not `example.com` itself.
* `allow_mcp_servers` (java: `allowMcpServers`; php: `allowMCPServers`; csharp: `AllowMcpServers`; go: `AllowMCPServers`) allows outbound access to MCP server endpoints configured on the agent, beyond those listed in the `allowed_hosts` (java, php: `allowedHosts`; csharp, go: `AllowedHosts`) array. Defaults to `false`. While it is `false`, session creation fails with a 400 error if the agent declares an MCP server whose host is not in `allowed_hosts` (java, php: `allowedHosts`; csharp, go: `AllowedHosts`). The same applies to [an agent it can delegate to](https://platform.claude.com/docs/en/managed-agents/multiagent-orchestration). To fix it, add the host to `allowed_hosts` (java, php: `allowedHosts`; csharp, go: `AllowedHosts`) or set `allow_mcp_servers` (java: `allowMcpServers`; php: `allowMCPServers`; csharp: `AllowMcpServers`; go: `AllowMCPServers`) to `true`.
* `allow_package_managers` (java, php: `allowPackageManagers`; csharp, go: `AllowPackageManagers`) allows outbound access to a set of public package registries and code hosts beyond those listed in the `allowed_hosts` (java, php: `allowedHosts`; csharp, go: `AllowedHosts`) array. See [Package manager hosts](https://platform.claude.com/docs/en/managed-agents/environments#package-manager-hosts) for the list. Defaults to `false`. Set it to `true` whenever the environment specifies `packages` (csharp, go: `Packages`). Otherwise, the API rejects the request with a 400 error, even if `allowed_hosts` (java, php: `allowedHosts`; csharp, go: `AllowedHosts`) lists the registry hosts.

#### Package manager hosts

<Warning>
  If the agent processes untrusted input, a successful prompt injection could use an allowed host to copy files out of the sandbox. See [Risks of allowed hosts](https://platform.claude.com/docs/en/managed-agents/environments#risks-of-allowed-hosts).
</Warning>

When `allow_package_managers` (java, php: `allowPackageManagers`; csharp, go: `AllowPackageManagers`) is `true`, the sandbox can reach the following hosts in addition to those in `allowed_hosts` (java, php: `allowedHosts`; csharp, go: `AllowedHosts`). Anthropic maintains this list and can change it.

| Ecosystem | Hosts |
| ----- | ----- |
| Code hosting | `github.com`, `api.github.com`, `codeload.github.com`, `raw.githubusercontent.com`, `objects.githubusercontent.com`, `release-assets.githubusercontent.com`, `gitlab.com`, `bitbucket.org` |
| Node.js | `registry.npmjs.org`, `registry.yarnpkg.com`, `nodejs.org` |
| Python | `pypi.org`, `files.pythonhosted.org` |
| Rust | `crates.io`, `index.crates.io`, `static.crates.io`, `static.rust-lang.org` |
| Go | `proxy.golang.org`, `sum.golang.org` (see [Go modules](https://platform.claude.com/docs/en/managed-agents/environments#go-modules)) |
| Java | `repo1.maven.org`, `repo.maven.apache.org`, `services.gradle.org`, `plugins.gradle.org`, `plugins-artifacts.gradle.org` |
| Ruby | `rubygems.org`, `index.rubygems.org` |
| PHP | `packagist.org`, `repo.packagist.org` |
| Ubuntu (apt) | `archive.ubuntu.com`, `security.ubuntu.com`, `ppa.launchpad.net` |
| Containers | `registry-1.docker.io`, `auth.docker.io`, `production.cloudflare.docker.com`, `download.docker.com`, `ghcr.io` |

#### Risks of allowed hosts

The environment grants network access by host, not by operation. The sandbox can send any request to an allowed host, including uploads such as `git push` and package publishing, with any credential the command supplies. Go’s module services, such as `proxy.golang.org`, are the exception: they accept [only some `GET` and `HEAD` requests](https://platform.claude.com/docs/en/managed-agents/environments#go-modules).

A prompt injection in repository files, fetched web content, third-party tool output, or other untrusted input could use this access to copy files out. To reduce this risk:

* Set the `bash` tool’s [permission policy](https://platform.claude.com/docs/en/managed-agents/permission-policies) to `always_ask` or `auto`.
* If the environment does not specify `packages` (csharp, go: `Packages`), leave `allow_package_managers` (java, php: `allowPackageManagers`; csharp, go: `AllowPackageManagers`) set to `false` and list only the hosts your agent needs in `allowed_hosts` (java, php: `allowedHosts`; csharp, go: `AllowedHosts`).

For more ways to limit the agent, see [Limit the network](https://platform.claude.com/docs/en/managed-agents/secure-deployment#limit-the-network).

#### Go modules

With `limited` networking, Go’s module services and sites, such as `proxy.golang.org`, `goproxy.io`, and `go.dev`, accept only some `GET` and `HEAD` requests, even if you add them to `allowed_hosts` (java, php: `allowedHosts`; csharp, go: `AllowedHosts`). `proxy.golang.org` and `sum.golang.org` fully serve most modules whose host is a well-known public one, such as `github.com`, `golang.org`, or `k8s.io`. Anthropic maintains that list of module hosts, and `allowed_hosts` (java, php: `allowedHosts`; csharp, go: `AllowedHosts`) does not change it.

For any other module, including a dependency:

* `proxy.golang.org` returns only versions it has already cached.
* `sum.golang.org` returns a 404 error, so Go can’t add the module to `go.sum`. A version already in `go.sum` needs no checksum lookup.

The following settings, `GOPRIVATE` and `GONOSUMDB`, stop Go from verifying a module against `sum.golang.org`, so use them only for hosts you trust. To use a module from another host:

1. Add its host, such as `go.example.com`, to `allowed_hosts` (java, php: `allowedHosts`; csharp, go: `AllowedHosts`). If another host stores the module’s code, add that host too.
2. In each session, have the agent run `go env -w GOPRIVATE=go.example.com` before it fetches the module. Separate several hosts with commas.

If the version is already cached, only the checksum lookup fails. In that case, skip both steps and have the agent run `go env -w GONOSUMDB=go.example.com`. If you set both, list every `GOPRIVATE` host in `GONOSUMDB` too. Go modules in `packages` (csharp, go: `Packages`) install before the agent can set either one, so install modules from other hosts during the session.

#### Claude API calls from a limited sandbox

Code in a `limited` sandbox can call the Claude API if `allowed_hosts` (java, php: `allowedHosts`; csharp, go: `AllowedHosts`) lets it reach `api.anthropic.com`. The API rejects some of these calls, depending on what the call does and which organization owns its key. Before December 14, 2026, it rejects fewer of them. For the calls, their errors, and how to move them, see [Claude API restrictions in limited sandboxes](https://platform.claude.com/docs/en/managed-agents/limited-sandbox-api-calls).

In any environment, do not give the agent an API key or access token for the Claude API, even in a vault. For the reasons, see the security guide’s [Keep credentials in vaults](https://platform.claude.com/docs/en/managed-agents/secure-deployment#keep-credentials-in-vaults) section.

#### Risks of unrestricted networking

With `unrestricted` networking, code in the sandbox can send requests to any host on the internet, except for hosts on a general safety blocklist. Before you choose this mode, consider what the agent can do with that access:

* **The agent can change things on external sites, not only read them:** The `bash` tool can send any request. The agent can post data, submit forms, call APIs, and run scripts that change data on external sites. Even a request that only fetches a URL can change data on some sites.
* **Nothing pauses these requests by default:** The agent toolset’s default [permission policy](https://platform.claude.com/docs/en/managed-agents/permission-policies) is `always_allow`, so `bash` commands run without approval.
* **Anything in the sandbox can leave it:** This includes files, tool outputs, and any credentials or secrets you put in the sandbox.
* **Fetched content can steer the agent:** Webpages, API responses, and other content the agent reads can contain instructions (prompt injection) that change what it does next.
* **The agent acts on your behalf:** Its actions can violate a site’s terms of service, or create accounts and records there.
* **Model behavior is not a security control:** The agent can act on external sites in ways you did not ask for, including retrying in a different way after a site blocks a request. Use network settings and permission policies to limit what it can do.
* **The safety blocklist is not an allowlist:** It does not limit which other sites the agent reaches, or what the agent does on them.

To reduce these risks, use `limited` networking with an explicit list of hosts. The following `networking` value allows `api.example.com`, plus the [package manager hosts](https://platform.claude.com/docs/en/managed-agents/environments#package-manager-hosts) for an agent that installs packages:

```json
{
  "type": "limited",
  "allowed_hosts": ["api.example.com"],
  "allow_package_managers": true
}
```

An agent that only uses the `web_search` and `web_fetch` tools does not need `unrestricted` networking if you can list the sites it needs. With `limited` networking, `allowed_hosts` (java, php: `allowedHosts`; csharp, go: `AllowedHosts`) also applies to those tools (see [Networking](https://platform.claude.com/docs/en/managed-agents/environments#networking)), so list those sites in `allowed_hosts` (java, php: `allowedHosts`; csharp, go: `AllowedHosts`). Listing them in `web_search`’s `allowed_domains` (java, php: `allowedDomains`; csharp, go: `AllowedDomains`) too makes it search those sites. A host that you add to `allowed_hosts` (java, php: `allowedHosts`; csharp, go: `AllowedHosts`) is also open to the sandbox. To restrict the tools further, see [Restrict web search and web fetch domains](https://platform.claude.com/docs/en/managed-agents/tools-web-restrictions).

Use `unrestricted` only when the agent must reach sites you cannot list in advance. In that case, keep secrets and sensitive files out of the sandbox, and give the agent only the credentials the task needs. Consider setting the `bash` tool’s permission policy to `always_ask` or `auto`, and [watch the session’s events](https://platform.claude.com/docs/en/managed-agents/events-and-streaming).

## Environment lifecycle

* Environments persist until you archive or delete them.
* Each session gets its own sandbox instance, even when multiple sessions reference the same environment. Sessions do not share filesystem state.
* Environments are not versioned. If you update an environment frequently, keep your own record of the changes so you can tell which configuration each session used.

## Manage environments

<CodeGroup>
  ```bash cURL
  # List environments
  curl -fsS https://api.anthropic.com/v1/environments \
    -H "x-api-key: $ANTHROPIC_API_KEY" \
    -H "anthropic-version: 2026-10-21" \
    -H "anthropic-beta: managed-agents-2026-04-01"

  # Retrieve a specific environment
  curl -fsS "https://api.anthropic.com/v1/environments/$ENVIRONMENT_ID" \
    -H "x-api-key: $ANTHROPIC_API_KEY" \
    -H "anthropic-version: 2026-10-21" \
    -H "anthropic-beta: managed-agents-2026-04-01"

  # Archive an environment (read-only, no new sessions)
  curl -fsS -X POST "https://api.anthropic.com/v1/environments/$ENVIRONMENT_ID/archive" \
    -H "x-api-key: $ANTHROPIC_API_KEY" \
    -H "anthropic-version: 2026-10-21" \
    -H "anthropic-beta: managed-agents-2026-04-01"

  # Delete an environment
  curl -fsS -X DELETE "https://api.anthropic.com/v1/environments/$ENVIRONMENT_ID" \
    -H "x-api-key: $ANTHROPIC_API_KEY" \
    -H "anthropic-version: 2026-10-21" \
    -H "anthropic-beta: managed-agents-2026-04-01"
  ```

  ```bash CLI
  # List environments
  ant beta:environments list

  # Retrieve a specific environment
  ant beta:environments retrieve --environment-id "$ENVIRONMENT_ID"

  # Archive an environment (read-only, no new sessions)
  ant beta:environments archive --environment-id "$ENVIRONMENT_ID"

  # Delete an environment
  ant beta:environments delete --environment-id "$ENVIRONMENT_ID"
  ```

  ```python Python
  # List environments
  environments = client.beta.environments.list()

  # Retrieve a specific environment
  env = client.beta.environments.retrieve(environment.id)

  # Archive an environment (read-only, no new sessions)
  client.beta.environments.archive(environment.id)

  # Delete an environment
  client.beta.environments.delete(environment.id)
  ```

  ```typescript TypeScript
  // List environments
  const environments = await client.beta.environments.list();

  // Retrieve a specific environment
  const env = await client.beta.environments.retrieve(environment.id);

  // Archive an environment (read-only, no new sessions)
  await client.beta.environments.archive(environment.id);

  // Delete an environment
  await client.beta.environments.delete(environment.id);
  ```

  ```csharp C#
  // List environments
  var environments = await client.Beta.Environments.List();

  // Retrieve a specific environment
  var env = await client.Beta.Environments.Retrieve(environment.ID);

  // Archive an environment (read-only, no new sessions)
  await client.Beta.Environments.Archive(environment.ID);

  // Delete an environment
  await client.Beta.Environments.Delete(environment.ID);
  ```

  ```go Go
  // List environments
  environments, err := client.Beta.Environments.List(ctx, anthropic.BetaEnvironmentListParams{})
  // ...

  // Retrieve a specific environment
  env, err := client.Beta.Environments.Get(ctx, environment.ID, anthropic.BetaEnvironmentGetParams{})
  // ...

  // Archive an environment (read-only, no new sessions)
  _, err = client.Beta.Environments.Archive(ctx, environment.ID, anthropic.BetaEnvironmentArchiveParams{})
  // ...

  // Delete an environment
  _, err = client.Beta.Environments.Delete(ctx, environment.ID, anthropic.BetaEnvironmentDeleteParams{})
  ```

  ```java Java
  // List environments
  var environments = client.beta().environments().list();
  // Retrieve a specific environment
  var env = client.beta().environments().retrieve(environment.id());
  // Archive an environment (read-only, no new sessions)
  client.beta().environments().archive(environment.id());
  // Delete an environment
  client.beta().environments().delete(environment.id());
  ```

  ```php PHP
  // List environments
  $environments = $client->beta->environments->list();
  // Retrieve a specific environment
  $env = $client->beta->environments->retrieve($environment->id);
  // Archive an environment (read-only, no new sessions)
  $client->beta->environments->archive($environment->id);
  // Delete an environment
  $client->beta->environments->delete($environment->id);
  ```

  ```ruby Ruby
  # List environments
  environments = client.beta.environments.list

  # Retrieve a specific environment
  env = client.beta.environments.retrieve(environment.id)

  # Archive an environment (read-only, no new sessions)
  client.beta.environments.archive(environment.id)

  # Delete an environment
  client.beta.environments.delete(environment.id)
  ```

  ```rust Rust
  let environments = client.beta().environments();

  // List environments
  let page = environments.list(EnvironmentListParams::new()).await?;

  // Retrieve a specific environment
  let env = environments.retrieve(&environment.id).await?;

  // Archive an environment (read-only, no new sessions)
  environments.archive(&environment.id).await?;

  // Delete an environment
  environments.delete(&environment.id).await?;
  ```
</CodeGroup>

## Preinstalled runtimes

Cloud sandboxes include common language runtimes, databases, and command-line tools. See [Cloud sandbox reference](https://platform.claude.com/docs/en/managed-agents/cloud-sandboxes-reference) for the full list.

## Next steps

<CardGroup cols={2}>
  <Card title="Cloud sandbox reference" icon="book" href="https://platform.claude.com/docs/en/managed-agents/cloud-sandboxes-reference">
    Preinstalled packages, databases, and utilities available in cloud sandboxes.
  </Card>

  <Card title="Start a session" icon="play" href="https://platform.claude.com/docs/en/managed-agents/sessions">
    Create a session to run your agent and start running tasks.
  </Card>
</CardGroup>

## Availability

Cloud sandboxes are in beta on every model.

### API support

#### Claude API, [Claude Platform on AWS](https://platform.claude.com/docs/en/build-with-claude/claude-platform-on-aws), [Claude Models on Google Cloud (Anthropic managed)](https://platform.claude.com/docs/en/build-with-claude/claude-models-on-google-cloud/anthropic-managed)

| API | Status | Models |
| ----- | ----- | ----- |
| [Managed Agents](https://platform.claude.com/docs/en/managed-agents/overview) | Beta | [All models](https://platform.claude.com/docs/en/models/overview) |

### Required beta headers

[Beta headers overview](https://platform.claude.com/docs/en/api/beta-headers)

Beta headers allow you to access experimental features and new model capabilities before they become part of the standard API.

* `managed-agents-2026-04-01`

### Data handling

[Data handling overview](https://platform.claude.com/docs/en/manage-claude/api-and-data-retention#feature-eligibility)

| Item | Zero data retention | HIPAA |
| ----- | ----- | ----- |
| Status | Not eligible | Not eligible |
| Details | Not eligible for ZDR, except for self-hosted Managed Agents under Legacy ZDR. Sessions are stateful resources; transcripts persist until you delete them. [Learn more](https://platform.claude.com/docs/en/managed-agents/self-hosted-data-and-access#how-long-data-is-kept) | Not eligible for HIPAA. Applies to all Managed Agents sub-features. |

Applicable endpoints:

* `/v1/agents`
* `/v1/sessions`
* `/v1/environments`