---
title: Claude API restrictions in limited sandboxes
url: https://platform.claude.com/docs/en/managed-agents/limited-sandbox-api-calls
description: Check whether the Claude API rejects calls from your limited cloud sandboxes, how the errors look, and what to do about them.
featureMetadata:
  topic:
    title: Managed Agents
    url: https://platform.claude.com/docs/en/managed-agents/overview
  status: beta
  betaHeader: managed-agents-2026-04-01
---

Suppose your agent runs a script in a cloud sandbox with `limited` networking, and the script calls the Messages API with a key from your company’s second Claude organization. The call fails with a 403 error, even though the key is valid and `api.anthropic.com` is an allowed host.

The Claude API rejects some calls that come from cloud sandboxes with [`limited` networking](https://platform.claude.com/docs/en/managed-agents/environments#networking). To keep them working, move them out of the sandbox. Before December 14, 2026, the API accepts many of these calls, including the one in the example, so move them before that date.

## When the Claude API restrictions affect you

The Claude API restrictions apply if `allowed_hosts` (java, php: `allowedHosts`; csharp, go: `AllowedHosts`) lets code in your sandbox reach `api.anthropic.com` and that code calls the Claude API. They matter, for example, when you:

* Use a key or token from another Claude organization in sandbox code
* Create or update agents, sessions, environments, or deployments from sandbox code
* Save vault credentials or change memory stores with API calls from sandbox code
* Redeem a fallback credit from sandbox code
* Run a self-hosted worker inside the sandbox

## How the Claude API restrictions work

Whether a call fails depends on what it does and which Claude organization owns its API key:

* **The session’s organization:** The organization that runs the session, including all of its workspaces.
* **Another organization:** Any other Claude organization, including a second one that your company owns. Access tokens and API keys from your [trusted organizations](https://platform.claude.com/docs/en/managed-agents/limited-sandbox-api-calls/migration#trust-another-organization) don’t count, except when a call triggers a Claude Code routine.

Some calls fail with a key from any organization. Other calls fail when another organization owns the key:

| Example call from the sandbox | Key from the session’s organization | Key from another organization |
| ----- | ----- | ----- |
| Delete a memory store | Fails | Fails |
| Read a session | Not affected | Fails |

For the list of calls, their errors, and when the errors apply, see [Claude API calls that fail from limited sandboxes](https://platform.claude.com/docs/en/managed-agents/limited-sandbox-api-calls/rejected-calls).

## What you’ll see

A listed call returns a 400, 403, or 404 error. The Messages API call in the opening example returns a 403 error with this message:

```text wrap
Access restricted by network policy. Contact IT Administrator.
```

To match another message to its call and fix, use [Troubleshoot Claude API calls from limited sandboxes](https://platform.claude.com/docs/en/managed-agents/limited-sandbox-api-calls/troubleshooting).

## What to do

<Warning>
  Do not replace another organization’s key with an API key or access token from the session’s organization. For the reason, see step 4 of [Find and move the calls](https://platform.claude.com/docs/en/managed-agents/limited-sandbox-api-calls/migration#find-and-move-the-calls).
</Warning>

Find the calls that the restrictions affect and move them out of the sandbox. [Move Claude API calls out of limited sandboxes](https://platform.claude.com/docs/en/managed-agents/limited-sandbox-api-calls/migration) has the steps and the replacement for each kind of call. If you can’t move a call, check whether you can [trust the organization that owns its credential](https://platform.claude.com/docs/en/managed-agents/limited-sandbox-api-calls/migration#trust-another-organization) instead.

## Considerations

* **A call that works might still need to move:** Some errors reach sandboxes in stages, as [When the errors apply](https://platform.claude.com/docs/en/managed-agents/limited-sandbox-api-calls/rejected-calls#when-the-errors-apply) describes.
* **Other credentials can fail too:** Claude API access tokens and other Claude credentials can also fail on the listed calls. For each kind, see [Credentials other than API keys](https://platform.claude.com/docs/en/managed-agents/limited-sandbox-api-calls/rejected-calls#credentials-other-than-api-keys).
* **Mounted memory stores keep working:** The memory store restrictions apply only to Claude API calls. For what the agent can still do, see [Calls that these errors do not affect](https://platform.claude.com/docs/en/managed-agents/limited-sandbox-api-calls/rejected-calls#calls-that-these-errors-do-not-affect).

## More on Claude API restrictions

<CardGroup cols={3}>
  <Card title="Move Claude API calls out of limited sandboxes" icon="arrow-right" href="https://platform.claude.com/docs/en/managed-agents/limited-sandbox-api-calls/migration">
    Find the calls in your sandbox code and move them
  </Card>

  <Card title="Troubleshoot Claude API calls from limited sandboxes" icon="wrench" href="https://platform.claude.com/docs/en/managed-agents/limited-sandbox-api-calls/troubleshooting">
    Match an error to its cause and fix
  </Card>

  <Card title="Claude API calls that fail from limited sandboxes" icon="list" href="https://platform.claude.com/docs/en/managed-agents/limited-sandbox-api-calls/rejected-calls">
    Look up calls that fail, their errors, and when the errors apply
  </Card>
</CardGroup>