---
title: Custom tools in self-hosted sandboxes
url: https://platform.claude.com/docs/en/managed-agents/self-hosted-sandboxes-custom-tools
description: Serve custom tools from a self-hosted sandbox worker, and wrap an MCP server inside your network as custom tools without running a tunnel.
featureMetadata:
  topic:
    title: Managed Agents
    url: https://platform.claude.com/docs/en/managed-agents/overview
  status: beta
  betaHeader: managed-agents-2026-04-01
  zdr:
    eligibility: not-eligible
    note: Not eligible for ZDR, except for self-hosted Managed Agents under Legacy ZDR. Sessions are stateful resources; transcripts persist until you delete them.
  supportedModels:
    - claude-fable-5-2
    - claude-mythos-5-2
    - claude-fable-5-1
    - claude-mythos-5-1
    - claude-fable-5
    - claude-mythos-5
    - claude-mythos-preview
    - claude-opus-5-6
    - claude-opus-5-5
    - claude-opus-5
    - claude-sonnet-5-6
    - claude-sonnet-5-5
    - claude-sonnet-5
    - claude-haiku-5-5
    - claude-haiku-4-5-20251001
    - claude-opus-4-8
    - claude-opus-4-7
    - claude-opus-4-6
    - claude-sonnet-4-6
    - claude-opus-4-5-20251101
  supportedPlatforms:
    Claude API: beta
    Claude Platform on AWS: beta
---

[Custom tools](https://platform.claude.com/docs/en/managed-agents/tools#custom-tools) are tools your own code runs: the agent emits an `agent.custom_tool_use` event and waits for a matching `user.custom_tool_result`. Your worker can be that code. Because it runs inside your sandbox, the tool reaches the internal services, credentials, and network egress you configured for the sandbox, and nothing more.

The environment key authorizes posting custom tool results, so your Claude API key stays off the worker host.

To serve custom tools from a prebuilt worker, you need the SDK worker. The `ant` CLI worker has no way to register a custom tool implementation. In the sandbox-per-session pattern, [run the SDK worker inside the sandbox](https://platform.claude.com/docs/en/managed-agents/self-hosted-sandboxes-per-session#run-the-sdk-worker-inside-the-sandbox).

## Serve a custom tool

<Steps>
  <Step title="Declare the tool on the agent">
    Add a `custom` entry to the agent’s `tools` whose `name` matches the tool your worker registers. See [Custom tools](https://platform.claude.com/docs/en/managed-agents/tools#custom-tools) for the full declaration shape.

    ```json
    {
      "type": "custom",
      "name": "get_order_status",
      "description": "Look up an order in the internal fulfillment system by order ID.",
      "input_schema": {
        "type": "object",
        "properties": {
          "order_id": { "type": "string", "description": "The order ID" }
        },
        "required": ["order_id"]
      }
    }
    ```
  </Step>

  <Step title="Register the implementation with the worker">
    This step uses [`EnvironmentWorker`](https://platform.claude.com/docs/en/managed-agents/self-hosted-sandboxes-reference#environment-worker), which only the Python, TypeScript, and Go SDKs have. Pass the tool alongside the built-in toolset through the worker’s `tools` (go: `ToolsFunc`) factory. The samples use `/workspace` as the working directory, which must exist before the worker starts. [Run an always-on worker](https://platform.claude.com/docs/en/managed-agents/self-hosted-sandboxes-workers#run-an-always-on-worker) says how to create the directory and what to use on macOS.

    <CodeGroup exclude="shell, csharp, java, php, ruby">
      <CodeGroupItem language="cURL">
        A worker is a long-running process, not a single HTTP request. To serve custom tools, use `EnvironmentWorker` in the Python, TypeScript, or Go SDK.
      </CodeGroupItem>

      <CodeGroupItem language="CLI">
        The `ant` CLI worker can’t serve custom tools. Use `EnvironmentWorker` in the Python, TypeScript, or Go SDK.
      </CodeGroupItem>

      ```python Python
      import asyncio
      import os
      from anthropic import AsyncAnthropic, beta_async_tool
      from anthropic.lib.environments import EnvironmentWorker
      from anthropic.lib.tools.agent_toolset import beta_agent_toolset_20260401


      @beta_async_tool
      async def get_order_status(order_id: str) -> str:
          """Look up an order in the internal fulfillment system by order ID."""
          # Runs on the worker host: call anything the sandbox can reach.
          return f"Order {order_id}: shipped"


      async def main() -> None:
          environment_key = os.environ["ANTHROPIC_ENVIRONMENT_KEY"]
          environment_id = os.environ["ANTHROPIC_ENVIRONMENT_ID"]
          async with AsyncAnthropic(auth_token=environment_key) as client:
              await EnvironmentWorker(
                  client,
                  environment_id=environment_id,
                  environment_key=environment_key,
                  workdir="/workspace",
                  tools=lambda env: [*beta_agent_toolset_20260401(env), get_order_status],
              ).run()


      asyncio.run(main())
      ```

      ```typescript TypeScript
      import Anthropic from "@anthropic-ai/sdk";
      import { EnvironmentWorker } from "@anthropic-ai/sdk/helpers/beta/environments";
      import { betaTool } from "@anthropic-ai/sdk/helpers/beta/json-schema";
      import { betaAgentToolset20260401 } from "@anthropic-ai/sdk/tools/agent-toolset/node";

      const getOrderStatus = betaTool({
        name: "get_order_status",
        description: "Look up an order in the internal fulfillment system by order ID.",
        inputSchema: {
          type: "object",
          properties: { order_id: { type: "string", description: "The order ID" } },
          required: ["order_id"]
        },
        // Runs on the worker host: call anything the sandbox can reach.
        run: async ({ order_id }) => `Order ${order_id}: shipped`
      });

      const environmentKey = process.env.ANTHROPIC_ENVIRONMENT_KEY!;
      const environmentId = process.env.ANTHROPIC_ENVIRONMENT_ID!;
      const client = new Anthropic({ authToken: environmentKey });
      const controller = new AbortController();
      process.once("SIGTERM", () => controller.abort());

      await new EnvironmentWorker({
        client,
        environmentId,
        environmentKey,
        workdir: "/workspace",
        signal: controller.signal,
        tools: (ctx) => [...betaAgentToolset20260401(ctx), getOrderStatus]
      }).run();
      ```

      <CodeGroupItem language="C#">
        The C# SDK does not have `EnvironmentWorker`. To answer custom tool calls from your own code, send each result on the session’s event stream, as in [Return a custom tool result](https://platform.claude.com/docs/en/managed-agents/events-and-streaming#return-a-custom-tool-result).
      </CodeGroupItem>

      ```go Go
      package main

      import (
      	"context"
      	"log"
      	"os"
      	"os/signal"
      	"syscall"

      	"github.com/anthropics/anthropic-sdk-go/v2"
      	"github.com/anthropics/anthropic-sdk-go/v2/lib/environments"
      	"github.com/anthropics/anthropic-sdk-go/v2/option"
      	"github.com/anthropics/anthropic-sdk-go/v2/toolrunner"
      	"github.com/anthropics/anthropic-sdk-go/v2/tools/agenttoolset"
      )

      type orderStatusInput struct {
      	OrderID string `json:"order_id"`
      }

      func main() {
      	environmentKey := os.Getenv("ANTHROPIC_ENVIRONMENT_KEY")
      	environmentID := os.Getenv("ANTHROPIC_ENVIRONMENT_ID")

      	ctx, stop := signal.NotifyContext(context.Background(), os.Interrupt, syscall.SIGTERM)
      	defer stop()

      	getOrderStatus := toolrunner.NewBetaTool(
      		"get_order_status",
      		"Look up an order in the internal fulfillment system by order ID.",
      		anthropic.BetaToolInputSchemaParam{
      			Properties: map[string]any{
      				"order_id": map[string]any{"type": "string", "description": "The order ID"},
      			},
      			Required: []string{"order_id"},
      		},
      		// Runs on the worker host: call anything the sandbox can reach.
      		func(ctx context.Context, input orderStatusInput) (anthropic.BetaToolResultBlockParamContentUnion, error) {
      			return anthropic.BetaToolResultBlockParamContentUnion{
      				OfText: &anthropic.BetaTextBlockParam{Text: "Order " + input.OrderID + ": shipped"},
      			}, nil
      		},
      	)

      	client := anthropic.NewClient(option.WithAuthToken(environmentKey))

      	worker := environments.NewEnvironmentWorker(client, environments.EnvironmentWorkerOptions{
      		EnvironmentID:  environmentID,
      		EnvironmentKey: environmentKey,
      		Workdir:        "/workspace",
      		ToolsFunc: func(env *agenttoolset.AgentToolContext) []anthropic.BetaTool {
      			return append(agenttoolset.BetaAgentToolset20260401(env), getOrderStatus)
      		},
      	})
      	if err := worker.Run(ctx); err != nil {
      		log.Fatalf("worker: %v", err)
      	}
      }
      ```

      <CodeGroupItem language="Java">
        The Java SDK does not have `EnvironmentWorker`. To answer custom tool calls from your own code, send each result on the session’s event stream, as in [Return a custom tool result](https://platform.claude.com/docs/en/managed-agents/events-and-streaming#return-a-custom-tool-result).
      </CodeGroupItem>

      <CodeGroupItem language="PHP">
        The PHP SDK does not have `EnvironmentWorker`. To answer custom tool calls from your own code, send each result on the session’s event stream, as in [Return a custom tool result](https://platform.claude.com/docs/en/managed-agents/events-and-streaming#return-a-custom-tool-result).
      </CodeGroupItem>

      <CodeGroupItem language="Ruby">
        The Ruby SDK does not have `EnvironmentWorker`. To answer custom tool calls from your own code, send each result on the session’s event stream, as in [Return a custom tool result](https://platform.claude.com/docs/en/managed-agents/events-and-streaming#return-a-custom-tool-result).
      </CodeGroupItem>

      <CodeGroupItem language="Rust">
        The Rust SDK does not have `EnvironmentWorker`. To answer custom tool calls from your own code, send each result on the session’s event stream, as in [Return a custom tool result](https://platform.claude.com/docs/en/managed-agents/events-and-streaming#return-a-custom-tool-result).
      </CodeGroupItem>
    </CodeGroup>
  </Step>
</Steps>

The worker answers only the tools registered with it. If you declare a tool on the agent but no worker or client serves it, the session pauses with a `requires_action` stop reason. It stays paused until something posts the result. See [Answer tool calls that pause the session](https://platform.claude.com/docs/en/managed-agents/events-and-streaming#answer-tool-calls-that-pause-the-session) for the event flow.

On Claude Models on Google Cloud (Anthropic managed), you [write your own worker](https://platform.claude.com/docs/en/managed-agents/self-hosted-sandboxes#worker-authentication-on-cloud-platforms), which uses Google Cloud credentials instead of the environment key. Have it send each custom tool’s result as a `user.custom_tool_result` event, as [Return a custom tool result](https://platform.claude.com/docs/en/managed-agents/events-and-streaming#return-a-custom-tool-result) describes.

In the SDK versions that [Act on the outcome of each call](https://platform.claude.com/docs/en/managed-agents/permission-policies#act-on-the-outcome-of-each-call) lists, the SDK worker acts on each custom tool call’s permission outcome. If you write your own worker, have it do the same.

## Wrap an MCP server as custom tools

The [MCP connector](https://platform.claude.com/docs/en/managed-agents/mcp-connector) connects to MCP servers from Anthropic’s side. A server must therefore expose an HTTP endpoint that Anthropic can reach, directly or through an [MCP tunnel](https://platform.claude.com/docs/en/agents-and-tools/mcp-tunnels/overview).

To use a server that only your network can reach, make the worker the MCP client instead and declare the server’s tools as custom tools. The MCP server needs no inbound connectivity from outside your network. Anthropic receives the tool definitions you declare on the agent, each call’s input, and the result your worker posts back.

At runtime the model calls a wrapped tool like any other custom tool:

1. The agent emits an `agent.custom_tool_use` event.
2. Inside your sandbox, the worker forwards the call, if it’s allowed, over its open MCP session to the server on your network.
3. The worker posts the server’s response as the `user.custom_tool_result`.

### Install an MCP SDK

The SDK’s [Client-side MCP helpers](https://platform.claude.com/docs/en/agents-and-tools/mcp-connector#client-side-mcp-helpers) convert the server’s tools into the runnable tools the worker accepts. Install an MCP SDK alongside the Anthropic SDK: `pip install "anthropic[mcp]" "mcp>=1.24"` (typescript: `npm install @modelcontextprotocol/sdk`; go: `go get github.com/modelcontextprotocol/go-sdk`; csharp: `dotnet add package ModelContextProtocol`; java: `com.anthropic:anthropic-java-mcp`; php: `composer require mcp/sdk`; ruby: `bundle add mcp faraday event_stream_parser`; rust: `cargo add rmcp --features client,transport-streamable-http-client-reqwest`).

The examples connect without authentication. To send credentials, configure the `http_client` (typescript: `requestInit`; go: `HTTPClient`; csharp: `AdditionalHeaders`; java: `.customizeRequest()`; php, ruby: `headers`; rust: `.custom_headers()`) you hand to the MCP transport.

### Declare and serve the tools

<Steps>
  <Step title="Declare the server’s tools on the agent">
    List the MCP server’s tools and declare each one as a `custom` tool. The MCP `name`, `description`, and `inputSchema` map one to one onto the custom tool’s fields. If the server paginates its tool list, declare every page; the worker must list the same pages.

    Custom tools default to `always_allow`, not the MCP toolset’s default of `always_ask`. The following example sets no `permission_policy` (java, php: `permissionPolicy`; csharp, go: `PermissionPolicy`), so add one to each tool.

    <CodeGroup exclude="shell">
      <CodeGroupItem language="cURL">
        Listing an MCP server’s tools and declaring each one needs more logic than a single shell command. Use an MCP SDK and the Anthropic SDK to run it.
      </CodeGroupItem>

      <CodeGroupItem language="CLI">
        Listing an MCP server’s tools and declaring each one needs more logic than a single shell command. Use an MCP SDK and the Anthropic SDK to run it.
      </CodeGroupItem>

      ```python Python
      import asyncio
      from typing import Any, cast
      from anthropic import AsyncAnthropic
      from anthropic.types.beta import BetaManagedAgentsCustomToolParams
      from mcp import ClientSession, types

      # Requires mcp >= 1.24, which renamed streamablehttp_client to streamable_http_client.
      from mcp.client.streamable_http import streamable_http_client

      MCP_SERVER_URL = "http://mcp.internal.example.com:8000/mcp"


      def to_custom_tool(tool: types.Tool) -> BetaManagedAgentsCustomToolParams:
          # The MCP fields map one to one onto a custom tool declaration. The cast
          # hands the schema dictionary to the SDK's typed parameter unchanged.
          return {
              "type": "custom",
              "name": tool.name,
              "description": tool.description or tool.name,
              "input_schema": cast(Any, tool.inputSchema),
          }


      async def main() -> None:
          # Run this wherever you create agents, not on the worker host: it
          # authenticates with your Claude API key (ANTHROPIC_API_KEY).
          async with (
              streamable_http_client(MCP_SERVER_URL) as (read, write, _),
              ClientSession(read, write) as mcp_session,
              AsyncAnthropic() as client,
          ):
              await mcp_session.initialize()
              listed = await mcp_session.list_tools()
              agent = await client.beta.agents.create(
                  name="Internal tools agent",
                  model="claude-opus-5-6",
                  tools=[
                      {
                          "type": "agent_toolset_20260401",
                          "configs": [
                              {"name": "web_search", "enabled": False},
                              {"name": "web_fetch", "enabled": False},
                          ],
                      },
                      *[to_custom_tool(tool) for tool in listed.tools],
                  ],
              )
              print(agent.id)


      asyncio.run(main())
      ```

      ```typescript TypeScript
      import Anthropic from "@anthropic-ai/sdk";
      import { Client } from "@modelcontextprotocol/sdk/client/index.js";
      import { StreamableHTTPClientTransport } from "@modelcontextprotocol/sdk/client/streamableHttp.js";

      const MCP_SERVER_URL = "http://mcp.internal.example.com:8000/mcp";

      // Run this wherever you create agents, not on the worker host: it
      // authenticates with your Claude API key (ANTHROPIC_API_KEY).
      const client = new Anthropic();

      const mcpClient = new Client({ name: "declare-agent-tools", version: "1.0.0" });
      await mcpClient.connect(new StreamableHTTPClientTransport(new URL(MCP_SERVER_URL)));
      const { tools } = await mcpClient.listTools();

      const agent = await client.beta.agents.create({
        name: "Internal tools agent",
        model: "claude-opus-5-6",
        tools: [
          {
            type: "agent_toolset_20260401",
            configs: [
              { name: "web_search", enabled: false },
              { name: "web_fetch", enabled: false }
            ]
          },
          // The MCP fields map one to one onto a custom tool declaration.
          ...tools.map((tool) => ({
            type: "custom" as const,
            name: tool.name,
            description: tool.description || tool.name,
            input_schema: tool.inputSchema
          }))
        ]
      });
      console.log(agent.id);

      await mcpClient.close();
      ```

      ```csharp C#
      using System.Text.Json;
      using Anthropic;
      using Anthropic.Models.Beta.Agents;
      using ModelContextProtocol.Client;

      const string McpServerUrl = "http://mcp.internal.example.com:8000/mcp";

      // Run this wherever you create agents, not on the worker host: it
      // authenticates with your Claude API key (ANTHROPIC_API_KEY).
      var client = new AnthropicClient();

      await using var mcpClient = await McpClient.CreateAsync(
          new HttpClientTransport(new HttpClientTransportOptions { Endpoint = new Uri(McpServerUrl) })
      );
      var mcpTools = await mcpClient.ListToolsAsync();

      List<Tool> tools =
      [
          new BetaManagedAgentsAgentToolset20260401Params
          {
              Configs =
              [
                  new BetaManagedAgentsWebSearchToolConfigParams { Enabled = false },
                  new BetaManagedAgentsWebFetchToolConfigParams { Enabled = false },
              ],
          },
      ];
      foreach (var tool in mcpTools)
      {
          var description = tool.Description;
          if (string.IsNullOrEmpty(description))
          {
              description = tool.Name;
          }

          // The MCP fields map one to one onto a custom tool declaration. The
          // schema's keywords pass to the SDK unchanged.
          tools.Add(
              new BetaManagedAgentsCustomToolParams
              {
                  Name = tool.Name,
                  Description = description,
                  InputSchema = new(
                      tool.ProtocolTool.InputSchema.Deserialize<Dictionary<string, JsonElement>>()!
                  ),
              }
          );
      }

      var agent = await client.Beta.Agents.Create(new()
      {
          Name = "Internal tools agent",
          Model = BetaManagedAgentsModel.ClaudeOpus5_6,
          Tools = tools,
      });
      Console.WriteLine(agent.ID);
      ```

      ```go Go
      package main

      import (
      	"context"
      	"encoding/json"
      	"fmt"
      	"log"

      	"github.com/anthropics/anthropic-sdk-go/v2"
      	mcpsdk "github.com/modelcontextprotocol/go-sdk/mcp"
      )

      const mcpServerURL = "http://mcp.internal.example.com:8000/mcp"

      // toCustomTool maps one MCP tool definition onto a custom tool declaration.
      // The fields map one to one: the typed parameter carries `properties` and
      // `required`, and every other JSON Schema keyword the server emits travels in
      // ExtraFields so the declared schema matches the server's schema.
      func toCustomTool(tool *mcpsdk.Tool) (anthropic.BetaAgentNewParamsToolUnion, error) {
      	raw, err := json.Marshal(tool.InputSchema)
      	if err != nil {
      		return anthropic.BetaAgentNewParamsToolUnion{}, err
      	}
      	var schema map[string]any
      	if err := json.Unmarshal(raw, &schema); err != nil {
      		return anthropic.BetaAgentNewParamsToolUnion{}, err
      	}

      	inputSchema := anthropic.BetaManagedAgentsCustomToolInputSchemaParam{ExtraFields: map[string]any{}}
      	for keyword, value := range schema {
      		switch keyword {
      		case "type":
      			// The parameter type always marshals "type": "object".
      		case "properties":
      			properties, _ := value.(map[string]any)
      			inputSchema.Properties = properties
      		case "required":
      			entries, _ := value.([]any)
      			for _, entry := range entries {
      				if name, isString := entry.(string); isString {
      					inputSchema.Required = append(inputSchema.Required, name)
      				}
      			}
      		default:
      			inputSchema.ExtraFields[keyword] = value
      		}
      	}

      	description := tool.Description
      	if description == "" {
      		description = tool.Name
      	}
      	return anthropic.BetaAgentNewParamsToolUnion{
      		OfCustom: &anthropic.BetaManagedAgentsCustomToolParams{
      			Name:        tool.Name,
      			Description: description,
      			InputSchema: inputSchema,
      		},
      	}, nil
      }

      func main() {
      	ctx := context.Background()

      	// Run this wherever you create agents, not on the worker host: it
      	// authenticates with your Claude API key (ANTHROPIC_API_KEY).
      	client := anthropic.NewClient()

      	mcpClient := mcpsdk.NewClient(&mcpsdk.Implementation{Name: "declare-agent-tools", Version: "1.0.0"}, nil)
      	session, err := mcpClient.Connect(ctx, &mcpsdk.StreamableClientTransport{Endpoint: mcpServerURL}, nil)
      	if err != nil {
      		log.Fatalf("connect to MCP server: %v", err)
      	}
      	defer session.Close()

      	listed, err := session.ListTools(ctx, nil)
      	if err != nil {
      		log.Fatalf("list MCP tools: %v", err)
      	}

      	tools := []anthropic.BetaAgentNewParamsToolUnion{
      		{OfAgentToolset20260401: &anthropic.BetaManagedAgentsAgentToolset20260401Params{
      			Configs: []anthropic.BetaManagedAgentsAgentToolConfigParamsUnion{
      				{OfWebSearch: &anthropic.BetaManagedAgentsWebSearchToolConfigParams{
      					Enabled: anthropic.Bool(false),
      				}},
      				{OfWebFetch: &anthropic.BetaManagedAgentsWebFetchToolConfigParams{
      					Enabled: anthropic.Bool(false),
      				}},
      			},
      		}},
      	}
      	for _, tool := range listed.Tools {
      		custom, err := toCustomTool(tool)
      		if err != nil {
      			log.Fatalf("convert MCP tool %s: %v", tool.Name, err)
      		}
      		tools = append(tools, custom)
      	}

      	agent, err := client.Beta.Agents.New(ctx, anthropic.BetaAgentNewParams{
      		Name:  "Internal tools agent",
      		Model: anthropic.BetaManagedAgentsModelConfigParams{ID: anthropic.BetaManagedAgentsModelClaudeOpus5_6},
      		Tools: tools,
      	})
      	if err != nil {
      		log.Fatalf("create agent: %v", err)
      	}
      	fmt.Println(agent.ID)
      }
      ```

      ```java Java
      import com.anthropic.client.okhttp.AnthropicOkHttpClient;
      import com.anthropic.core.JsonValue;
      import com.anthropic.models.beta.agents.AgentCreateParams;
      import com.anthropic.models.beta.agents.BetaManagedAgentsAgentToolset20260401Params;
      import com.anthropic.models.beta.agents.BetaManagedAgentsCustomToolInputSchema;
      import com.anthropic.models.beta.agents.BetaManagedAgentsCustomToolParams;
      import com.anthropic.models.beta.agents.BetaManagedAgentsModel;
      import com.anthropic.models.beta.agents.BetaManagedAgentsWebFetchToolConfigParams;
      import com.anthropic.models.beta.agents.BetaManagedAgentsWebSearchToolConfigParams;
      import io.modelcontextprotocol.client.McpClient;
      import io.modelcontextprotocol.client.transport.HttpClientStreamableHttpTransport;
      import io.modelcontextprotocol.spec.McpSchema;

      // The MCP fields map one to one onto a custom tool declaration. The MCP Java
      // SDK keeps only these top-level keywords of a tool's input schema: type,
      // properties, required, additionalProperties, $defs, and definitions.
      BetaManagedAgentsCustomToolParams toCustomTool(McpSchema.Tool tool) {
          var description = tool.description();
          if (description == null || description.isEmpty()) {
              description = tool.name();
          }

          return BetaManagedAgentsCustomToolParams.builder()
              .name(tool.name())
              .description(description)
              .inputSchema(JsonValue.from(tool.inputSchema())
                  .convert(BetaManagedAgentsCustomToolInputSchema.class))
              .build();
      }

      void main() {
          // Run this wherever you create agents, not on the worker host: it
          // authenticates with your Claude API key (ANTHROPIC_API_KEY).
          var client = AnthropicOkHttpClient.fromEnv();

          // The MCP server's address, then the path of its MCP endpoint.
          var transport = HttpClientStreamableHttpTransport.builder("http://mcp.internal.example.com:8000")
              .endpoint("/mcp")
              .build();
          try (var mcpClient = McpClient.sync(transport)
                  .clientInfo(new McpSchema.Implementation("declare-agent-tools", "1.0.0"))
                  .build()) {
              mcpClient.initialize();

              var params = AgentCreateParams.builder()
                  .name("Internal tools agent")
                  .model(BetaManagedAgentsModel.CLAUDE_OPUS_5_6)
                  .addTool(BetaManagedAgentsAgentToolset20260401Params.builder()
                      .addConfig(BetaManagedAgentsWebSearchToolConfigParams.builder()
                          .enabled(false)
                          .build())
                      .addConfig(BetaManagedAgentsWebFetchToolConfigParams.builder()
                          .enabled(false)
                          .build())
                      .build());
              for (var tool : mcpClient.listTools().tools()) {
                  params.addTool(toCustomTool(tool));
              }

              var agent = client.beta().agents().create(params.build());
              IO.println(agent.id());
          }
      }
      ```

      ```php PHP
      use Anthropic\Beta\Agents\BetaManagedAgentsAgentToolset20260401Params;
      use Anthropic\Beta\Agents\BetaManagedAgentsModel;
      use Anthropic\Beta\Agents\BetaManagedAgentsWebFetchToolConfigParams;
      use Anthropic\Beta\Agents\BetaManagedAgentsWebSearchToolConfigParams;
      use Anthropic\Client as Anthropic;
      use Mcp\Client as McpClient;
      use Mcp\Client\Transport\HttpTransport;

      $mcpServerUrl = 'http://mcp.internal.example.com:8000/mcp';

      // Run this wherever you create agents, not on the worker host: it
      // authenticates with your Claude API key (ANTHROPIC_API_KEY).
      $client = new Anthropic();

      $mcpClient = McpClient::builder()->build();
      $mcpClient->connect(new HttpTransport($mcpServerUrl));

      $tools = [
          BetaManagedAgentsAgentToolset20260401Params::with(
              configs: [
                  BetaManagedAgentsWebSearchToolConfigParams::with(enabled: false),
                  BetaManagedAgentsWebFetchToolConfigParams::with(enabled: false),
              ],
          ),
      ];
      foreach ($mcpClient->listTools()->tools as $tool) {
          // The MCP fields map one to one onto a custom tool declaration. The
          // schema's keywords pass to the SDK unchanged.
          $tools[] = [
              'type' => 'custom',
              'name' => $tool->name,
              'description' => $tool->description ?: $tool->name,
              'inputSchema' => $tool->inputSchema,
          ];
      }

      $agent = $client->beta->agents->create(
          name: 'Internal tools agent',
          model: BetaManagedAgentsModel::CLAUDE_OPUS_5_6,
          tools: $tools,
      );
      echo $agent->id, "\n";

      $mcpClient->disconnect();
      ```

      ```ruby Ruby
      require "anthropic"
      require "mcp"

      MCP_SERVER_URL = "http://mcp.internal.example.com:8000/mcp"

      # Run this wherever you create agents, not on the worker host: it
      # authenticates with your Claude API key (ANTHROPIC_API_KEY).
      client = Anthropic::Client.new

      transport = MCP::Client::HTTP.new(url: MCP_SERVER_URL)
      mcp_client = MCP::Client.new(transport: transport)
      mcp_client.connect

      custom_tools = mcp_client.tools.map do |tool|
        description = tool.description
        description = tool.name if description.nil? || description.empty?

        # The MCP fields map one to one onto a custom tool declaration. The
        # schema's keywords pass to the SDK unchanged.
        {
          type: :custom,
          name: tool.name,
          description: description,
          input_schema: tool.input_schema
        }
      end

      agent = client.beta.agents.create(
        name: "Internal tools agent",
        model: Anthropic::Beta::BetaManagedAgentsModel::CLAUDE_OPUS_5_6,
        tools: [
          {
            type: :agent_toolset_20260401,
            configs: [
              {name: :web_search, enabled: false},
              {name: :web_fetch, enabled: false}
            ]
          },
          *custom_tools
        ]
      )
      puts agent.id

      transport.close
      ```

      ```rust Rust
      // cargo add rmcp --features client,transport-streamable-http-client-reqwest
      use anthropic::{
          Client,
          types::beta::agents::{
              AgentCreateParams, BetaManagedAgentsAgentToolset20260401Params,
              BetaManagedAgentsCustomToolInputSchema, BetaManagedAgentsCustomToolParams,
              BetaManagedAgentsModel, BetaManagedAgentsWebFetchToolConfigParams,
              BetaManagedAgentsWebSearchToolConfigParams,
          },
      };
      use rmcp::{ServiceExt, transport::StreamableHttpClientTransport};

      const MCP_SERVER_URL: &str = "http://mcp.internal.example.com:8000/mcp";

      #[tokio::main]
      async fn main() -> anyhow::Result<()> {
          // Run this wherever you create agents, not on the worker host.
          let client = Client::from_env()?;

          let transport = StreamableHttpClientTransport::from_uri(MCP_SERVER_URL);
          let mcp_client = ().serve(transport).await?;

          let toolset = BetaManagedAgentsAgentToolset20260401Params::new()
              .add_config(BetaManagedAgentsWebSearchToolConfigParams::new().enabled(false))
              .add_config(BetaManagedAgentsWebFetchToolConfigParams::new().enabled(false));
          let mut params = AgentCreateParams::builder()
              .name("Internal tools agent")
              .model(BetaManagedAgentsModel::ClaudeOpus5_6)
              .add_tool(toolset)
              .build();

          for tool in mcp_client.list_all_tools().await? {
              // The MCP fields map one to one onto a custom tool declaration. The
              // schema's keywords pass to the SDK unchanged.
              let schema = BetaManagedAgentsCustomToolInputSchema::try_from(tool.schema_as_json_value())?;
              let description = tool.description.filter(|text| !text.is_empty());
              let custom_tool = BetaManagedAgentsCustomToolParams::builder()
                  .name(tool.name.clone())
                  .description(description.unwrap_or(tool.name))
                  .input_schema(schema)
                  .build();
              params = params.add_tool(custom_tool);
          }

          let agent = client.beta().agents().create(params).await?;
          println!("{}", agent.id);

          mcp_client.cancel().await?;

          Ok(())
      }
      ```
    </CodeGroup>
  </Step>

  <Step title="Serve the tools from the worker">
    This step uses `EnvironmentWorker`, which only the Python, TypeScript, and Go SDKs have. Connect to the same MCP server at startup. Convert its tools with `async_mcp_tool()` (typescript: `mcpTools()`; go: `mcp.NewBetaTools()`), and register them alongside `beta_agent_toolset_20260401()` (typescript: `betaAgentToolset20260401()`; go: `agenttoolset.BetaAgentToolset20260401()`). Keep one MCP session open for the life of the worker.

    The samples use `/workspace` as the working directory, which must exist before the worker starts. [Run an always-on worker](https://platform.claude.com/docs/en/managed-agents/self-hosted-sandboxes-workers#run-an-always-on-worker) says how to create the directory and what to use on macOS.

    <CodeGroup exclude="shell, csharp, java, php, ruby">
      <CodeGroupItem language="cURL">
        A worker is a long-running process, not a single HTTP request. To serve custom tools, use `EnvironmentWorker` in the Python, TypeScript, or Go SDK.
      </CodeGroupItem>

      <CodeGroupItem language="CLI">
        The `ant` CLI worker can’t serve custom tools. Use `EnvironmentWorker` in the Python, TypeScript, or Go SDK.
      </CodeGroupItem>

      ```python Python
      import asyncio
      import os
      from datetime import timedelta
      from anthropic import AsyncAnthropic
      from anthropic.lib.environments import EnvironmentWorker
      from anthropic.lib.tools.agent_toolset import beta_agent_toolset_20260401
      from anthropic.lib.tools.mcp import async_mcp_tool
      from mcp import ClientSession

      # Requires mcp >= 1.24, which renamed streamablehttp_client to streamable_http_client.
      from mcp.client.streamable_http import streamable_http_client

      MCP_SERVER_URL = "http://mcp.internal.example.com:8000/mcp"


      async def main() -> None:
          environment_key = os.environ["ANTHROPIC_ENVIRONMENT_KEY"]
          environment_id = os.environ["ANTHROPIC_ENVIRONMENT_ID"]
          # Connect to the MCP server once at startup and keep the session open for
          # the life of the worker. The timeout turns a hung tool call into an error
          # result instead of a stalled call.
          async with (
              streamable_http_client(MCP_SERVER_URL) as (read, write, _),
              ClientSession(
                  read, write, read_timeout_seconds=timedelta(seconds=60)
              ) as mcp_session,
              AsyncAnthropic(auth_token=environment_key) as client,
          ):
              await mcp_session.initialize()
              listed = await mcp_session.list_tools()
              mcp_tools = [async_mcp_tool(tool, mcp_session) for tool in listed.tools]
              await EnvironmentWorker(
                  client,
                  environment_id=environment_id,
                  environment_key=environment_key,
                  workdir="/workspace",
                  tools=lambda env: [*beta_agent_toolset_20260401(env), *mcp_tools],
              ).run()


      asyncio.run(main())
      ```

      ```typescript TypeScript
      import Anthropic from "@anthropic-ai/sdk";
      import { EnvironmentWorker } from "@anthropic-ai/sdk/helpers/beta/environments";
      import {
        mcpTools,
        type MCPCallToolResultLike,
        type MCPClientLike
      } from "@anthropic-ai/sdk/helpers/beta/mcp";
      import { betaAgentToolset20260401 } from "@anthropic-ai/sdk/tools/agent-toolset/node";
      import { Client } from "@modelcontextprotocol/sdk/client/index.js";
      import { StreamableHTTPClientTransport } from "@modelcontextprotocol/sdk/client/streamableHttp.js";

      const MCP_SERVER_URL = "http://mcp.internal.example.com:8000/mcp";

      const environmentKey = process.env.ANTHROPIC_ENVIRONMENT_KEY!;
      const environmentId = process.env.ANTHROPIC_ENVIRONMENT_ID!;
      const client = new Anthropic({ authToken: environmentKey });
      const controller = new AbortController();
      process.once("SIGTERM", () => controller.abort());

      // Connect to the MCP server once at startup and keep the connection open for
      // the life of the worker.
      const mcpClient = new Client({ name: "sandbox-worker", version: "1.0.0" });
      await mcpClient.connect(new StreamableHTTPClientTransport(new URL(MCP_SERVER_URL)));
      const { tools } = await mcpClient.listTools();

      // The MCP SDK's callTool return type includes a legacy result shape that
      // mcpTools does not accept, so narrow it.
      const mcpClientForTools: MCPClientLike = {
        callTool: (params) => mcpClient.callTool(params) as Promise<MCPCallToolResultLike>
      };

      await new EnvironmentWorker({
        client,
        environmentId,
        environmentKey,
        workdir: "/workspace",
        signal: controller.signal,
        tools: (ctx) => [...betaAgentToolset20260401(ctx), ...mcpTools(tools, mcpClientForTools)]
      }).run();
      ```

      <CodeGroupItem language="C#">
        The C# SDK does not have `EnvironmentWorker`.
      </CodeGroupItem>

      ```go Go
      package main

      import (
      	"context"
      	"log"
      	"os"
      	"os/signal"
      	"syscall"

      	"github.com/anthropics/anthropic-sdk-go/v2"
      	"github.com/anthropics/anthropic-sdk-go/v2/lib/environments"
      	"github.com/anthropics/anthropic-sdk-go/v2/mcp"
      	"github.com/anthropics/anthropic-sdk-go/v2/option"
      	"github.com/anthropics/anthropic-sdk-go/v2/tools/agenttoolset"
      	mcpsdk "github.com/modelcontextprotocol/go-sdk/mcp"
      )

      const mcpServerURL = "http://mcp.internal.example.com:8000/mcp"

      func main() {
      	environmentKey := os.Getenv("ANTHROPIC_ENVIRONMENT_KEY")
      	environmentID := os.Getenv("ANTHROPIC_ENVIRONMENT_ID")

      	ctx, stop := signal.NotifyContext(context.Background(), os.Interrupt, syscall.SIGTERM)
      	defer stop()

      	client := anthropic.NewClient(option.WithAuthToken(environmentKey))

      	// Connect to the MCP server once at startup and keep the session open for
      	// the life of the worker.
      	mcpClient := mcpsdk.NewClient(&mcpsdk.Implementation{Name: "sandbox-worker", Version: "1.0.0"}, nil)
      	session, err := mcpClient.Connect(ctx, &mcpsdk.StreamableClientTransport{Endpoint: mcpServerURL}, nil)
      	if err != nil {
      		log.Fatalf("connect to MCP server: %v", err)
      	}
      	defer session.Close()

      	listed, err := session.ListTools(ctx, nil)
      	if err != nil {
      		log.Fatalf("list MCP tools: %v", err)
      	}
      	mcpTools, err := mcp.NewBetaTools(listed.Tools, session)
      	if err != nil {
      		log.Fatalf("convert MCP tools: %v", err)
      	}

      	worker := environments.NewEnvironmentWorker(client, environments.EnvironmentWorkerOptions{
      		EnvironmentID:  environmentID,
      		EnvironmentKey: environmentKey,
      		Workdir:        "/workspace",
      		ToolsFunc: func(env *agenttoolset.AgentToolContext) []anthropic.BetaTool {
      			return append(agenttoolset.BetaAgentToolset20260401(env), mcpTools...)
      		},
      	})
      	if err := worker.Run(ctx); err != nil {
      		log.Fatalf("worker: %v", err)
      	}
      }
      ```

      <CodeGroupItem language="Java">
        The Java SDK does not have `EnvironmentWorker`.
      </CodeGroupItem>

      <CodeGroupItem language="PHP">
        The PHP SDK does not have `EnvironmentWorker`.
      </CodeGroupItem>

      <CodeGroupItem language="Ruby">
        The Ruby SDK does not have `EnvironmentWorker`.
      </CodeGroupItem>

      <CodeGroupItem language="Rust">
        The Rust SDK does not have `EnvironmentWorker`.
      </CodeGroupItem>
    </CodeGroup>
  </Step>
</Steps>

## Limits and behavior

### Tools are declared, not discovered at runtime

The worker lists the MCP server’s tools once at startup and cannot add tools to a running session. When the server’s tools change:

1. Declare them again, on the agent or on an idle session through [Updating the agent configuration](https://platform.claude.com/docs/en/managed-agents/session-operations#updating-the-agent-configuration).
2. Restart the worker.

### Declarations must fit the Managed Agents API

The MCP helpers keep the server’s names and descriptions, and most schemas pass through unchanged. Rename, trim, or inline where a declaration breaks one of these rules:

| Field | Rule |
| ----- | ----- |
| `name` | Unique within the agent. Letters, digits, underscores, and hyphens, 1–128 characters. Cannot match a built-in agent tool such as `bash` or `read`, or use the reserved `mcp__` or `ant__` prefix. |
| `description` | Required and non-empty. |
| `input_schema` | Accepts the JSON Schema keywords MCP servers commonly emit, such as `additionalProperties` and `title`. Rejects reference keywords such as `$ref` anywhere, and top-level `oneOf`, `anyOf`, and `allOf`. Property names use letters, digits, underscores, dots, and hyphens, 1–64 characters. |
| The agent’s `tools` array | At most 256 entries. Each wrapped tool is one entry, and the built-in toolset is one more. |

Two cases need extra work:

* **Two servers expose the same tool name:** Define the wrapper yourself under a prefixed name and have it call the server’s original tool name.
* **A generator such as Pydantic factors schemas into `$defs`:** Inline those schemas before you declare the tool.

### Tool failures surface as error tool results

When the MCP server reports a tool error, the worker posts an error tool result the model can react to. MCP content with no tool result equivalent, such as audio blocks and resource links, also surfaces as an error.

Set a timeout on the MCP client for a faster and clearer failure. See [A wrapped MCP tool call hangs](https://platform.claude.com/docs/en/managed-agents/self-hosted-sandboxes-operations#a-wrapped-mcp-tool-call-hangs) for what occurs without one.

### Wrap only servers you operate or trust

A wrapped tool’s name, description, and results enter the model’s context like any other tool’s. They are untrusted input that can influence what the agent does with its other tools, including `bash` on the worker host. Declare only the tools you intend the agent to use.