---
title: Deploy self-hosted workers
url: https://platform.claude.com/docs/en/managed-agents/self-hosted-sandboxes-workers
description: Choose how self-hosted sandbox workers claim work and where sessions run, then run an always-on worker or trigger workers from webhooks.
featureMetadata:
  topic:
    title: Managed Agents
    url: https://platform.claude.com/docs/en/managed-agents/overview
  status: beta
  betaHeader: managed-agents-2026-04-01
  zdr:
    eligibility: not-eligible
    note: Not eligible for ZDR, except for self-hosted Managed Agents under Legacy ZDR. Sessions are stateful resources; transcripts persist until you delete them.
  supportedModels:
    - claude-fable-5-2
    - claude-mythos-5-2
    - claude-fable-5-1
    - claude-mythos-5-1
    - claude-fable-5
    - claude-mythos-5
    - claude-mythos-preview
    - claude-opus-5-6
    - claude-opus-5-5
    - claude-opus-5
    - claude-sonnet-5-6
    - claude-sonnet-5-5
    - claude-sonnet-5
    - claude-haiku-5-5
    - claude-haiku-4-5-20251001
    - claude-opus-4-8
    - claude-opus-4-7
    - claude-opus-4-6
    - claude-sonnet-4-6
    - claude-opus-4-5-20251101
  supportedPlatforms:
    Claude API: beta
    Claude Platform on AWS: beta
---

The [self-hosted sandboxes quickstart](https://platform.claude.com/docs/en/managed-agents/self-hosted-sandboxes#quickstart) runs one `ant` CLI worker that polls continuously and runs every session in one process. This page helps you choose a deployment pattern and then covers always-on and webhook-triggered workers.

## Choose a deployment pattern

When deploying workers, you need to make two choices: how the worker claims work, and where each session runs.

**How the worker claims work:**

* **Always-on:** A long-running process polls the queue continuously. The process makes only outbound HTTPS requests, so you don’t expose an endpoint to Anthropic.
* **Webhook-triggered:** A handler wakes on `session.status_run_started` and starts polling. This avoids an idle poller, but requires a [webhook](https://platform.claude.com/docs/en/managed-agents/webhooks) endpoint that Anthropic can reach.

**Where each session runs:**

* **In process:** The worker that claims a session also runs its tool calls, in one shared working directory.
* **Sandbox per session:** A poller launches a fresh sandbox for each claimed session. Choose this for stronger isolation: a fresh filesystem, resource limits, or per-session network controls. See [Run one sandbox per session](https://platform.claude.com/docs/en/managed-agents/self-hosted-sandboxes-per-session), which also covers the Helm chart for Kubernetes.

The CLI and SDK workers support different combinations:

| Capability | `ant` CLI | SDK (Python, TypeScript, Go) |
| ----- | ----- | ----- |
| Always-on polling | Yes | Yes |
| Webhook-triggered | No | Yes |
| [Sandbox per session](https://platform.claude.com/docs/en/managed-agents/self-hosted-sandboxes-per-session) | Yes | Yes |
| [Memory stores](https://platform.claude.com/docs/en/managed-agents/self-hosted-sandboxes-memory) | Yes, with default sync settings | Yes, with configurable sync |
| [Custom tools](https://platform.claude.com/docs/en/managed-agents/self-hosted-sandboxes-custom-tools) | No | Yes |

See [Self-hosted worker reference](https://platform.claude.com/docs/en/managed-agents/self-hosted-sandboxes-reference) for every CLI flag and SDK option.

For more control, call the [Environments Work endpoints](https://platform.claude.com/docs/en/api/beta/environments/work) directly and implement your own worker. Your worker then does what the SDK workers do. Among other things, it acknowledges each work item, sends heartbeats, and downloads the agent’s skills. It runs only the tool calls that the session’s [permission policy](https://platform.claude.com/docs/en/managed-agents/permission-policies#see-how-each-call-was-evaluated) allows. It returns each result as a `user.tool_result` or `user.custom_tool_result` event. At the end, it stops the item. Use the worker’s source in the [Python SDK](https://github.com/anthropics/anthropic-sdk-python/tree/main/src/anthropic/lib/environments), the [TypeScript SDK](https://github.com/anthropics/anthropic-sdk-typescript/tree/main/src/lib/environments), or the [Go SDK](https://github.com/anthropics/anthropic-sdk-go/tree/main/lib/environments) as a reference.

If you use [Claude Models on Google Cloud (Anthropic managed)](https://platform.claude.com/docs/en/build-with-claude/claude-models-on-google-cloud/anthropic-managed), implement your own worker instead of using the CLI or SDK worker. For credentials, see [Worker authentication on cloud platforms](https://platform.claude.com/docs/en/managed-agents/self-hosted-sandboxes#worker-authentication-on-cloud-platforms).

## Run an always-on worker

These samples use `/workspace` as the worker’s working directory. The directory must exist before the worker starts. On a new host, create it and give the worker’s user write access, as in the “Start the worker” step of [Run your first session](https://platform.claude.com/docs/en/managed-agents/self-hosted-sandboxes#run-your-first-session).

On macOS, `mkdir` can’t create `/workspace`, because the root volume is read-only. Create `~/workspace` instead, as that step shows. In place of `/workspace`, use the full path that `echo ~/workspace` prints, because the SDK doesn’t expand `~`.

Start a worker that polls the queue continuously. It authenticates with the [environment key](https://platform.claude.com/docs/en/managed-agents/self-hosted-sandboxes#run-your-first-session) from the quickstart:

<CodeGroup exclude="shell:cURL, csharp, java, php, ruby">
  <CodeGroupItem language="cURL">
    A worker is a long-running process, not a single HTTP request. Run the `ant` CLI worker instead: `ant beta:worker poll --workdir /workspace`.
  </CodeGroupItem>

  ```bash CLI
  ant beta:worker poll --workdir /workspace
  ```

  ```python Python
  import asyncio
  import contextlib
  import os
  import signal
  from anthropic import AsyncAnthropic
  from anthropic.lib.environments import EnvironmentWorker


  async def main() -> None:
      environment_key = os.environ["ANTHROPIC_ENVIRONMENT_KEY"]
      environment_id = os.environ["ANTHROPIC_ENVIRONMENT_ID"]
      async with AsyncAnthropic(auth_token=environment_key) as client:
          worker = EnvironmentWorker(
              client,
              environment_id=environment_id,
              environment_key=environment_key,
              workdir="/workspace",
          )
          task = asyncio.create_task(worker.run())
          # Canceling the task, rather than killing the process, lets the worker stop its
          # in-flight work item and upload changed memory files before it exits.
          loop = asyncio.get_running_loop()
          for signum in (signal.SIGINT, signal.SIGTERM):
              loop.add_signal_handler(signum, task.cancel)
          with contextlib.suppress(asyncio.CancelledError):
              await task


  asyncio.run(main())
  ```

  ```typescript TypeScript
  import Anthropic from "@anthropic-ai/sdk";
  import { EnvironmentWorker } from "@anthropic-ai/sdk/helpers/beta/environments";

  const environmentKey = process.env.ANTHROPIC_ENVIRONMENT_KEY!;
  const environmentId = process.env.ANTHROPIC_ENVIRONMENT_ID!;
  const client = new Anthropic({ authToken: environmentKey });
  const controller = new AbortController();
  // Aborting on either signal lets the worker upload changed memory files and remove its
  // store directories before the process exits.
  process.once("SIGINT", () => controller.abort());
  process.once("SIGTERM", () => controller.abort());

  await new EnvironmentWorker({
    client,
    environmentId,
    environmentKey,
    workdir: "/workspace",
    signal: controller.signal
  }).run();
  ```

  <CodeGroupItem language="C#">
    The C# SDK does not have `EnvironmentWorker`. Run the `ant` CLI worker instead: `ant beta:worker poll --workdir /workspace`.
  </CodeGroupItem>

  ```go Go
  package main

  import (
  	"context"
  	"log"
  	"os"
  	"os/signal"
  	"syscall"

  	"github.com/anthropics/anthropic-sdk-go/v2"
  	"github.com/anthropics/anthropic-sdk-go/v2/lib/environments"
  	"github.com/anthropics/anthropic-sdk-go/v2/option"
  )

  func main() {
  	environmentKey := os.Getenv("ANTHROPIC_ENVIRONMENT_KEY")
  	environmentID := os.Getenv("ANTHROPIC_ENVIRONMENT_ID")

  	ctx, stop := signal.NotifyContext(context.Background(), os.Interrupt, syscall.SIGTERM)
  	defer stop()

  	client := anthropic.NewClient(option.WithAuthToken(environmentKey))

  	worker := environments.NewEnvironmentWorker(client, environments.EnvironmentWorkerOptions{
  		EnvironmentID:  environmentID,
  		EnvironmentKey: environmentKey,
  		Workdir:        "/workspace",
  	})
  	if err := worker.Run(ctx); err != nil {
  		log.Fatalf("worker: %v", err)
  	}
  }
  ```

  <CodeGroupItem language="Java">
    The Java SDK does not have `EnvironmentWorker`. Run the `ant` CLI worker instead: `ant beta:worker poll --workdir /workspace`.
  </CodeGroupItem>

  <CodeGroupItem language="PHP">
    The PHP SDK does not have `EnvironmentWorker`. Run the `ant` CLI worker instead: `ant beta:worker poll --workdir /workspace`.
  </CodeGroupItem>

  <CodeGroupItem language="Ruby">
    The Ruby SDK does not have `EnvironmentWorker`. Run the `ant` CLI worker instead: `ant beta:worker poll --workdir /workspace`.
  </CodeGroupItem>

  <CodeGroupItem language="Rust">
    The Rust SDK does not have `EnvironmentWorker`. Run the `ant` CLI worker instead: `ant beta:worker poll --workdir /workspace`.
  </CodeGroupItem>
</CodeGroup>

## Trigger workers from webhooks

<Steps>
  <Step title="Subscribe to session webhooks">
    In the [Claude Console](https://platform.claude.com/settings/webhooks?workspace=default), define a webhook endpoint that listens for `session.status_run_started` events. See [Subscribe to webhooks](https://platform.claude.com/docs/en/managed-agents/webhooks) for details.
  </Step>

  <Step title="Export the webhook signing key">
    Along with the environment ID and key from [Run your first session](https://platform.claude.com/docs/en/managed-agents/self-hosted-sandboxes#run-your-first-session), export the webhook signing key on your handler host. The handler uses it to verify incoming payloads.

    ```bash
    export ANTHROPIC_WEBHOOK_SIGNING_KEY="whsec_..."
    ```
  </Step>

  <Step title="Implement the webhook handler">
    Start the worker when `session.status_run_started` fires. The handler drains the queue and hands each claimed work item to `handle_item()` (typescript: `handleItem()`; go: `HandleItem()`) (in the Python, TypeScript, and Go SDKs). That method downloads skills, runs tool calls, posts results back, and returns.

    The samples use `/workspace` as the working directory. Before you start the handler, create that directory on the handler host. Make sure that the handler’s user can write to it, as in the “Start the worker” step of [Run your first session](https://platform.claude.com/docs/en/managed-agents/self-hosted-sandboxes#run-your-first-session).

    <CodeGroup exclude="shell, csharp, java, php, ruby">
      <CodeGroupItem language="cURL">
        This handler needs more logic than a single shell command. Use the Python, TypeScript, or Go SDK to run it.
      </CodeGroupItem>

      <CodeGroupItem language="CLI">
        This handler needs more logic than a single shell command. Use the Python, TypeScript, or Go SDK to run it.
      </CodeGroupItem>

      <CodeGroupItem>
        To verify webhook signatures, install the webhooks extra: `pip install "anthropic[webhooks]"`.

        ```python Python
        import asyncio
        import os
        import anthropic
        import standardwebhooks  # installed by the anthropic[webhooks] extra

        environment_key = os.environ["ANTHROPIC_ENVIRONMENT_KEY"]
        environment_id = os.environ["ANTHROPIC_ENVIRONMENT_ID"]
        client = anthropic.AsyncAnthropic(
            auth_token=environment_key,
        )
        # Canceled by shutdown() so an in-flight work item can upload changed memory files and
        # remove its store directories before the process exits.
        inflight: set[asyncio.Task[None]] = set()


        # Await this from the host's shutdown hook, such as an ASGI lifespan shutdown (the code after
        # `yield` in a FastAPI lifespan), which uvicorn runs on SIGTERM. uvicorn lets open requests
        # finish before that hook runs, so set --timeout-graceful-shutdown to bound the wait.
        async def shutdown() -> None:
            for task in inflight:
                task.cancel()
            await asyncio.gather(*inflight, return_exceptions=True)


        async def handle(raw: bytes, headers: dict[str, str]) -> tuple[dict[str, str], int]:
            try:
                event = client.beta.webhooks.unwrap(raw.decode(), headers=headers)
            except standardwebhooks.WebhookVerificationError:
                return {"error": "signature verification failed"}, 401
            if event.data.type != "session.status_run_started":
                return {"status": "ignored"}, 200
            task = asyncio.create_task(run_queued_work())
            inflight.add(task)
            task.add_done_callback(inflight.discard)
            try:
                # Shielded: a dropped or timed-out delivery must not cancel the item; shutdown() does.
                await asyncio.shield(task)
            except asyncio.CancelledError:
                return {"status": "shutting down"}, 503
            return {"status": "ok"}, 200


        async def run_queued_work() -> None:
            async for work in client.beta.environments.work.poller(
                environment_id=environment_id,
                environment_key=environment_key,
                block_ms=None,
                reclaim_older_than_ms=2000,
                drain=True,
                auto_stop=False,
            ):
                await client.beta.environments.work.worker(workdir="/workspace").handle_item(
                    work_id=work.id,
                    environment_id=environment_id,
                    session_id=work.data.id,
                    environment_key=environment_key,
                    # The per-session secret is what lets the worker mount the session's memory stores.
                    work_secret=work.secret,
                )
        ```
      </CodeGroupItem>

      ```typescript TypeScript
      import Anthropic from "@anthropic-ai/sdk";

      const environmentKey = process.env.ANTHROPIC_ENVIRONMENT_KEY!;
      const environmentId = process.env.ANTHROPIC_ENVIRONMENT_ID!;
      const client = new Anthropic({
        authToken: environmentKey
      });
      // Call shutdown.abort() from the host's SIGTERM/SIGINT handler, alongside closing the server,
      // then wait for in-flight handle() calls before exiting: the abort lets a running work item
      // upload changed memory files and remove its store directories first.
      export const shutdown = new AbortController();

      export async function handle(req: Request): Promise<Response> {
        // Never acknowledge a delivery whose work will not run here; a 503 makes the sender retry.
        if (shutdown.signal.aborted) {
          return Response.json({ status: "shutting down" }, { status: 503 });
        }
        const body = await req.text();
        let event;
        try {
          event = client.beta.webhooks.unwrap(body, { headers: Object.fromEntries(req.headers) });
        } catch {
          return new Response("signature verification failed", { status: 401 });
        }
        if (event.data.type !== "session.status_run_started") {
          return Response.json({ status: "ignored" });
        }

        for await (const work of client.beta.environments.work.poller({
          environmentId,
          environmentKey,
          blockMs: null,
          reclaimOlderThanMs: 2000,
          drain: true,
          autoStop: false,
          signal: shutdown.signal
        })) {
          await client.beta.environments.work.worker({ workdir: "/workspace" }).handleItem({
            workId: work.id,
            environmentId,
            sessionId: work.data.id,
            environmentKey,
            // The per-session secret is what lets the worker mount the session's memory stores.
            workSecret: work.secret ?? undefined,
            signal: shutdown.signal
          });
        }
        // The poller and handleItem return quietly on abort, so a drain cut short lands here.
        if (shutdown.signal.aborted) {
          return Response.json({ status: "shutting down" }, { status: 503 });
        }
        return Response.json({ status: "ok" });
      }
      ```

      <CodeGroupItem language="C#">
        The C# SDK does not have `EnvironmentWorker`. To handle work items from your own code, implement your own worker, as [Choose a deployment pattern](https://platform.claude.com/docs/en/managed-agents/self-hosted-sandboxes-workers#choose-a-deployment-pattern) describes.
      </CodeGroupItem>

      ```go Go
      package main

      import (
      	"context"
      	"encoding/json"
      	"errors"
      	"io"
      	"log/slog"
      	"net/http"
      	"os"
      	"os/signal"
      	"syscall"

      	"github.com/anthropics/anthropic-sdk-go/v2"
      	"github.com/anthropics/anthropic-sdk-go/v2/lib/environments"
      	"github.com/anthropics/anthropic-sdk-go/v2/option"
      	"github.com/anthropics/anthropic-sdk-go/v2/packages/param"
      )

      var (
      	environmentKey = os.Getenv("ANTHROPIC_ENVIRONMENT_KEY")
      	environmentID  = os.Getenv("ANTHROPIC_ENVIRONMENT_ID")
      	client         = anthropic.NewClient(
      		option.WithAuthToken(environmentKey),
      		option.WithWebhookKey(os.Getenv("ANTHROPIC_WEBHOOK_SIGNING_KEY")),
      	)
      	worker = environments.NewEnvironmentWorker(client, environments.EnvironmentWorkerOptions{
      		Workdir: "/workspace",
      	})
      	// Canceled on SIGINT or SIGTERM (set in main) so an in-flight work item can
      	// upload changed memory files and remove its store directories before exit.
      	shutdown context.Context
      )

      func handle(w http.ResponseWriter, r *http.Request) {
      	body, err := io.ReadAll(r.Body)
      	if err != nil {
      		http.Error(w, "bad request", http.StatusBadRequest)
      		return
      	}
      	event, err := client.Beta.Webhooks.Unwrap(body, r.Header)
      	if err != nil {
      		http.Error(w, "signature verification failed", http.StatusUnauthorized)
      		return
      	}
      	if event.Data.Type != "session.status_run_started" {
      		json.NewEncoder(w).Encode(map[string]string{"status": "ignored"})
      		return
      	}

      	// The Go SDK does not provide a RunOne convenience: drain pending items
      	// with WorkPoller and run each one with HandleItem.
      	// Detach from r.Context(): the session can outlive the webhook delivery timeout.
      	// The process-wide shutdown context still ends the item cleanly on SIGTERM.
      	ctx := shutdown
      	poller := environments.NewWorkPoller(ctx, client, environments.WorkPollerOptions{
      		EnvironmentID:      environmentID,
      		EnvironmentKey:     environmentKey,
      		BlockMs:            param.Null[int64](),
      		ReclaimOlderThanMs: param.NewOpt[int64](2000),
      		Drain:              true,
      		AutoStop:           param.NewOpt(false),
      	})
      	defer poller.Close()
      	for poller.Next() {
      		item := poller.Current()
      		if err := worker.HandleItem(ctx, environments.HandleItemOptions{
      			WorkID:         item.ID,
      			EnvironmentID:  item.EnvironmentID,
      			SessionID:      item.Data.ID,
      			EnvironmentKey: environmentKey,
      			// The per-session secret is what lets the worker mount the session's memory stores.
      			WorkSecret: item.Secret,
      		}); err != nil {
      			slog.Error("handle work item", "work_id", item.ID, "err", err)
      			http.Error(w, "internal error", http.StatusInternalServerError)
      			return
      		}
      	}
      	if err := poller.Err(); err != nil {
      		slog.Error("poll work queue", "err", err)
      		http.Error(w, "internal error", http.StatusInternalServerError)
      		return
      	}
      	json.NewEncoder(w).Encode(map[string]string{"status": "ok"})
      }

      func main() {
      	ctx, stop := signal.NotifyContext(context.Background(), os.Interrupt, syscall.SIGTERM)
      	defer stop()
      	shutdown = ctx

      	server := &http.Server{Addr: ":8080"}
      	http.HandleFunc("POST /webhook", handle)
      	go func() {
      		if err := server.ListenAndServe(); err != nil && !errors.Is(err, http.ErrServerClosed) {
      			slog.Error("http server", "err", err)
      			os.Exit(1)
      		}
      	}()
      	// On a signal, stop accepting deliveries and return only after in-flight
      	// handlers, and therefore their work items' memory teardown, have finished.
      	<-ctx.Done()
      	if err := server.Shutdown(context.Background()); err != nil {
      		slog.Error("http shutdown", "err", err)
      	}
      }
      ```

      <CodeGroupItem language="Java">
        The Java SDK does not have `EnvironmentWorker`. To handle work items from your own code, implement your own worker, as [Choose a deployment pattern](https://platform.claude.com/docs/en/managed-agents/self-hosted-sandboxes-workers#choose-a-deployment-pattern) describes.
      </CodeGroupItem>

      <CodeGroupItem language="PHP">
        The PHP SDK does not have `EnvironmentWorker`. To handle work items from your own code, implement your own worker, as [Choose a deployment pattern](https://platform.claude.com/docs/en/managed-agents/self-hosted-sandboxes-workers#choose-a-deployment-pattern) describes.
      </CodeGroupItem>

      <CodeGroupItem language="Ruby">
        The Ruby SDK does not have `EnvironmentWorker`. To handle work items from your own code, implement your own worker, as [Choose a deployment pattern](https://platform.claude.com/docs/en/managed-agents/self-hosted-sandboxes-workers#choose-a-deployment-pattern) describes.
      </CodeGroupItem>

      <CodeGroupItem language="Rust">
        The Rust SDK does not have `EnvironmentWorker`. To handle work items from your own code, implement your own worker, as [Choose a deployment pattern](https://platform.claude.com/docs/en/managed-agents/self-hosted-sandboxes-workers#choose-a-deployment-pattern) describes.
      </CodeGroupItem>
    </CodeGroup>

    In the Python, TypeScript, and Go SDKs, `handle_item()` (typescript: `handleItem()`; go: `HandleItem()`) needs the work item’s secret to mount memory stores. A worker that polls with `run()` (go: `Run()`) already has the secret. This handler claims each item itself, so it passes the secret in the `work_secret` (typescript: `workSecret`; go: `WorkSecret`) argument. See [Forward the work item’s secret](https://platform.claude.com/docs/en/managed-agents/self-hosted-sandboxes-per-session#forward-the-work-items-secret).
  </Step>
</Steps>

This handler runs every claimed item in one process, and it runs items from separate webhook deliveries at the same time. Those sessions share one filesystem, including `/workspace` and `/mnt/memory`. If your sessions attach the same memory store, see [Isolate sessions that share a store](https://platform.claude.com/docs/en/managed-agents/self-hosted-sandboxes-memory#isolate-sessions-that-share-a-store).

## Next steps

<CardGroup cols={2}>
  <Card title="Run one sandbox per session" icon="cube" href="https://platform.claude.com/docs/en/managed-agents/self-hosted-sandboxes-per-session">
    Launch sandboxes with the Helm chart on Kubernetes, a spawn script, or the SDK poller.
  </Card>

  <Card title="Monitor and troubleshoot self-hosted workers" icon="lightning" href="https://platform.claude.com/docs/en/managed-agents/self-hosted-sandboxes-operations">
    Read queue depth, stop sessions and workers cleanly, and fix common failures.
  </Card>

  <Card title="Security model" icon="lock" href="https://platform.claude.com/docs/en/managed-agents/self-hosted-sandboxes-security">
    Shared responsibility model for self-hosted sandbox environments.
  </Card>
</CardGroup>

## Availability

Prebuilt self-hosted workers are in beta on every model.

### API support

#### Claude API, [Claude Platform on AWS](https://platform.claude.com/docs/en/build-with-claude/claude-platform-on-aws)

| API | Status | Models |
| ----- | ----- | ----- |
| [Managed Agents](https://platform.claude.com/docs/en/managed-agents/overview) | Beta | [All models](https://platform.claude.com/docs/en/models/overview) |

### Required beta headers

[Beta headers overview](https://platform.claude.com/docs/en/api/beta-headers)

Beta headers allow you to access experimental features and new model capabilities before they become part of the standard API.

* `managed-agents-2026-04-01`

### Data handling

[Data handling overview](https://platform.claude.com/docs/en/manage-claude/api-and-data-retention#feature-eligibility)

| Item | Zero data retention | HIPAA |
| ----- | ----- | ----- |
| Status | Not eligible | Not eligible |
| Details | Not eligible for ZDR, except for self-hosted Managed Agents under Legacy ZDR. Sessions are stateful resources; transcripts persist until you delete them. [Learn more](https://platform.claude.com/docs/en/managed-agents/self-hosted-data-and-access#how-long-data-is-kept) | Not eligible for HIPAA. Applies to all Managed Agents sub-features. |

Applicable endpoints:

* `/v1/agents`
* `/v1/sessions`
* `/v1/environments`