---
title: Memory stores in self-hosted sandboxes
url: https://platform.claude.com/docs/en/managed-agents/self-hosted-sandboxes-memory
description: "Attach memory stores to Claude Managed Agents sessions that run in self-hosted sandboxes: prepare the host, configure sync, and handle read-only stores and conflicts."
featureMetadata:
  topic:
    title: Managed Agents
    url: https://platform.claude.com/docs/en/managed-agents/overview
  status: beta
  betaHeader: managed-agents-2026-04-01
  zdr:
    eligibility: not-eligible
    note: Not eligible for ZDR, except for self-hosted Managed Agents under Legacy ZDR. Sessions are stateful resources; transcripts persist until you delete them.
  supportedModels:
    - claude-fable-5-2
    - claude-mythos-5-2
    - claude-fable-5-1
    - claude-mythos-5-1
    - claude-fable-5
    - claude-mythos-5
    - claude-mythos-preview
    - claude-opus-5-6
    - claude-opus-5-5
    - claude-opus-5
    - claude-sonnet-5-6
    - claude-sonnet-5-5
    - claude-sonnet-5
    - claude-haiku-5-5
    - claude-haiku-4-5-20251001
    - claude-opus-4-8
    - claude-opus-4-7
    - claude-opus-4-6
    - claude-sonnet-4-6
    - claude-opus-4-5-20251101
  supportedPlatforms:
    Claude API: beta
---

Sessions on a self-hosted environment attach [memory stores](https://platform.claude.com/docs/en/managed-agents/memory) exactly as sessions on cloud environments do. List them in `resources` (csharp, go: `Resources`) when you create the session, as shown in [Attach a memory store to a session](https://platform.claude.com/docs/en/managed-agents/memory#attach-a-memory-store-to-a-session). A session accepts up to 8 memory stores.

The difference is who materializes the store. On a self-hosted environment your worker, rather than Anthropic’s infrastructure, downloads each store into the sandbox and syncs the agent’s changes back.

## Requirements

* **A worker that mounts memory stores:** Use `ant` CLI 1.33.0 or later, or `EnvironmentWorker` from the Python, TypeScript, or Go SDK.
* **A POSIX filesystem:** Windows hosts are not supported, because the worker requires `O_NOFOLLOW` when it opens memory files. Anthropic recommends a case-sensitive filesystem, so that memory paths that differ only in case do not collide. macOS volumes are case-insensitive by default, so such paths collide there.
* **A writable `/mnt/memory` directory:** See [Prepare the host](https://platform.claude.com/docs/en/managed-agents/self-hosted-sandboxes-memory#prepare-the-host). On macOS, see [Prepare a macOS host](https://platform.claude.com/docs/en/managed-agents/self-hosted-sandboxes-memory#prepare-a-macos-host).
* **The work item’s secret:** If your own code launches the worker, [forward the work item’s secret](https://platform.claude.com/docs/en/managed-agents/self-hosted-sandboxes-per-session#forward-the-work-items-secret) to it.

## Prepare the host

On macOS, skip the next command and follow [Prepare a macOS host](https://platform.claude.com/docs/en/managed-agents/self-hosted-sandboxes-memory#prepare-a-macos-host) instead.

Before you start the worker, create the parent directory and make it writable by the user the worker runs as:

```bash
sudo mkdir -p /mnt/memory && sudo chown "$USER" /mnt/memory
```

Don’t create any store’s directory yourself. The worker creates each store’s `mount_path` (java, php: `mountPath`; csharp, go: `MountPath`) directory, such as `/mnt/memory/user-preferences`, when it claims a session and removes it when it finishes with that session. If anything already exists at that path, even an empty directory, the worker fails the work item.

In the [sandbox-per-session pattern](https://platform.claude.com/docs/en/managed-agents/self-hosted-sandboxes-per-session), the sandbox image needs a writable `/mnt/memory`. You don’t need to bind-mount the memory directories to the host, because the store holds the lasting copy of every memory.

### Prepare a macOS host

On macOS, the root volume is read-only, so `mkdir` can’t create `/mnt`. Instead, create `/System/Volumes/Data/mnt/memory` on the data volume, which is writable. Then add a line to `/etc/synthetic.conf`, so that macOS creates `/mnt` as a symbolic link to `/System/Volumes/Data/mnt`. These steps need administrator rights.

Without this setup, the worker can’t create a store’s directory, so it fails the work item. The session then stays idle with no error event. See [Memory stores fail to mount or sync](https://platform.claude.com/docs/en/managed-agents/self-hosted-sandboxes-operations#memory-stores-fail-to-mount).

<Steps>
  <Step title="Create the directory on the data volume">
    Create the `memory` directory and make the worker’s user its owner. `$USER` is your own username. If the worker runs as another user, replace `"$USER"` with that user’s name.

    ```bash
    sudo mkdir -p /System/Volumes/Data/mnt/memory && sudo chown "$USER" /System/Volumes/Data/mnt/memory
    ```

    This location is only one option. If you use another, change the path in the `synthetic.conf` line to match. Anthropic has tested only `/System/Volumes/Data/mnt`.
  </Step>

  <Step title="Add a line to synthetic.conf">
    Run `cat -et /etc/synthetic.conf`, which shows each tab as `^I` and each line end as `$`.

    * If a line reads `mnt^ISystem/Volumes/Data/mnt$`, this step is already done. Go to the next step.
    * If another line starts with `mnt`, stop. Something else on this Mac already defines `/mnt`.
    * If the last line doesn’t end with `$`, run `echo | sudo tee -a /etc/synthetic.conf` to end it. Then, add the line.
    * If it prints nothing or reports `No such file or directory`, add the line. The following command creates the file if it’s missing.
    * Otherwise, add the line.

    To add the line, run this command. Run it only once, because each run appends another line.

    ```bash
    printf 'mnt\tSystem/Volumes/Data/mnt\n' | sudo tee -a /etc/synthetic.conf
    ```

    The command prints the line that it adds. The line maps the name `mnt` to the directory that holds `memory`. The file needs a tab between the two columns, which `\t` writes.
  </Step>

  <Step title="Create the link">
    Run `apfs.util` with the `-t` option. It creates the link from the line you added, without a restart.

    ```bash
    sudo /System/Library/Filesystems/apfs.fs/Contents/Resources/apfs.util -t
    ```
  </Step>

  <Step title="Check the result">
    List `/mnt` and `/mnt/memory`.

    ```bash
    ls -ld /mnt /mnt/memory
    ```

    The first line ends with `/mnt -> System/Volumes/Data/mnt`. The second line shows the worker’s user as the owner of `/mnt/memory`. You can now start the worker.
  </Step>
</Steps>

Anthropic has tested this setup on macOS 26.7.1 with the `ant` CLI worker.

### Isolate sessions that share a store

Two sessions cannot mount the same store on one filesystem at the same time because both need the same path. To run sessions that share a store side by side, give each session its own filesystem. If you use a sandbox for each session, each session gets its own filesystem automatically. See [Run one sandbox per session](https://platform.claude.com/docs/en/managed-agents/self-hosted-sandboxes-per-session). One host can run many such sandboxes.

## How the worker handles memory

When the worker claims a work item whose session has memory stores attached, it:

1. **Downloads each store to its `mount_path` (java, php: `mountPath`; csharp, go: `MountPath`).** This is the same directory under `/mnt/memory/` that cloud sessions use, and the session’s system prompt describes it to the agent. For example, a store named “User Preferences” lands at `/mnt/memory/user-preferences/`.
2. **Opens those directories to the file tools.** The agent works on memories with the same file tools it uses in the working directory.
3. **Syncs after tool calls.** The worker syncs after a tool call if the [sync interval](https://platform.claude.com/docs/en/managed-agents/self-hosted-sandboxes-memory#sync-interval) (15 seconds by default) has passed since its last sync. Each sync writes changed memories from the store to disk and uploads files that the agent changed.
4. **Runs a final sync when the session ends or stays idle for the worker’s idle limit.** The final sync can take up to 60 seconds. Changes not uploaded by then are lost. The worker then removes the directories it created.

The idle limit is 60 seconds by default. [When the worker finishes with a session](https://platform.claude.com/docs/en/managed-agents/self-hosted-sandboxes-reference#when-the-worker-finishes-with-a-session) says what the limit covers and how to change it.

The agent’s `write` and `edit` tools change only the local copy. The worker uploads those changes at its next sync. An SDK worker also uploads them when the session goes idle. Paths under `/mnt/memory/` outside the store directories are not scratch space. The worker’s file tools refuse to write to them. Anything that a shell command writes there is never synced to a store.

[Memory versions](https://platform.claude.com/docs/en/managed-agents/memory#audit-memory-changes), redaction, and viewing or editing memories in the Claude Console work as they do for cloud sessions. The agent’s memory reads and writes appear in the [event stream](https://platform.claude.com/docs/en/managed-agents/events-and-streaming) as ordinary tool events.

Each store directory contains a marker file named `.anthropic-memory-store` that ties the directory to its store. Leave it in place. If the marker is missing or altered and the directory still holds files, the worker doesn’t sync the directory. It also doesn’t remove the directory when it finishes with the session.

<Warning>
  If you stop a worker gracefully during a session or [stop the session’s work item](https://platform.claude.com/docs/en/managed-agents/self-hosted-sandboxes-operations#stop-a-session-gracefully), the worker still uploads new and changed files. It also removes the store directories. It sends no deletions, so a memory that the agent deleted stays in the store unless an earlier sync already deleted it from the store. A worker that is killed rather than stopped runs no teardown, so unsynced edits are lost and the store directories stay behind. See [Stop workers gracefully](https://platform.claude.com/docs/en/managed-agents/self-hosted-sandboxes-operations#stop-workers-gracefully).
</Warning>

## Configure sync

Two `EnvironmentWorker` options control memory behavior. Set them wherever you construct the worker, including in a webhook handler. The `ant` CLI worker always uses the defaults.

### Sync interval

`memory_sync_interval` (typescript: `memorySyncIntervalMs`; go: `MemorySyncInterval`) sets the shortest time between two syncs while the session runs.

| Setting | Value |
| ----- | ----- |
| Default | 15 seconds |
| Minimum | 5 seconds |
| Example (10 seconds) | `10` (typescript: `10_000`; go: `10 * time.Second`) |
| Disable memory support | `None` (typescript: `null`; go: `-1`) |

The worker doesn’t sync on a timer. It checks the interval after each call to a tool that runs in your sandbox, such as `bash`, `read`, or a custom tool. The call doesn’t have to touch memory. When the session goes idle, an SDK worker also uploads changed files immediately but downloads and deletes nothing. Without tool calls, nothing else syncs until the [final sync](https://platform.claude.com/docs/en/managed-agents/self-hosted-sandboxes-memory#how-the-worker-handles-memory). A change in one session reaches another running session only after both have synced, so the wait has no fixed length.

A shorter interval narrows the window in which another session sees stale memories, at the cost of more memory store requests.

Disable memory support only on workers whose sessions attach no memory stores. A disabled worker neither downloads nor syncs stores, so a session with stores attached runs without them even though its system prompt still describes them.

While memory support is enabled, a work item that arrives without a `secret` (csharp, go: `Secret`) for a session with attached stores fails rather than running without memory. See [Memory stores fail to mount or sync](https://platform.claude.com/docs/en/managed-agents/self-hosted-sandboxes-operations#memory-stores-fail-to-mount).

### Deletions

`memory_sync_deletions` (typescript: `memorySyncDeletions`; go: `MemorySyncDeletions`) sets whether a file the agent deletes locally is also deleted from the store. Uploads and downloads are unaffected.

| Value | Behavior |
| ----- | ----- |
| `"enabled"` (go: `environments.MemorySyncDeletionsEnabled`) (default) | Deletes the memory from the store once a later sync confirms the file is still gone. |
| `"log_only"` (go: `environments.MemorySyncDeletionsLogOnly`) | Runs the same checks but only logs what it would have deleted. Use it to watch what your workers would delete before you trust the enabled mode. |
| `"disabled"` (go: `environments.MemorySyncDeletionsDisabled`) | Never deletes from the store. |

For example, to sync at most once every 10 seconds and only log the deletions the worker would have made, use the following sample. The sample uses `/workspace` as the working directory, which must exist before the worker starts. [Run an always-on worker](https://platform.claude.com/docs/en/managed-agents/self-hosted-sandboxes-workers#run-an-always-on-worker) says how to create the directory and what to use on macOS.

<CodeGroup exclude="shell, csharp, java, php, ruby">
  <CodeGroupItem language="cURL">
    A worker is a long-running process, not a single HTTP request. To change the sync settings, use `EnvironmentWorker` in the Python, TypeScript, or Go SDK.
  </CodeGroupItem>

  <CodeGroupItem language="CLI">
    The `ant` CLI worker always uses the default sync settings. To change them, use `EnvironmentWorker` in the Python, TypeScript, or Go SDK.
  </CodeGroupItem>

  ```python Python
  import asyncio
  import contextlib
  import os
  import signal
  from anthropic import AsyncAnthropic
  from anthropic.lib.environments import EnvironmentWorker


  async def main() -> None:
      environment_key = os.environ["ANTHROPIC_ENVIRONMENT_KEY"]
      environment_id = os.environ["ANTHROPIC_ENVIRONMENT_ID"]
      async with AsyncAnthropic(auth_token=environment_key) as client:
          worker = EnvironmentWorker(
              client,
              environment_id=environment_id,
              environment_key=environment_key,
              workdir="/workspace",
              memory_sync_interval=10,  # seconds
              memory_sync_deletions="log_only",
          )
          task = asyncio.create_task(worker.run())
          loop = asyncio.get_running_loop()
          for signum in (signal.SIGINT, signal.SIGTERM):
              loop.add_signal_handler(signum, task.cancel)
          with contextlib.suppress(asyncio.CancelledError):
              await task


  asyncio.run(main())
  ```

  ```typescript TypeScript
  import Anthropic from "@anthropic-ai/sdk";
  import { EnvironmentWorker } from "@anthropic-ai/sdk/helpers/beta/environments";

  const environmentKey = process.env.ANTHROPIC_ENVIRONMENT_KEY!;
  const environmentId = process.env.ANTHROPIC_ENVIRONMENT_ID!;
  const client = new Anthropic({ authToken: environmentKey });
  const controller = new AbortController();
  process.once("SIGINT", () => controller.abort());
  process.once("SIGTERM", () => controller.abort());

  const worker = new EnvironmentWorker({
    client,
    environmentId,
    environmentKey,
    workdir: "/workspace",
    signal: controller.signal,
    memorySyncIntervalMs: 10_000,
    memorySyncDeletions: "log_only"
  });
  await worker.run();
  ```

  <CodeGroupItem language="C#">
    The C# SDK does not have `EnvironmentWorker`.
  </CodeGroupItem>

  ```go Go
  package main

  import (
  	"context"
  	"log"
  	"os"
  	"os/signal"
  	"syscall"
  	"time"

  	"github.com/anthropics/anthropic-sdk-go/v2"
  	"github.com/anthropics/anthropic-sdk-go/v2/lib/environments"
  	"github.com/anthropics/anthropic-sdk-go/v2/option"
  )

  func main() {
  	environmentKey := os.Getenv("ANTHROPIC_ENVIRONMENT_KEY")
  	environmentID := os.Getenv("ANTHROPIC_ENVIRONMENT_ID")

  	ctx, stop := signal.NotifyContext(context.Background(), os.Interrupt, syscall.SIGTERM)
  	defer stop()

  	client := anthropic.NewClient(option.WithAuthToken(environmentKey))

  	worker := environments.NewEnvironmentWorker(client, environments.EnvironmentWorkerOptions{
  		EnvironmentID:       environmentID,
  		EnvironmentKey:      environmentKey,
  		Workdir:             "/workspace",
  		MemorySyncInterval:  10 * time.Second,
  		MemorySyncDeletions: environments.MemorySyncDeletionsLogOnly,
  	})
  	if err := worker.Run(ctx); err != nil {
  		log.Fatalf("worker: %v", err)
  	}
  }
  ```

  <CodeGroupItem language="Java">
    The Java SDK does not have `EnvironmentWorker`.
  </CodeGroupItem>

  <CodeGroupItem language="PHP">
    The PHP SDK does not have `EnvironmentWorker`.
  </CodeGroupItem>

  <CodeGroupItem language="Ruby">
    The Ruby SDK does not have `EnvironmentWorker`.
  </CodeGroupItem>

  <CodeGroupItem language="Rust">
    The Rust SDK does not have `EnvironmentWorker`.
  </CodeGroupItem>
</CodeGroup>

## Read-only stores and conflicts

### Read-only stores

For a store attached with `access: "read_only"`, the `write` and `edit` tools refuse to change files inside its directory. The worker never uploads anything from it.

Changes made through `bash` or through a custom tool or MCP server you serve from the sandbox are not blocked locally. They never reach the store. A changed file stays changed until one of these things happens:

* **That memory gets a new version in the store.** The worker’s next sync overwrites the file with that version.
* **The worker finishes with the session.** It removes the directory.

To keep the local copy unchanged too, disable the `bash` tool for that agent. Also, give it no custom tools or MCP servers that write to the sandbox’s filesystem. Don’t mount a read-only volume at the store’s path. The mount puts a directory at that path, and the worker fails the work item if anything already exists there.

### Conflicts

A conflict is a memory that changed both in the store and in the sandbox since the previous sync. A deletion counts as a change. For a store attached with `access: "read_write"`, the worker resolves the conflict at the next sync:

| In the store | In the sandbox | Result |
| ----- | ----- | ----- |
| Changed | Changed | The store’s version overwrites the file. |
| Changed | Deleted | The worker writes the store’s version back to the sandbox. |
| Deleted | Changed | The worker creates the memory again from the file. |

In the first two rows, the agent’s change or deletion is lost, even though the tool call succeeded. Nothing tells the agent, and the only sign of the loss is a warning in the worker’s log. In the last row, the deletion in the store is undone.

## Troubleshooting

See [Memory stores fail to mount or sync](https://platform.claude.com/docs/en/managed-agents/self-hosted-sandboxes-operations#memory-stores-fail-to-mount) for the worker’s log messages and their fixes.

## Availability

Memory stores in self-hosted sandboxes are in beta on every model.

### API support

#### Claude API

| API | Status | Models |
| ----- | ----- | ----- |
| [Managed Agents](https://platform.claude.com/docs/en/managed-agents/overview) | Beta | [All models](https://platform.claude.com/docs/en/models/overview) |

### Required beta headers

[Beta headers overview](https://platform.claude.com/docs/en/api/beta-headers)

Beta headers allow you to access experimental features and new model capabilities before they become part of the standard API.

* `managed-agents-2026-04-01`

### Data handling

[Data handling overview](https://platform.claude.com/docs/en/manage-claude/api-and-data-retention#feature-eligibility)

| Item | Zero data retention | HIPAA |
| ----- | ----- | ----- |
| Status | Not eligible | Not eligible |
| Details | Not eligible for ZDR, except for self-hosted Managed Agents under Legacy ZDR. Sessions are stateful resources; transcripts persist until you delete them. [Learn more](https://platform.claude.com/docs/en/managed-agents/self-hosted-data-and-access#how-long-data-is-kept) | Not eligible for HIPAA. Applies to all Managed Agents sub-features. |

Applicable endpoints:

* `/v1/agents`
* `/v1/sessions`
* `/v1/environments`