---
title: Monitor and troubleshoot self-hosted workers
url: https://platform.claude.com/docs/en/managed-agents/self-hosted-sandboxes-operations
description: Read queue depth, stop sessions and workers without losing work, and fix common self-hosted sandbox failures.
featureMetadata:
  topic:
    title: Managed Agents
    url: https://platform.claude.com/docs/en/managed-agents/overview
  status: beta
  betaHeader: managed-agents-2026-04-01
  zdr:
    eligibility: not-eligible
    note: Not eligible for ZDR, except for self-hosted Managed Agents under Legacy ZDR. Sessions are stateful resources; transcripts persist until you delete them.
  supportedModels:
    - claude-fable-5-2
    - claude-mythos-5-2
    - claude-fable-5-1
    - claude-mythos-5-1
    - claude-fable-5
    - claude-mythos-5
    - claude-mythos-preview
    - claude-opus-5-6
    - claude-opus-5-5
    - claude-opus-5
    - claude-sonnet-5-6
    - claude-sonnet-5-5
    - claude-sonnet-5
    - claude-haiku-5-5
    - claude-haiku-4-5-20251001
    - claude-opus-4-8
    - claude-opus-4-7
    - claude-opus-4-6
    - claude-sonnet-4-6
    - claude-opus-4-5-20251101
  supportedPlatforms:
    Claude API: beta
    Claude Platform on AWS: beta
    Claude Models on Google Cloud (Anthropic managed):
      availability: beta
      note: You write your own worker, which calls the Environments Work endpoints.
---

The queue statistics and stop calls on this page run from your monitoring or operations tooling, authenticated with your organization API key. The worker helpers handle the claim and keep-alive loop, so you don’t call those endpoints directly.

For the credentials that replace the organization API key and the environment key on a cloud platform, see [Worker authentication on cloud platforms](https://platform.claude.com/docs/en/managed-agents/self-hosted-sandboxes#worker-authentication-on-cloud-platforms).

<Warning>
  The queue statistics and stop endpoints accept either your organization API key or the environment key. Call them from outside the worker host with your organization API key. Setting `ANTHROPIC_API_KEY` on the worker host exposes an organization-scoped credential to agent tool calls.
</Warning>

## Read queue depth

`GET /v1/environments/{environment_id}/work/stats` (python, typescript, ruby: `client.beta.environments.work.stats()`; go, csharp: `client.Beta.Environments.Work.Stats()`; java, rust: `client.beta().environments().work().stats()`; php: `$client->beta->environments->work->stats()`; cli: `ant beta:environments:work stats`) returns the queue state for an environment:

| Field | Meaning | Use it to |
| ----- | ----- | ----- |
| `depth` (csharp, go: `Depth`) | Items waiting to be claimed. | Scale your worker fleet or alert on backlog. |
| `pending` (csharp, go: `Pending`) | Items claimed by a worker but not yet acknowledged. The worker helpers acknowledge each item before processing it, so this stays near zero in normal operation. | Detect a worker that stalled between claiming and acknowledging: alert on a sustained non-zero value. |
| `oldest_queued_at` (java, php: `oldestQueuedAt`; csharp, go: `OldestQueuedAt`) | Timestamp of the oldest item still in the queue, either waiting to be claimed or claimed but not yet acknowledged. `null` (python, rust: `None`; ruby: `nil`; java: `Optional.empty()`; go: `""`) when there is no such item. | See how long the oldest item has waited. |
| `workers_polling` (java, php: `workersPolling`; csharp, go: `WorkersPolling`) | Workers that have polled in the last 30 seconds. | Alert on liveness. |

<CodeGroup>
  ```bash cURL
  curl -sS "https://api.anthropic.com/v1/environments/$ANTHROPIC_ENVIRONMENT_ID/work/stats" \
    -H "x-api-key: $ANTHROPIC_API_KEY" \
    -H "anthropic-beta: managed-agents-2026-04-01" \
    -H "anthropic-version: 2026-10-21"
  ```

  ```bash CLI
  ant beta:environments:work stats --environment-id "$ANTHROPIC_ENVIRONMENT_ID"
  ```

  ```python Python
  import os

  import anthropic

  client = anthropic.Anthropic()

  stats = client.beta.environments.work.stats(os.environ["ANTHROPIC_ENVIRONMENT_ID"])
  print(f"depth={stats.depth} pending={stats.pending}")
  ```

  ```typescript TypeScript
  import Anthropic from "@anthropic-ai/sdk";

  const client = new Anthropic();

  const stats = await client.beta.environments.work.stats(process.env.ANTHROPIC_ENVIRONMENT_ID!);

  console.log(`depth=${stats.depth} pending=${stats.pending}`);
  ```

  ```csharp C#
  using Anthropic;

  var client = new AnthropicClient();

  var environmentId = Environment.GetEnvironmentVariable("ANTHROPIC_ENVIRONMENT_ID")!;

  var stats = await client.Beta.Environments.Work.Stats(environmentId);

  Console.WriteLine($"depth={stats.Depth} pending={stats.Pending}");
  ```

  ```go Go
  package main

  import (
  	"context"
  	"fmt"
  	"os"

  	"github.com/anthropics/anthropic-sdk-go/v2"
  )

  func main() {
  	client := anthropic.NewClient()
  	environmentID := os.Getenv("ANTHROPIC_ENVIRONMENT_ID")

  	stats, err := client.Beta.Environments.Work.Stats(
  		context.Background(),
  		environmentID,
  		anthropic.BetaEnvironmentWorkStatsParams{},
  	)
  	if err != nil {
  		panic(err)
  	}

  	fmt.Printf("depth=%d pending=%d\n", stats.Depth, stats.Pending)
  }
  ```

  ```java Java
  import com.anthropic.client.AnthropicClient;
  import com.anthropic.client.okhttp.AnthropicOkHttpClient;
  import com.anthropic.models.beta.environments.work.BetaSelfHostedWorkQueueStats;

  void main() {
      AnthropicClient client = AnthropicOkHttpClient.fromEnv();

      BetaSelfHostedWorkQueueStats stats = client.beta()
          .environments()
          .work()
          .stats(System.getenv("ANTHROPIC_ENVIRONMENT_ID"));

      IO.println("depth=" + stats.depth() + " pending=" + stats.pending());
  }
  ```

  ```php PHP
  <?php

  use Anthropic\Client;

  $client = new Client();

  $stats = $client->beta->environments->work->stats(getenv('ANTHROPIC_ENVIRONMENT_ID'));

  printf("depth=%d pending=%d\n", $stats->depth, $stats->pending);
  ```

  ```ruby Ruby
  require "anthropic"

  client = Anthropic::Client.new

  stats = client.beta.environments.work.stats(ENV.fetch("ANTHROPIC_ENVIRONMENT_ID"))

  puts "depth=#{stats.depth} pending=#{stats.pending}"
  ```

  ```rust Rust
  use anthropic::Client;

  #[tokio::main]
  async fn main() -> anyhow::Result<()> {
      let client = Client::from_env()?;

      let environment_id = std::env::var("ANTHROPIC_ENVIRONMENT_ID")?;
      let work = client.beta().environments().work();
      let stats = work.stats(environment_id).await?;

      println!("depth={} pending={}", stats.depth, stats.pending);
      Ok(())
  }
  ```
</CodeGroup>

```json
{
  "type": "work_queue_stats",
  "depth": 0,
  "pending": 0,
  "oldest_queued_at": null,
  "workers_polling": 0
}
```

## Stop a session gracefully

Use `POST /v1/environments/{environment_id}/work/{work_id}/stop` (python, typescript, ruby: `client.beta.environments.work.stop()`; go, csharp: `client.Beta.Environments.Work.Stop()`; java, rust: `client.beta().environments().work().stop()`; php: `$client->beta->environments->work->stop()`; cli: `ant beta:environments:work stop`) to ask the worker handling a specific session to shut it down.

By default, the work item moves to `stopping`. The worker detects this on its next lease heartbeat, cancels the session’s in-flight tool calls, and confirms the shutdown. The work item then becomes `stopped`. A Python SDK worker can’t cancel a synchronous custom tool (one defined with `@beta_tool`). It first waits up to 150 seconds in total for such calls to finish. Then, it leaves any unfinished tool running and posts an error result for its call.

Pass `force: true` (python: `force=True`; csharp: `Force = true`; go: `BetaSelfHostedWorkStopRequest: anthropic.BetaSelfHostedWorkStopRequestParam{Force: anthropic.Bool(true)}`; java, rust: `.force(true)`; cli: `--force`) to mark the work item `stopped` immediately instead of waiting for the worker’s confirmation. A forced stop doesn’t end an in-flight tool call any sooner, because the worker still detects the stop on its next heartbeat.

Because these calls run from your operations tooling rather than the worker host, `ANTHROPIC_WORK_ID` isn’t set automatically. Set it to the target work item’s ID before running the following examples. To find a work item’s ID, call [List Work Items](https://platform.claude.com/docs/en/api/beta/environments/work/list) with the environment key, sent as `Authorization: Bearer $ANTHROPIC_ENVIRONMENT_KEY`. That endpoint rejects your organization API key.

<CodeGroup>
  ```bash cURL
  curl -sS "https://api.anthropic.com/v1/environments/$ANTHROPIC_ENVIRONMENT_ID/work/$ANTHROPIC_WORK_ID/stop" \
    -H "x-api-key: $ANTHROPIC_API_KEY" \
    -H "anthropic-beta: managed-agents-2026-04-01" \
    -H "anthropic-version: 2026-10-21" \
    -H "content-type: application/json" \
    -d '{}'
  ```

  ```bash CLI
  ant beta:environments:work stop \
    --environment-id "$ANTHROPIC_ENVIRONMENT_ID" \
    --work-id "$ANTHROPIC_WORK_ID"
  ```

  ```python Python
  import os

  import anthropic

  client = anthropic.Anthropic()

  work = client.beta.environments.work.stop(
      os.environ["ANTHROPIC_WORK_ID"],
      environment_id=os.environ["ANTHROPIC_ENVIRONMENT_ID"],
  )
  print(work.state)
  ```

  ```typescript TypeScript
  import Anthropic from "@anthropic-ai/sdk";

  const client = new Anthropic();

  const work = await client.beta.environments.work.stop(process.env.ANTHROPIC_WORK_ID!, {
    environment_id: process.env.ANTHROPIC_ENVIRONMENT_ID!
  });

  console.log(work.state);
  ```

  ```csharp C#
  using Anthropic;

  var client = new AnthropicClient();

  var work = await client.Beta.Environments.Work.Stop(
      Environment.GetEnvironmentVariable("ANTHROPIC_WORK_ID")!,
      new()
      {
          EnvironmentID = Environment.GetEnvironmentVariable("ANTHROPIC_ENVIRONMENT_ID")!
      }
  );

  Console.WriteLine(work.State);
  ```

  ```go Go
  package main

  import (
  	"context"
  	"fmt"
  	"os"

  	"github.com/anthropics/anthropic-sdk-go/v2"
  )

  func main() {
  	client := anthropic.NewClient()

  	work, err := client.Beta.Environments.Work.Stop(
  		context.Background(),
  		os.Getenv("ANTHROPIC_WORK_ID"),
  		anthropic.BetaEnvironmentWorkStopParams{
  			EnvironmentID: os.Getenv("ANTHROPIC_ENVIRONMENT_ID"),
  		},
  	)
  	if err != nil {
  		panic(err)
  	}
  	fmt.Println(work.State)
  }
  ```

  ```java Java
  import com.anthropic.client.AnthropicClient;
  import com.anthropic.client.okhttp.AnthropicOkHttpClient;
  import com.anthropic.models.beta.environments.work.BetaSelfHostedWork;
  import com.anthropic.models.beta.environments.work.BetaSelfHostedWorkStopRequest;
  import com.anthropic.models.beta.environments.work.WorkStopParams;

  void main() {
      AnthropicClient client = AnthropicOkHttpClient.fromEnv();

      BetaSelfHostedWork work = client.beta().environments().work().stop(
          WorkStopParams.builder()
              .environmentId(System.getenv("ANTHROPIC_ENVIRONMENT_ID"))
              .workId(System.getenv("ANTHROPIC_WORK_ID"))
              .betaSelfHostedWorkStopRequest(BetaSelfHostedWorkStopRequest.builder().build())
              .build()
      );

      IO.println(work.state());
  }
  ```

  ```php PHP
  <?php

  use Anthropic\Client;

  $client = new Client();

  $work = $client->beta->environments->work->stop(
      getenv('ANTHROPIC_WORK_ID'),
      environmentID: getenv('ANTHROPIC_ENVIRONMENT_ID'),
  );

  echo $work->state . "\n";
  ```

  ```ruby Ruby
  require "anthropic"

  client = Anthropic::Client.new

  work = client.beta.environments.work.stop(
    ENV.fetch("ANTHROPIC_WORK_ID"),
    environment_id: ENV.fetch("ANTHROPIC_ENVIRONMENT_ID")
  )

  puts work.state
  ```

  ```rust Rust
  use anthropic::{Client, types::beta::environments::work::WorkStopParams};

  #[tokio::main]
  async fn main() -> anyhow::Result<()> {
      let client = Client::from_env()?;

      let params = WorkStopParams::builder()
          .environment_id(std::env::var("ANTHROPIC_ENVIRONMENT_ID")?)
          .work_id(std::env::var("ANTHROPIC_WORK_ID")?)
          .build();
      let work = client.beta().environments().work().stop(params).await?;

      println!("{}", work.state);
      Ok(())
  }
  ```
</CodeGroup>

## Stop workers gracefully

A worker that is canceled while a session runs shuts that session down before it exits, as it does when you [stop a session](https://platform.claude.com/docs/en/managed-agents/self-hosted-sandboxes-operations#stop-a-session-gracefully). If the session has [memory stores](https://platform.claude.com/docs/en/managed-agents/self-hosted-sandboxes-memory) attached, the worker still uploads new and changed files and removes the store directories. It sends no deletions, so a memory that the agent deleted stays in the store unless an earlier sync already deleted it from the store.

A killed process runs no teardown. To stop a worker cleanly:

1. **Make sure SIGTERM and SIGINT cancel the worker.** How depends on the worker:

   | Worker | What to do |
   | ----- | ----- |
   | `ant` CLI | Nothing. The CLI handles both signals itself: it cancels any in-flight tool call, posts its error result, and marks the work item `stopped`. |
   | SDK worker that is its own process | `EnvironmentWorker` installs no signal handlers. Cancel the worker from a signal handler, as the standalone worker examples do. |
   | SDK worker inside a webhook server | Cancel the worker from the server’s own shutdown hook, as the webhook examples do. The worker must not take over the server’s signals. |

2. **Stop the worker with SIGTERM, and give it time to finish before any hard kill.** The worker needs time to end an in-flight tool call and to upload changed files to a memory store. Docker sends SIGKILL 10 seconds after the stop signal by default. Raise that limit with `--stop-timeout 60` (python: `--stop-timeout 210`) on `docker run`, or set your orchestrator’s termination grace period to the same number of seconds.

If a worker is killed before its teardown runs, any memory edits that had not synced are lost. On a long-lived host, also remove the leftover store directory under `/mnt/memory/` before the next session that attaches that store. A sandbox that serves one session and is then discarded needs no cleanup.

## Troubleshooting

### The worker doesn’t connect

If `workers_polling` (java, php: `workersPolling`; csharp, go: `WorkersPolling`) stays at 0, check each case that applies to your worker:

* **A worker with an environment key:** Confirm that `ANTHROPIC_ENVIRONMENT_KEY` and `ANTHROPIC_ENVIRONMENT_ID` are set on the worker host.
* **A worker that you wrote:** Confirm that it sends the `Anthropic-Worker-ID` header when it [polls for work](https://platform.claude.com/docs/en/api/beta/environments/work/poll). The count includes only workers that send this header.

### A session stays queued

No worker is claiming work. A queued session waits rather than failing. Check `workers_polling` (java, php: `workersPolling`; csharp, go: `WorkersPolling`) and `depth` (csharp, go: `Depth`) in [Read queue depth](https://platform.claude.com/docs/en/managed-agents/self-hosted-sandboxes-operations#read-queue-depth).

### Memory stores fail to mount or sync

Where a memory store failure shows up depends on its kind:

* **A mount failure:** If the worker cannot mount a memory store when it claims a session, it writes the failure to its log and fails the work item. The session emits no error event and stays idle.
* **A sync failure:** The worker writes the failure to its log and doesn’t report it to the session.
* **A refused write to a read-only store:** The agent gets a tool error. See [Read-only stores and conflicts](https://platform.claude.com/docs/en/managed-agents/self-hosted-sandboxes-memory#read-only-stores-and-conflicts).

| Symptom | Cause | Fix |
| ----- | ----- | ----- |
| The worker log contains `the work item carried no sessions token` (in Go, the `ErrSessionMemoryNoToken` error) and the work item fails. | The work item’s per-session `secret` (csharp, go: `Secret`) did not reach the worker. Either your code did not forward it, or memory stores on self-hosted sandboxes are not enabled for your organization. | [Forward the work item’s secret](https://platform.claude.com/docs/en/managed-agents/self-hosted-sandboxes-per-session#forward-the-work-items-secret). If the worker polls and runs sessions in one process and still logs this, contact support. |
| The worker log contains `something already exists at the memory store's path`. | Another session on the same filesystem is using that path. Or a previous session’s worker was killed before its teardown ran, so the directory stayed behind. | Check whether a worker still runs a session that uses that path. If one does, do not remove the directory: the worker removes it when it finishes with the session. If none does, remove the directory that the log line names. Edits in it that had not synced are lost. To run two such sessions at once, see [Isolate sessions that share a store](https://platform.claude.com/docs/en/managed-agents/self-hosted-sandboxes-memory#isolate-sessions-that-share-a-store). |
| The worker log contains `cannot create the memory store's folder` and `the worker host must make this mount path writable`. | The user the worker runs as cannot create directories under `/mnt/memory`. | Create `/mnt/memory` and `chown` it to that user. See [Prepare the host](https://platform.claude.com/docs/en/managed-agents/self-hosted-sandboxes-memory#prepare-the-host). On macOS, follow [Prepare a macOS host](https://platform.claude.com/docs/en/managed-agents/self-hosted-sandboxes-memory#prepare-a-macos-host) instead. |
| The session sits `idle` with a `requires_action` stop reason and no error event shortly after a worker claimed it. | The worker failed the work item because it could not mount a memory store, for one of the preceding reasons. | Fix the cause on the host, then send a [`user.interrupt`](https://platform.claude.com/docs/en/managed-agents/events-and-streaming#interrupt-the-agent) event. The session’s work is queued again, and the next worker that claims it retries the mount. |

### A custom tool call never returns

If the session sits `idle` with a `requires_action` stop reason, the call needs your [tool confirmation](https://platform.claude.com/docs/en/managed-agents/permission-policies#respond-to-confirmation-requests), or no worker or client serves that tool. See [Serve a custom tool](https://platform.claude.com/docs/en/managed-agents/self-hosted-sandboxes-custom-tools#serve-a-custom-tool).

### A wrapped MCP tool call hangs

Without a timeout on the MCP client, a hung call to a [wrapped MCP server](https://platform.claude.com/docs/en/managed-agents/self-hosted-sandboxes-custom-tools#wrap-an-mcp-server-as-custom-tools) becomes an error tool result only when a backstop fires:

| SDK | Backstop | Fires after |
| ----- | ----- | ----- |
| Python | The worker’s tool call limit | 325 seconds |
| TypeScript | The MCP SDK’s default request timeout | About a minute |
| Go | The worker’s tool call limit | 325 seconds |