---
title: Run one sandbox per session
url: https://platform.claude.com/docs/en/managed-agents/self-hosted-sandboxes-per-session
description: Give each session its own self-hosted sandbox with the Helm chart on Kubernetes, a spawn script, or the SDK poller.
featureMetadata:
  topic:
    title: Managed Agents
    url: https://platform.claude.com/docs/en/managed-agents/overview
  status: beta
  betaHeader: managed-agents-2026-04-01
  zdr:
    eligibility: not-eligible
    note: Not eligible for ZDR, except for self-hosted Managed Agents under Legacy ZDR. Sessions are stateful resources; transcripts persist until you delete them.
  supportedModels:
    - claude-fable-5-2
    - claude-mythos-5-2
    - claude-fable-5-1
    - claude-mythos-5-1
    - claude-fable-5
    - claude-mythos-5
    - claude-mythos-preview
    - claude-opus-5-6
    - claude-opus-5-5
    - claude-opus-5
    - claude-sonnet-5-6
    - claude-sonnet-5-5
    - claude-sonnet-5
    - claude-haiku-5-5
    - claude-haiku-4-5-20251001
    - claude-opus-4-8
    - claude-opus-4-7
    - claude-opus-4-6
    - claude-sonnet-4-6
    - claude-opus-4-5-20251101
  supportedPlatforms:
    Claude API: beta
    Claude Platform on AWS: beta
---

In the sandbox-per-session pattern, each session runs in a fresh sandbox, which can have its own filesystem, resource limits, and network controls. To compare it with the other patterns, see [Choose a deployment pattern](https://platform.claude.com/docs/en/managed-agents/self-hosted-sandboxes-workers#choose-a-deployment-pattern).

You can set it up in three ways:

* **[Helm chart on Kubernetes](https://platform.claude.com/docs/en/managed-agents/self-hosted-sandboxes-per-session#run-sandboxes-on-kubernetes):** Anthropic’s dispatcher claims work and starts a pod for each session on your cluster.
* **[Spawn script](https://platform.claude.com/docs/en/managed-agents/self-hosted-sandboxes-per-session#launch-sandboxes-with-a-spawn-script):** The `ant` CLI claims work and calls your script, which launches a sandbox on any platform.
* **[SDK poller](https://platform.claude.com/docs/en/managed-agents/self-hosted-sandboxes-per-session#launch-sandboxes-from-the-sdk-poller):** Your own code claims work and launches the sandbox.

The sections after [Run sandboxes on Kubernetes](https://platform.claude.com/docs/en/managed-agents/self-hosted-sandboxes-per-session#run-sandboxes-on-kubernetes) apply to the spawn script and the SDK poller.

## Run sandboxes on Kubernetes

Anthropic publishes a Helm chart, `cma-sandboxes`, and its images. The chart runs one sandbox per session on your own Kubernetes cluster. Its dispatcher polls the environment’s work queue and gives each session a pod of its own:

* **Isolation:** Each pod runs under [gVisor](https://gvisor.dev/) behind the chart’s network policies. It has its own filesystem and resource limits. Only the dispatcher holds the environment key.
* **Session affinity:** Every message in a session goes to that session’s sandbox. After the session is idle for 30 minutes (the default of the chart’s `sandbox.idleTimeout` setting), its pod stops. Its `/workspace` volume stays until the session ends. The next message starts a pod on the same volume.
* **Warm pool:** Except on Google Kubernetes Engine (GKE), the chart keeps two pods ready for new sessions (the default of the chart’s `sandbox.warmPoolSize` setting).

Sandbox pods run the `ant` CLI worker. They support [memory stores](https://platform.claude.com/docs/en/managed-agents/self-hosted-sandboxes-memory) with the default sync settings, and they don’t support [custom tools](https://platform.claude.com/docs/en/managed-agents/self-hosted-sandboxes-custom-tools).

### Install the chart

The chart runs on GKE, Amazon EKS, and other clusters. Set up the following before you install it:

* **In the cluster:** The [Agent Sandbox](https://github.com/kubernetes-sigs/agent-sandbox) controller (on GKE, the Agent Sandbox add-on), nodes that run gVisor, and a network plugin that enforces NetworkPolicy.
* **In your own namespace:** Restricted Pod Security Standard labels, a Secret with the environment ID and [environment key](https://platform.claude.com/docs/en/managed-agents/self-hosted-sandboxes#run-your-first-session), and the dispatcher’s TLS certificate.
* **On GKE:** GKE 1.35, or 1.36.3-gke.1767000 or a later 1.36 version, and a [maintenance exclusion](https://docs.cloud.google.com/kubernetes-engine/docs/how-to/maintenance-windows-and-exclusions#configuring_a_maintenance_exclusion) that blocks minor version upgrades.

The [install guide on GitHub](https://github.com/anthropics/anthropic-cli/blob/main/sandboxes/kubernetes/README.md) has the setup steps for each kind of cluster. It also covers upgrades and key rotation.

On GKE, sandboxes can fail after an automatic upgrade to the next minor version. The exclusion lasts at most until the end of support for the cluster’s minor version. Before it ends, upgrade the cluster yourself with the steps in [Upgrading a GKE cluster](https://github.com/anthropics/anthropic-cli/blob/main/sandboxes/kubernetes/README.md#upgrading-a-gke-cluster) in the install guide.

Save your settings as `cma-values.yaml`. The install fails without the three settings in this file:

<File filename="cma-values.yaml">
  ```yaml
  platform: gke             # or eks, or generic for any other cluster
  # A GKE cluster on Cloud DNS or with NodeLocal DNSCache also needs a gke setting.
  egress:
    # The chart already blocks the private ranges. List your other addresses
    # that sandboxes must not reach.
    clusterCIDRs:
      - 203.0.113.10/32     # your cluster's Kubernetes API endpoint
    cmaServer:
      public: true          # the Claude API has a public address
  ```
</File>

On GKE, your cluster’s DNS setup determines whether the file also needs a top-level `gke` setting. Autopilot clusters need one, and so do new Standard clusters by default. On a new Standard cluster with the default setup, the install succeeds without it, but sandboxes can’t resolve hostnames.

* **Cloud DNS for GKE, with or without NodeLocal DNSCache:** `gke: {dns: cloudDns}`. Autopilot clusters use Cloud DNS. For a Standard cluster, the **DNS provider** field on the cluster’s page in the Google Cloud console shows the provider.
* **kube-dns with [NodeLocal DNSCache](https://docs.cloud.google.com/kubernetes-engine/docs/how-to/nodelocal-dns-cache):** `gke: {dns: nodeLocalCache, kubeDnsUpstreamIP: <address>}`. To print the address, run `kubectl -n kube-system get svc kube-dns-upstream -o jsonpath='{.spec.clusterIP}'`. New Standard clusters have this setup by default. A kube-dns cluster runs the cache if `kubectl -n kube-system get pods` lists `node-local-dns` pods.
* **kube-dns without the cache:** No `gke` setting is necessary.

The install guide lists the other settings that depend on your cluster. It also says when `egress.clusterIsPrivate: true` takes the place of `egress.clusterCIDRs`.

Then, install the chart:

```bash
helm install cma \
  oci://us-docker.pkg.dev/anthropic-public-registry/sandboxes/charts/cma-sandboxes \
  --version 0.1.2 \
  --namespace cma \
  -f cma-values.yaml \
  --wait
```

After the install, run the preflight check that the install guide describes.

<Warning>
  Don’t remove the chart with `helm uninstall` alone. That command deletes the network policies and leaves the sessions’ sandboxes running without them. Stop the dispatcher and delete the sandboxes first, in the order that the [Removal section of the install guide](https://github.com/anthropics/anthropic-cli/blob/main/sandboxes/kubernetes/README.md#removal) gives.
</Warning>

### Add tools to the sandbox image

The published sandbox image is Alpine Linux with `bash`, `curl`, `jq`, and the `ant` CLI. The chart runs it with a read-only root filesystem and as a non-root user, so an agent can’t install packages during a session.

To give your agents more tools, such as Python or Git, build both images from the repository at the release’s tag. The [Install section of the install guide](https://github.com/anthropics/anthropic-cli/blob/main/sandboxes/kubernetes/README.md#install) has the commands. Push the images to your registry as `cma-dispatcher` and `cma-sandbox`, with the chart’s version as the tag. Then, set `image.registry` to that registry. If you pin image digests, use the digests of your own images.

### Restrict network egress

By default, the chart’s network policies let a sandbox reach the public IPv4 internet. They block private address ranges, the cloud metadata server, and the addresses in `egress.clusterCIDRs`. A prompt-injected agent can send what it reads to any address that its sandbox can reach. [Network egress](https://github.com/anthropics/anthropic-cli/blob/main/sandboxes/kubernetes/README.md#network-egress) in the install guide has the details.

* **GKE with Dataplane V2:** Set `egress.mode` to `fqdnGke` to limit connections to port 443 on the hosts in `egress.fqdnGke.hosts`. Keep `api.anthropic.com` in that list unless sandboxes call the API through a proxy, and add every host that your agents’ commands need. Unlike the default, this mode has no list of blocked ranges. It allows whatever address a listed host’s name resolves to, so list only hosts whose DNS you trust. A sandbox can still send data out inside DNS lookups.
* **Other clusters and GKE without Dataplane V2:** The default is the only mode.
* **Every cluster:** Network policies don’t cover the ports that the cluster’s own nodes listen on. See [Node isolation you own](https://github.com/anthropics/anthropic-cli/blob/main/sandboxes/kubernetes/README.md#node-isolation-you-own) in the install guide.

A sandbox can also send data out through `api.anthropic.com`. Code in the sandbox can call the API with a Developer API key of its own. It can then use features that contact other servers, such as the [MCP connector](https://platform.claude.com/docs/en/agents-and-tools/mcp-connector). The chart limits which hosts a sandbox can reach, not what it sends to them, so it doesn’t prevent this.

To prevent it, put a proxy outside each sandbox that forwards only that session’s calls to the API. Block every other route to the API. For an example that uses a spawn script, see the [NVIDIA OpenShell sandbox example](https://github.com/anthropics/claude-quickstarts/tree/main/managed-agents/self-hosted-sandboxes/openshell).

## Launch sandboxes with a spawn script

A poller on the host claims work and calls your script once for each work item. The script launches a sandbox for that one session.

<Steps>
  <Step title="Build the sandbox image">
    Install `ant` and set `ant beta:worker run` as the entrypoint. When a sandbox starts, it reads session details from environment variables, handles that session, and exits. The base image must provide `/bin/bash`; the build uses `curl` only to download `ant`.

    <File filename="Dockerfile">
      ```dockerfile
      FROM your-base-image
      ARG ANT_VERSION=2.24.0
      ARG TARGETARCH
      RUN ARCH=$([ "$TARGETARCH" = "arm64" ] && echo arm64 || echo amd64) && \
          curl -fsSL "https://github.com/anthropics/anthropic-cli/releases/download/v${ANT_VERSION}/ant_${ANT_VERSION}_linux_${ARCH}.tar.gz" \
            | tar -xz -C /usr/local/bin ant
      WORKDIR /workspace
      VOLUME /workspace
      ENTRYPOINT ["ant", "beta:worker", "run"]
      ```
    </File>
  </Step>

  <Step title="Write the spawn script">
    The script forwards the session details into a fresh sandbox. It requires `jq` on the poller host.

    <File filename="spawn.sh">
      ```bash
      #!/bin/bash
      # spawn.sh: called once for each claimed work item
      # The claimed work item arrives as JSON on stdin.
      ANTHROPIC_WORK_SECRET="$(jq -r '.secret // empty')"
      export ANTHROPIC_WORK_SECRET
      mkdir -p "/host/outputs/$ANTHROPIC_SESSION_ID"
      exec docker run --rm \
        -e ANTHROPIC_SESSION_ID -e ANTHROPIC_WORK_ID \
        -e ANTHROPIC_ENVIRONMENT_ID -e ANTHROPIC_BASE_URL \
        -e ANTHROPIC_WORK_SECRET \
        -v "/host/outputs/$ANTHROPIC_SESSION_ID":/workspace \
        your-image
      ```
    </File>

    The poller sets `ANTHROPIC_WORK_ID`, `ANTHROPIC_ENVIRONMENT_ID`, `ANTHROPIC_SESSION_ID`, and `ANTHROPIC_ENVIRONMENT_KEY`. `ANTHROPIC_BASE_URL` reaches the script only if you set it on the poller’s host. The script reads `ANTHROPIC_WORK_SECRET` from the work item’s JSON on standard input. See [Environment variables](https://platform.claude.com/docs/en/managed-agents/self-hosted-sandboxes-reference#environment-variables).

    The script leaves the environment key on the host, and the worker in the sandbox authenticates with the [work item’s secret](https://platform.claude.com/docs/en/managed-agents/self-hosted-sandboxes-per-session#forward-the-work-items-secret). If you replace `docker run`, pass only the five variables that it names with `-e`, not the script’s whole environment.

    `/host/outputs` is a host directory you choose. Mounting it at `/workspace` lets you retrieve the session’s deliverables after the sandbox exits. The mount also picks up the downloaded `skills/` tree and any intermediate files.
  </Step>

  <Step title="Start the poller">
    ```bash
    ant beta:worker poll --on-work ./spawn.sh
    ```
  </Step>
</Steps>

## Forward the work item’s secret

Each claimed work item can carry a `secret` (csharp, go: `Secret`) that Anthropic issues for that session. When it does, the worker that runs the session authenticates with the secret. The worker also needs it to mount [memory stores](https://platform.claude.com/docs/en/managed-agents/self-hosted-sandboxes-memory).

A worker that claims and runs sessions in one process passes the secret along itself. `EnvironmentWorker` with `run()` (go: `Run()`) is one such worker, and `ant beta:worker poll` without `--on-work` is another. When your own code sits between the claim and the worker, you forward the secret:

| You claim work with | The secret arrives as | Pass it to the worker as |
| ----- | ----- | ----- |
| `ant beta:worker poll --on-work` | The `secret` field of the work item JSON on your script’s standard input | `ANTHROPIC_WORK_SECRET` in the sandbox’s environment |
| The Python, TypeScript, or Go SDK’s `work.poller()` (typescript: `new WorkPoller()`; go: `environments.NewWorkPoller()`) | The `secret` (go: `Secret`) field of each claimed work item | `ANTHROPIC_WORK_SECRET` in the sandbox’s environment or the `work_secret` (typescript: `workSecret`; go: `WorkSecret`) argument to `handle_item()` (typescript: `handleItem()`; go: `HandleItem()`) |

The agent’s commands can read the worker’s environment variables, so limit what you pass into the sandbox:

* **The secret:** Pass it only into the sandbox that serves that session, and never log it.
* **The environment key:** Keep it out of the sandbox. It gives access to every session in the environment.

See [Security model](https://platform.claude.com/docs/en/managed-agents/self-hosted-sandboxes-security) for how the two credentials relate.

To run on the secret alone, the worker in the sandbox needs one of these versions or later:

* `ant` CLI 1.32.0 (1.33.0 to use memory stores)
* Python SDK 1.5.0
* TypeScript SDK 0.125.0
* Go SDK 1.72.0

A worker that has no usable secret and no environment key exits with an error and runs no tool calls. An older worker exits the same way. The error names the environment key, but don’t add the key. Check the worker’s version, and check that the secret reaches the sandbox.

## Launch sandboxes from the SDK poller

To claim work from your own code instead of `ant beta:worker poll --on-work`, use the poller in the Python, TypeScript, or Go SDK: `work.poller()` (typescript: `new WorkPoller()`; go: `environments.NewWorkPoller()`). It polls the queue and gives you each claimed session, and you launch the sandbox:

<CodeGroup exclude="shell, csharp, java, php, ruby">
  <CodeGroupItem language="cURL">
    Claiming work in a loop and launching a sandbox for each session needs more logic than a single shell command. From the shell, run `ant beta:worker poll --on-work` with a spawn script, as in [Launch sandboxes with a spawn script](https://platform.claude.com/docs/en/managed-agents/self-hosted-sandboxes-per-session#launch-sandboxes-with-a-spawn-script).
  </CodeGroupItem>

  <CodeGroupItem language="CLI">
    To claim work from the shell and launch a sandbox for each session, run `ant beta:worker poll --on-work` with a spawn script. See [Launch sandboxes with a spawn script](https://platform.claude.com/docs/en/managed-agents/self-hosted-sandboxes-per-session#launch-sandboxes-with-a-spawn-script).
  </CodeGroupItem>

  ```python Python
  import asyncio
  import os

  from anthropic import AsyncAnthropic
  from anthropic.types.beta.environments import BetaSelfHostedWork

  SANDBOX_ENV = (
      "ANTHROPIC_ENVIRONMENT_ID",
      "ANTHROPIC_WORK_ID",
      "ANTHROPIC_SESSION_ID",
      "ANTHROPIC_WORK_SECRET",
      "ANTHROPIC_BASE_URL",  # forwarded only when set on this host
  )


  async def launch_container(work: BetaSelfHostedWork) -> None:
      print(f"claimed session {work.data.id}")
      # Replace `docker run` with your own sandbox launcher. Forward the work item's
      # secret, never the environment key or your API key. The worker inside
      # authenticates with the secret.
      env = os.environ | {
          "ANTHROPIC_WORK_ID": work.id,
          "ANTHROPIC_SESSION_ID": work.data.id,
          "ANTHROPIC_WORK_SECRET": work.secret or "",
      }
      forward = [arg for name in SANDBOX_ENV for arg in ("-e", name)]
      launcher = await asyncio.create_subprocess_exec(
          "docker", "run", "--rm", "--detach", *forward, "your-image", env=env
      )
      await launcher.wait()


  async def main() -> None:
      environment_key = os.environ["ANTHROPIC_ENVIRONMENT_KEY"]
      environment_id = os.environ["ANTHROPIC_ENVIRONMENT_ID"]
      async with AsyncAnthropic(auth_token=environment_key) as client:
          async for work in client.beta.environments.work.poller(
              environment_id=environment_id,
              environment_key=environment_key,
              auto_stop=False,  # the launched sandbox owns the stop call
          ):
              await launch_container(work)


  asyncio.run(main())
  ```

  ```typescript TypeScript
  import { spawn } from "node:child_process";
  import { once } from "node:events";
  import Anthropic from "@anthropic-ai/sdk";
  import { WorkPoller } from "@anthropic-ai/sdk/helpers/beta/environments";
  import type { BetaSelfHostedWork } from "@anthropic-ai/sdk/resources/beta/environments";

  const SANDBOX_ENV = [
    "ANTHROPIC_ENVIRONMENT_ID",
    "ANTHROPIC_WORK_ID",
    "ANTHROPIC_SESSION_ID",
    "ANTHROPIC_WORK_SECRET",
    "ANTHROPIC_BASE_URL" // forwarded only when set on this host
  ];

  const environmentKey = process.env.ANTHROPIC_ENVIRONMENT_KEY!;
  const environmentId = process.env.ANTHROPIC_ENVIRONMENT_ID!;
  const client = new Anthropic({ authToken: environmentKey });

  async function launchContainer(work: BetaSelfHostedWork): Promise<void> {
    console.log(`claimed session ${work.data.id}`);
    // Replace `docker run` with your own sandbox launcher. Forward the work item's
    // secret, never the environment key or your API key. The worker inside
    // authenticates with the secret.
    const env = {
      ...process.env,
      ANTHROPIC_WORK_ID: work.id,
      ANTHROPIC_SESSION_ID: work.data.id,
      ANTHROPIC_WORK_SECRET: work.secret ?? ""
    };
    const forward = SANDBOX_ENV.flatMap((name) => ["-e", name]);
    const launcher = spawn("docker", ["run", "--rm", "--detach", ...forward, "your-image"], {
      env,
      stdio: "inherit"
    });
    await once(launcher, "close");
  }

  const poller = new WorkPoller({
    client,
    environmentId,
    environmentKey,
    autoStop: false // the launched sandbox owns the stop call
  });

  for await (const work of poller) {
    await launchContainer(work);
  }
  ```

  <CodeGroupItem language="C#">
    The C# SDK does not have a helper that polls for work. To claim work from your own code, call the [Environments Work endpoints](https://platform.claude.com/docs/en/api/beta/environments/work) to poll for an item and acknowledge it.
  </CodeGroupItem>

  ```go Go
  package main

  import (
  	"context"
  	"fmt"
  	"log"
  	"os"
  	"os/exec"

  	"github.com/anthropics/anthropic-sdk-go/v2"
  	"github.com/anthropics/anthropic-sdk-go/v2/lib/environments"
  	"github.com/anthropics/anthropic-sdk-go/v2/option"
  	"github.com/anthropics/anthropic-sdk-go/v2/packages/param"
  )

  var sandboxEnv = []string{
  	"ANTHROPIC_ENVIRONMENT_ID",
  	"ANTHROPIC_WORK_ID",
  	"ANTHROPIC_SESSION_ID",
  	"ANTHROPIC_WORK_SECRET",
  	"ANTHROPIC_BASE_URL", // forwarded only when set on this host
  }

  func launchContainer(ctx context.Context, work *anthropic.BetaSelfHostedWork) error {
  	fmt.Printf("claimed session %s\n", work.Data.ID)
  	// Replace `docker run` with your own sandbox launcher. Forward the work item's
  	// secret, never the environment key or your API key. The worker inside
  	// authenticates with the secret.
  	args := []string{"run", "--rm", "--detach"}
  	for _, name := range sandboxEnv {
  		args = append(args, "-e", name)
  	}
  	launcher := exec.CommandContext(ctx, "docker", append(args, "your-image")...)
  	launcher.Env = append(os.Environ(),
  		"ANTHROPIC_WORK_ID="+work.ID,
  		"ANTHROPIC_SESSION_ID="+work.Data.ID,
  		"ANTHROPIC_WORK_SECRET="+work.Secret,
  	)
  	launcher.Stdout, launcher.Stderr = os.Stdout, os.Stderr
  	return launcher.Run()
  }

  func main() {
  	environmentID := os.Getenv("ANTHROPIC_ENVIRONMENT_ID")
  	environmentKey := os.Getenv("ANTHROPIC_ENVIRONMENT_KEY")

  	client := anthropic.NewClient(option.WithAuthToken(environmentKey))

  	ctx := context.Background()

  	poller := environments.NewWorkPoller(ctx, client, environments.WorkPollerOptions{
  		EnvironmentID:  environmentID,
  		EnvironmentKey: environmentKey,
  		AutoStop:       param.NewOpt(false), // the launched sandbox owns the stop call
  	})
  	defer poller.Close()

  	for work, err := range poller.All() {
  		if err != nil {
  			log.Fatal(err)
  		}
  		if err := launchContainer(ctx, work); err != nil {
  			log.Fatal(err)
  		}
  	}
  }
  ```

  <CodeGroupItem language="Java">
    The Java SDK does not have a helper that polls for work. To claim work from your own code, call the [Environments Work endpoints](https://platform.claude.com/docs/en/api/beta/environments/work) to poll for an item and acknowledge it.
  </CodeGroupItem>

  <CodeGroupItem language="PHP">
    The PHP SDK does not have a helper that polls for work. To claim work from your own code, call the [Environments Work endpoints](https://platform.claude.com/docs/en/api/beta/environments/work) to poll for an item and acknowledge it.
  </CodeGroupItem>

  <CodeGroupItem language="Ruby">
    The Ruby SDK does not have a helper that polls for work. To claim work from your own code, call the [Environments Work endpoints](https://platform.claude.com/docs/en/api/beta/environments/work) to poll for an item and acknowledge it.
  </CodeGroupItem>

  <CodeGroupItem language="Rust">
    The Rust SDK does not have a helper that polls for work. To claim work from your own code, call the [Environments Work endpoints](https://platform.claude.com/docs/en/api/beta/environments/work) to poll for an item and acknowledge it.
  </CodeGroupItem>
</CodeGroup>

## Run the SDK worker inside the sandbox

Replace the `ant beta:worker run` entrypoint with an SDK entrypoint when the sandbox must [serve custom tools](https://platform.claude.com/docs/en/managed-agents/self-hosted-sandboxes-custom-tools) or use [non-default memory sync settings](https://platform.claude.com/docs/en/managed-agents/self-hosted-sandboxes-memory#configure-sync). The entrypoint constructs `EnvironmentWorker` and calls `handle_item()` (typescript: `handleItem()`; go: `HandleItem()`), which reads the same `ANTHROPIC_*` variables that the spawn script forwards. The client needs no credential of its own, because the worker authenticates with the [work item’s secret](https://platform.claude.com/docs/en/managed-agents/self-hosted-sandboxes-per-session#forward-the-work-items-secret).

<CodeGroup exclude="shell, csharp, java, php, ruby">
  <CodeGroupItem language="cURL">
    A worker is a long-running process, not a single HTTP request. To serve custom tools or change the memory sync settings, use `EnvironmentWorker` in the Python, TypeScript, or Go SDK.
  </CodeGroupItem>

  <CodeGroupItem language="CLI">
    The `ant` CLI worker (`ant beta:worker run`) can’t serve custom tools or change the memory sync settings. To do either, use `EnvironmentWorker` in the Python, TypeScript, or Go SDK.
  </CodeGroupItem>

  ```python Python
  import asyncio
  import contextlib
  import signal
  from anthropic import AsyncAnthropic
  from anthropic.lib.environments import EnvironmentWorker


  async def main() -> None:
      async with AsyncAnthropic() as client:
          worker = EnvironmentWorker(client, workdir="/workspace")
          # With no arguments, handle_item() reads the ANTHROPIC_* variables the spawn
          # script forwarded. It authenticates with ANTHROPIC_WORK_SECRET.
          task = asyncio.create_task(worker.handle_item())
          # Canceling the task when the container is stopped lets the worker upload
          # changed memory files and remove the store directories before it exits.
          loop = asyncio.get_running_loop()
          for signum in (signal.SIGINT, signal.SIGTERM):
              loop.add_signal_handler(signum, task.cancel)
          with contextlib.suppress(asyncio.CancelledError):
              await task


  asyncio.run(main())
  ```

  ```typescript TypeScript
  import Anthropic from "@anthropic-ai/sdk";
  import { EnvironmentWorker } from "@anthropic-ai/sdk/helpers/beta/environments";

  const client = new Anthropic();
  const controller = new AbortController();
  // Aborting when the container is stopped lets the worker upload changed memory
  // files and remove the store directories before it exits.
  process.once("SIGTERM", () => controller.abort());
  process.once("SIGINT", () => controller.abort());

  // With no arguments, handleItem() reads the ANTHROPIC_* variables the spawn
  // script forwarded. It authenticates with ANTHROPIC_WORK_SECRET.
  await new EnvironmentWorker({
    client,
    workdir: "/workspace",
    signal: controller.signal
  }).handleItem();
  ```

  <CodeGroupItem language="C#">
    The C# SDK does not have `EnvironmentWorker`.
  </CodeGroupItem>

  ```go Go
  package main

  import (
  	"context"
  	"log"
  	"os"
  	"os/signal"
  	"syscall"

  	"github.com/anthropics/anthropic-sdk-go/v2"
  	"github.com/anthropics/anthropic-sdk-go/v2/lib/environments"
  )

  func main() {
  	// Canceling the context when the container is stopped lets the worker upload
  	// changed memory files and remove the store directories before it exits.
  	ctx, stop := signal.NotifyContext(context.Background(), os.Interrupt, syscall.SIGTERM)
  	defer stop()

  	client := anthropic.NewClient()
  	worker := environments.NewEnvironmentWorker(client, environments.EnvironmentWorkerOptions{
  		Workdir: "/workspace",
  	})
  	// With zero-value options, HandleItem reads the ANTHROPIC_* variables the spawn
  	// script forwarded. It authenticates with ANTHROPIC_WORK_SECRET.
  	if err := worker.HandleItem(ctx, environments.HandleItemOptions{}); err != nil {
  		log.Fatalf("worker: %v", err)
  	}
  }
  ```

  <CodeGroupItem language="Java">
    The Java SDK does not have `EnvironmentWorker`.
  </CodeGroupItem>

  <CodeGroupItem language="PHP">
    The PHP SDK does not have `EnvironmentWorker`.
  </CodeGroupItem>

  <CodeGroupItem language="Ruby">
    The Ruby SDK does not have `EnvironmentWorker`.
  </CodeGroupItem>

  <CodeGroupItem language="Rust">
    The Rust SDK does not have `EnvironmentWorker`.
  </CodeGroupItem>
</CodeGroup>

## Stage files for a session

Anthropic doesn’t mount files or GitHub repositories into self-hosted sandboxes. To make session-specific files available:

1. Pass file references, such as an S3 path or commit SHA, in the session’s `metadata` (csharp, go: `Metadata`) field.
2. In your spawn script or `--on-work` handler, retrieve the session (`GET /v1/sessions/{session_id}`) and read `metadata` (csharp, go: `Metadata`). The claimed work item carries the session ID but not the metadata.
3. Stage the files into the working directory before any tool runs.

The cURL sample reads an access token from `ANTHROPIC_AUTH_TOKEN`. To get one, set up Workload Identity Federation with the default `workspace:developer` scope, as [Set up federation](https://platform.claude.com/docs/en/manage-claude/workload-identity-federation#set-up-federation) describes. Then, exchange your workload’s identity token for an access token, as [Authenticate from your workload](https://platform.claude.com/docs/en/manage-claude/workload-identity-federation#authenticate-from-your-workload) shows. Set `ANTHROPIC_AUTH_TOKEN` only in the shell where you run the cURL sample, because it takes precedence over your federation settings. [Authentication](https://platform.claude.com/docs/en/manage-claude/authentication) lists the other credentials that the API accepts, such as the API key from the quickstart.

<CodeGroup>
  ```bash cURL
  curl -sS --fail-with-body https://api.anthropic.com/v1/sessions \
    -H "authorization: Bearer $ANTHROPIC_AUTH_TOKEN" \
    -H "anthropic-version: 2026-10-21" \
    -H "anthropic-beta: managed-agents-2026-04-01" \
    -H "content-type: application/json" \
    -d '{
      "agent": "agent_011CYm1BLqPXpQRk5khsSXrs",
      "environment_id": "env_01595EKxaaTTGwwY3kyXdtbs",
      "metadata": {"input_file": "s3://my-bucket/data.csv"}
    }'
  ```

  ```bash CLI
  ant beta:sessions create \
    --agent agent_011CYm1BLqPXpQRk5khsSXrs \
    --environment-id env_01595EKxaaTTGwwY3kyXdtbs \
    --metadata '{"input_file": "s3://my-bucket/data.csv"}'
  ```

  ```python Python
  session = client.beta.sessions.create(
      agent=agent.id,
      environment_id=environment.id,
      metadata={"input_file": "s3://my-bucket/data.csv"},
  )
  ```

  ```typescript TypeScript
  const session = await client.beta.sessions.create({
    agent: agent.id,
    environment_id: environment.id,
    metadata: { input_file: "s3://my-bucket/data.csv" }
  });
  ```

  ```csharp C#
  var session = await client.Beta.Sessions.Create(new()
  {
      Agent = agent.ID,
      EnvironmentID = environment.ID,
      Metadata = new Dictionary<string, string> { ["input_file"] = "s3://my-bucket/data.csv" },
  });
  ```

  ```go Go
  session, err := client.Beta.Sessions.New(ctx, anthropic.BetaSessionNewParams{
  	Agent:         anthropic.BetaSessionNewParamsAgentUnion{OfString: anthropic.String(agent.ID)},
  	EnvironmentID: environment.ID,
  	Metadata: map[string]string{
  		"input_file": "s3://my-bucket/data.csv",
  	},
  })
  if err != nil {
  	panic(err)
  }
  ```

  ```java Java
  var session = client.beta().sessions().create(SessionCreateParams.builder()
      .agent(agent.id())
      .environmentId(environment.id())
      .metadata(SessionCreateParams.Metadata.builder()
          .putAdditionalProperty("input_file", JsonValue.from("s3://my-bucket/data.csv"))
          .build())
      .build());
  ```

  ```php PHP
  $session = $client->beta->sessions->create(
      agent: $agent->id,
      environmentID: $environment->id,
      metadata: ['input_file' => 's3://my-bucket/data.csv'],
  );
  ```

  ```ruby Ruby
  session = client.beta.sessions.create(
    agent: agent.id,
    environment_id: environment.id,
    metadata: {input_file: "s3://my-bucket/data.csv"}
  )
  ```

  ```rust Rust
  let params = SessionCreateParams::builder()
      .agent(&agent.id)
      .environment_id(&environment.id)
      .metadata([("input_file", "s3://my-bucket/data.csv")])
      .build();
  let session = client.beta().sessions().create(params).await?;
  ```
</CodeGroup>

## Next steps

<CardGroup cols={2}>
  <Card title="Monitor and troubleshoot self-hosted workers" icon="lightning" href="https://platform.claude.com/docs/en/managed-agents/self-hosted-sandboxes-operations">
    Read queue depth, stop sessions and workers cleanly, and fix common failures.
  </Card>
</CardGroup>