---
title: Security model
url: https://platform.claude.com/docs/en/managed-agents/self-hosted-sandboxes-security
description: Shared responsibility model for self-hosted sandbox environments.
featureMetadata:
  topic:
    title: Managed Agents
    url: https://platform.claude.com/docs/en/managed-agents/overview
  status: beta
  betaHeader: managed-agents-2026-04-01
  zdr:
    eligibility: not-eligible
    note: Not eligible for ZDR, except for self-hosted Managed Agents under Legacy ZDR. Sessions are stateful resources; transcripts persist until you delete them.
  supportedModels:
    - claude-fable-5-2
    - claude-mythos-5-2
    - claude-fable-5-1
    - claude-mythos-5-1
    - claude-fable-5
    - claude-mythos-5
    - claude-mythos-preview
    - claude-opus-5-6
    - claude-opus-5-5
    - claude-opus-5
    - claude-sonnet-5-6
    - claude-sonnet-5-5
    - claude-sonnet-5
    - claude-haiku-5-5
    - claude-haiku-4-5-20251001
    - claude-opus-4-8
    - claude-opus-4-7
    - claude-opus-4-6
    - claude-sonnet-4-6
    - claude-opus-4-5-20251101
  supportedPlatforms:
    Claude API: beta
    Claude Platform on AWS: beta
    Claude Models on Google Cloud (Anthropic managed):
      availability: beta
      note: You write your own worker, which calls the Environments Work endpoints.
---

In every environment, Anthropic secures the parts it runs: session and work queue integrity, multitenant isolation, and agent-context minimization. When you self-host sandboxes, the following responsibilities fall to you.

## What you own

* **Sandbox image quality and runtime hardening.** Anthropic does not inspect or verify your sandbox image. Follow best practices such as dropping unnecessary Linux capabilities, running as a non-root user, and using a read-only root filesystem.

* **Network egress controls.** Your VPC and firewall rules determine your sandbox’s network access. Without egress restrictions, a compromised tool execution can reach arbitrary external hosts. Restrict outbound traffic to only the endpoints your tools require.

* **Service key storage and rotation.** The environment service key (`ANTHROPIC_ENVIRONMENT_KEY`) authorizes polling your environment’s work queue and submitting results back to sessions. Store it in a secrets manager, not in environment files or sandbox images. Rotate it immediately if you suspect exposure.

* **Untrusted workload isolation.** The environment service key is scoped to one environment’s work queue. If you run untrusted code inside your sandbox, consider provisioning a separate workspace and environment for each trust boundary. This way, each key reaches only one trust boundary’s sessions, such as one user’s, rather than every session in a shared environment. On a cloud platform, see [Worker credentials on cloud platforms](https://platform.claude.com/docs/en/managed-agents/self-hosted-sandboxes-security#worker-credentials-on-cloud-platforms).

* **Per-session credentials.** Each work item your worker claims can carry a per-session `secret` (csharp, go: `Secret`), which the worker uses in place of the environment service key. Access to [memory stores](https://platform.claude.com/docs/en/managed-agents/memory) requires the `secret` (csharp, go: `Secret`): the memory store endpoints reject the environment service key (see [Forward the work item’s secret](https://platform.claude.com/docs/en/managed-agents/self-hosted-sandboxes-per-session#forward-the-work-items-secret)). Pass the `secret` (csharp, go: `Secret`) only into the sandbox that serves that session, keep it out of images and shared volumes, and never log it.

* **Tool-execution blast radius.** Tools run inside your sandbox with whatever permissions your process has. Apply least privilege to the process user and mount only the directories your tools require.

* **Log retention and session content.** Conversation content and tool outputs pass through your worker and stay in your environment. You are responsible for retaining, redacting, or deleting that data in compliance with your own policies. Anthropic has no visibility into what your worker does with session content once delivered.

* **Memory store contents.** Anthropic hosts [memory stores](https://platform.claude.com/docs/en/managed-agents/memory), including their version history. When a session attaches one, the worker keeps a working copy under `/mnt/memory/` in your sandbox while it serves the session and syncs changes back. The worker deletes that copy when it finishes with the session (see [How the worker handles memory](https://platform.claude.com/docs/en/managed-agents/self-hosted-sandboxes-memory#how-the-worker-handles-memory)). A worker that exits without running its teardown leaves the copy behind. Cleanup of leftover copies, the permissions on that path, and isolation between sessions that share a filesystem are your responsibility.

* **Read-only memory stores.** A store attached with `read_only` access is protected from upload, not from local modification.

  * **What is blocked:** The worker’s `write` and `edit` tools refuse to write under the store’s directory. The worker uploads nothing from that directory. The memory store endpoints reject requests that use the session’s `secret` (csharp, go: `Secret`) to write to the store.
  * **What is not blocked:** Commands that the agent runs through the `bash` tool can change the local copy. So can [custom tools](https://platform.claude.com/docs/en/managed-agents/self-hosted-sandboxes-custom-tools) or MCP servers that you serve from the sandbox, which run with the worker’s permissions.
  * **What happens to a changed file:** For as long as the worker serves the session, later tool calls read the changed file. The worker doesn’t restore it on its own. If that file gets a new version in the store during that time, the worker’s next sync overwrites the local file with that version.
  * **How to prevent local changes too:** Disable the `bash` tool for that agent, and give it no custom tools or MCP servers that write to the sandbox’s filesystem.

## What Anthropic cannot do for you

* **Know that your key leaked.** Anthropic can detect anomalous usage patterns, but cannot know your key was compromised. If you suspect `ANTHROPIC_ENVIRONMENT_KEY` leaked, revoke it and generate a replacement immediately. Revocation is validated on every request, so it takes effect on the worker’s next call.
* **Verify your worker build.** Anthropic does not inspect your sandbox image or runtime. A supply-chain compromise in your image is not detectable from Anthropic’s side.
* **Isolate tools inside your sandbox.** Anthropic’s security boundary stops at the sandbox. How you isolate individual tool executions from each other inside that boundary is entirely your responsibility.
* **Enforce a permission policy against code on the worker’s host.** A [permission policy](https://platform.claude.com/docs/en/managed-agents/permission-policies) determines whether the model’s call to a tool runs. It doesn’t stop code on the same host from reaching a custom tool’s code or credentials directly. That code includes `bash` commands that the agent runs. Serve a custom tool that needs `always_ask` or `auto` from a process that the sandbox can’t reach.
* **Enforce data retention in your environment.** Once session content reaches your worker, it is outside Anthropic’s data lifecycle controls.

## Worker credentials on cloud platforms

If you use Managed Agents through a cloud platform, your worker authenticates with that platform’s credentials instead of the environment service key. See [Worker authentication on cloud platforms](https://platform.claude.com/docs/en/managed-agents/self-hosted-sandboxes#worker-authentication-on-cloud-platforms).

On every cloud platform, run tool calls where they can’t reach the worker’s cloud credentials or the cloud metadata server.

On Claude Models on Google Cloud (Anthropic managed), keep untrusted workloads apart. The worker’s IAM role applies to every workspace in the Google Cloud project. Separate workspaces in that project don’t limit what the worker can reach. Use a separate project for each untrusted workload. See [Access on cloud platforms](https://platform.claude.com/docs/en/manage-claude/workspaces#access-on-cloud-platforms).