---
title: Self-hosted sandboxes
url: https://platform.claude.com/docs/en/managed-agents/self-hosted-sandboxes
description: Run Claude Managed Agents sessions in self-hosted sandboxes, keeping tool execution, files, and network egress in your own infrastructure.
featureMetadata:
  topic:
    title: Managed Agents
    url: https://platform.claude.com/docs/en/managed-agents/overview
  status: beta
  betaHeader: managed-agents-2026-04-01
  zdr:
    eligibility: not-eligible
    note: Not eligible for ZDR, except for self-hosted Managed Agents under Legacy ZDR. Sessions are stateful resources; transcripts persist until you delete them.
  supportedModels:
    - claude-fable-5-2
    - claude-mythos-5-2
    - claude-fable-5-1
    - claude-mythos-5-1
    - claude-fable-5
    - claude-mythos-5
    - claude-mythos-preview
    - claude-opus-5-6
    - claude-opus-5-5
    - claude-opus-5
    - claude-sonnet-5-6
    - claude-sonnet-5-5
    - claude-sonnet-5
    - claude-haiku-5-5
    - claude-haiku-4-5-20251001
    - claude-opus-4-8
    - claude-opus-4-7
    - claude-opus-4-6
    - claude-sonnet-4-6
    - claude-opus-4-5-20251101
  supportedPlatforms:
    Claude API: beta
    Claude Platform on AWS: beta
    Claude Models on Google Cloud (Anthropic managed):
      availability: beta
      note: You write your own worker, which calls the Environments Work endpoints.
---

Self-hosted sandboxes move the agent’s tool execution from Anthropic-managed cloud sandboxes into infrastructure you control, while Anthropic keeps running the agent. To learn what that means and decide whether it fits your agent, see [Choosing an agent environment](https://platform.claude.com/docs/en/managed-agents/choosing-an-environment).

To run the whole Managed Agents service on your own infrastructure, not only the sandboxes, see [self-hosted Claude Managed Agents](https://platform.claude.com/docs/en/managed-agents/self-hosted).

## How it works

A `self_hosted` environment acts as a work queue. You run an **environment worker**, a process on your own infrastructure that serves that queue:

1. You create a [session](https://platform.claude.com/docs/en/managed-agents/sessions) that targets the environment. Anthropic enqueues the session as a work item.
2. Your worker claims the work item and downloads the agent’s [skills](https://platform.claude.com/docs/en/managed-agents/skills) and the session’s [memory stores](https://platform.claude.com/docs/en/managed-agents/memory).
3. Claude runs on Anthropic’s side and requests tool calls. Your worker runs each call locally and posts the result back.

Tool inputs and outputs still flow to Managed Agents on Anthropic’s side, so the model can receive results and determine what to do next. Anthropic stores skills and memory stores. Your sandbox holds a copy for the session. To learn where each part of a session runs, see [What the sandbox can and cannot do](https://platform.claude.com/docs/en/managed-agents/secure-deployment-risks#what-the-sandbox-can-and-cannot-do).

Self-hosted sandboxes support every Claude model available in Managed Agents. You configure the model on the agent, not the environment.

The `ant` CLI and the Python, TypeScript, and Go SDKs ship prebuilt workers. Sandbox providers such as Cloudflare, Daytona, and Modal also publish their own [platform guides](https://platform.claude.com/docs/en/managed-agents/self-hosted-sandboxes#platform-guides).

## Quickstart

This quickstart runs one always-on worker with the `ant` CLI, sends it a session, and confirms that the agent’s tool calls ran on your host.

### Prerequisites

These steps use the Claude API and the `ant` worker. For what changes on a cloud platform, see [Worker authentication on cloud platforms](https://platform.claude.com/docs/en/managed-agents/self-hosted-sandboxes#worker-authentication-on-cloud-platforms).

* **An agent:** If you don’t have one, complete [Get started with Claude Managed Agents](https://platform.claude.com/docs/en/managed-agents/quickstart) first and note the agent ID.
* **A Linux or macOS host:** The host needs `/bin/bash` at that exact path. The worker needs only outbound HTTPS.
* **A Claude API key:** You use it from your own machine to create sessions and read queue stats. Keep it off the worker host, where agent tool calls could read it.
* **The `ant` CLI or the SDK on your own machine:** The stats and session steps in this quickstart run there, not on the worker host. Install the CLI the same way that you install it on the worker host in [Run your first session](https://platform.claude.com/docs/en/managed-agents/self-hosted-sandboxes#run-your-first-session), or install the SDK as [SDKs, CLI, and libraries](https://platform.claude.com/docs/en/cli-sdks-libraries/overview) describes.

<Note>
  On macOS, the worker’s bash tool runs the system Bash 3.2 at `/bin/bash`, even if you install a newer Bash with Homebrew. To use memory stores on macOS, first [prepare the macOS host](https://platform.claude.com/docs/en/managed-agents/self-hosted-sandboxes-memory#prepare-a-macos-host).
</Note>

### Run your first session

<Steps>
  <Step title="Create a self-hosted environment">
    In the Claude Console, go to the [Environments](https://platform.claude.com/environments) page (`platform.claude.com/environments`), click **Create environment**, and under **Hosting** select **Self-hosted**.

    Or through the API:

    <CodeGroup defaultLanguage="CLI">
      ```bash cURL
      curl -sS --fail-with-body https://api.anthropic.com/v1/environments \
        -H "x-api-key: $ANTHROPIC_API_KEY" \
        -H "anthropic-version: 2026-10-21" \
        -H "anthropic-beta: managed-agents-2026-04-01" \
        -H "content-type: application/json" \
        -d '{
          "name": "self-hosted",
          "config": {"type": "self_hosted"}
        }'
      ```

      <CodeGroupItem>
        ```bash CLI
        ant apply environment.yaml
        ```

        <File filename="environment.yaml">
          ```yaml
          # yaml-language-server: $schema=https://platform.claude.com/schemas/ant/beta/environment.json
          name: self-hosted
          config:
            type: self_hosted
          ```
        </File>
      </CodeGroupItem>

      ```python Python
      client = anthropic.Anthropic()

      environment = client.beta.environments.create(
          name="self-hosted", config={"type": "self_hosted"}
      )
      print(environment.id)
      ```

      ```typescript TypeScript
      const client = new Anthropic();

      const environment = await client.beta.environments.create({
        name: "self-hosted",
        config: { type: "self_hosted" }
      });
      console.log(environment.id);
      ```

      ```csharp C#
      using Anthropic.Models.Beta.Environments;

      var client = new AnthropicClient();

      var environment = await client.Beta.Environments.Create(
          new EnvironmentCreateParams
          {
              Name = "self-hosted",
              Config = new BetaSelfHostedConfigParams(),
          }
      );
      Console.WriteLine(environment.ID);
      ```

      ```go Go
      client := anthropic.NewClient()

      environment, err := client.Beta.Environments.New(context.Background(), anthropic.BetaEnvironmentNewParams{
      	Name: "self-hosted",
      	Config: anthropic.BetaEnvironmentNewParamsConfigUnion{
      		OfSelfHosted: &anthropic.BetaSelfHostedConfigParams{},
      	},
      })
      if err != nil {
      	panic(err)
      }
      fmt.Println(environment.ID)
      ```

      ```java Java
      import com.anthropic.models.beta.environments.BetaSelfHostedConfigParams;
      import com.anthropic.models.beta.environments.EnvironmentCreateParams;

      void main() {
          var client = AnthropicOkHttpClient.fromEnv();

          var environment = client.beta().environments().create(
              EnvironmentCreateParams.builder()
                  .name("self-hosted")
                  .config(BetaSelfHostedConfigParams.builder().build())
                  .build()
          );
          IO.println(environment.id());
      }
      ```

      ```php PHP
      $client = new Client();

      $environment = $client->beta->environments->create(
          name: 'self-hosted',
          config: ['type' => 'self_hosted'],
      );
      echo $environment->id, PHP_EOL;
      ```

      ```ruby Ruby
      client = Anthropic::Client.new

      environment = client.beta.environments.create(
        name: "self-hosted",
        config: {type: :self_hosted}
      )
      puts environment.id
      ```

      ```rust Rust
      use anthropic::{
          Client,
          types::beta::environments::{BetaSelfHostedConfigParams, EnvironmentCreateParams},
      };

      #[tokio::main]
      async fn main() -> anthropic::Result<()> {
          let client = Client::from_env()?;

          let config = BetaSelfHostedConfigParams::new();
          let params = EnvironmentCreateParams::new("self-hosted").config(config);
          let environment = client.beta().environments().create(params).await?;
          println!("{}", environment.id);
          Ok(())
      }
      ```

      ```hcl Terraform
      resource "anthropic_beta_environment" "self_hosted" {
        name = "self-hosted"
        config = {
          self_hosted = {}
        }
      }
      ```
    </CodeGroup>
  </Step>

  <Step title="Generate an environment key">
    In the Console, open the environment and click **Generate environment key**. The environment key authenticates the worker to its queue. You can generate one only in the Console, even for an environment you created through the API.

    Export the environment ID and key on the worker host:

    ```bash
    export ANTHROPIC_ENVIRONMENT_KEY="sk-ant-oat01-..."
    export ANTHROPIC_ENVIRONMENT_ID="env_..."
    ```
  </Step>

  <Step title="Install the ant CLI">
    Run this on the worker host.

    <Tabs noDeepLinks>
      <Tab title="curl (macOS, Linux, WSL)">
        ```bash
        curl -fsSL https://platform.claude.com/install/ant.sh | sh
        ```
      </Tab>

      <Tab title="Homebrew (macOS)">
        ```bash
        brew install anthropics/tap/ant
        ```
      </Tab>

      <Tab title="go install">
        You can also install the CLI from source with `go install`, which requires Go 1.26.11 or later.

        ```bash
        go install github.com/anthropics/anthropic-cli/v2/cmd/ant@latest
        ```

        `go install` places the binary in `$(go env GOPATH)/bin`. Add that directory to your `PATH` if it isn’t already there:

        ```bash
        export PATH="$PATH:$(go env GOPATH)/bin"
        ```
      </Tab>
    </Tabs>

    On Windows, you can install the CLI inside [Windows Subsystem for Linux (WSL)](https://learn.microsoft.com/windows/wsl/install) with the curl command. If you sign in with the CLI inside WSL, also run your code there so that it finds your sign-in.

    Check the installation:

    ```bash
    ant --version
    ```
  </Step>

  <Step title="Start the worker">
    Create the working directory, then start the worker with `--workdir` set to it. Without the flag, the worker uses the current directory.

    <Tabs>
      <Tab title="Linux">
        Use `/workspace`, where Anthropic’s cloud sandboxes keep skills and repositories.

        ```bash
        sudo mkdir -p /workspace && sudo chown "$USER" /workspace
        ant beta:worker poll --workdir /workspace
        ```
      </Tab>

      <Tab title="macOS">
        The root volume is read-only, so `mkdir` can’t create `/workspace`. Use a directory in your home directory instead. If the agent uses skills, add this directory’s full path (`echo ~/workspace` prints it) to its system prompt, as [Sandbox filesystem](https://platform.claude.com/docs/en/managed-agents/self-hosted-sandboxes-reference#sandbox-filesystem) describes.

        ```bash
        mkdir -p ~/workspace
        ant beta:worker poll --workdir ~/workspace
        ```
      </Tab>
    </Tabs>

    The worker reads the two variables you exported and polls until you stop it.
  </Step>

  <Step title="Verify the worker is connected">
    On your own machine, set `ANTHROPIC_API_KEY` to your Claude API key (not the environment key) and `ANTHROPIC_ENVIRONMENT_ID` (python, ruby, rust: `environment_id`; typescript, java, csharp: `environmentId`; go: `environmentID`; php: `$environmentId`) to the environment ID. Confirm that `workers_polling` (java, php: `workersPolling`; csharp, go: `WorkersPolling`) is at least 1:

    <CodeGroup>
      ```bash cURL
      curl -sS --fail-with-body "https://api.anthropic.com/v1/environments/$ANTHROPIC_ENVIRONMENT_ID/work/stats" \
        -H "x-api-key: $ANTHROPIC_API_KEY" \
        -H "anthropic-version: 2026-10-21" \
        -H "anthropic-beta: managed-agents-2026-04-01"
      ```

      ```bash CLI
      ant beta:environments:work stats --environment-id "$ANTHROPIC_ENVIRONMENT_ID"
      ```

      ```python Python
      client = anthropic.Anthropic()

      stats = client.beta.environments.work.stats(environment_id)
      print(f"workers_polling={stats.workers_polling}")
      ```

      ```typescript TypeScript
      const client = new Anthropic();

      const stats = await client.beta.environments.work.stats(environmentId);

      console.log(`workers_polling=${stats.workers_polling}`);
      ```

      ```csharp C#
      var client = new AnthropicClient();

      var stats = await client.Beta.Environments.Work.Stats(environmentId);

      Console.WriteLine($"workers_polling={stats.WorkersPolling}");
      ```

      ```go Go
      client := anthropic.NewClient()

      stats, err := client.Beta.Environments.Work.Stats(
      	context.Background(),
      	environmentID,
      	anthropic.BetaEnvironmentWorkStatsParams{},
      )
      if err != nil {
      	panic(err)
      }

      fmt.Printf("workers_polling=%d\n", stats.WorkersPolling)
      ```

      ```java Java
      var client = AnthropicOkHttpClient.fromEnv();

      var stats = client.beta().environments().work().stats(environmentId);

      IO.println("workers_polling=" + stats.workersPolling().orElse(null));
      ```

      ```php PHP
      $client = new Client();

      $stats = $client->beta->environments->work->stats($environmentId);

      printf("workers_polling=%d\n", $stats->workersPolling);
      ```

      ```ruby Ruby
      client = Anthropic::Client.new

      stats = client.beta.environments.work.stats(environment_id)

      puts "workers_polling=#{stats.workers_polling}"
      ```

      ```rust Rust
      let client = anthropic::Client::from_env()?;

      let work = client.beta().environments().work();
      let stats = work.stats(environment_id).await?;

      println!("workers_polling={}", stats.workers_polling.unwrap_or(0));
      ```
    </CodeGroup>

    If `workers_polling` (java, php: `workersPolling`; csharp, go: `WorkersPolling`) stays at 0, see [Troubleshooting](https://platform.claude.com/docs/en/managed-agents/self-hosted-sandboxes-operations#troubleshooting).
  </Step>

  <Step title="Start a session">
    Set `AGENT_ID` (python, ruby, rust: `agent_id`; typescript, java, csharp: `agentId`; go: `agentID`; php: `$agentId`) to your agent’s ID. Create a session that targets the environment, then send it a task:

    <CodeGroup>
      ```bash cURL
      # Create a session
      curl -sS --fail-with-body https://api.anthropic.com/v1/sessions \
        -H "x-api-key: $ANTHROPIC_API_KEY" \
        -H "anthropic-version: 2026-10-21" \
        -H "anthropic-beta: managed-agents-2026-04-01" \
        -H "content-type: application/json" \
        -d '{
          "agent": "'"$AGENT_ID"'",
          "environment_id": "'"$ANTHROPIC_ENVIRONMENT_ID"'"
        }'

      # Send it a task: SESSION_ID is the ID from the create response
      curl -sS --fail-with-body "https://api.anthropic.com/v1/sessions/$SESSION_ID/events" \
        -H "x-api-key: $ANTHROPIC_API_KEY" \
        -H "anthropic-version: 2026-10-21" \
        -H "anthropic-beta: managed-agents-2026-04-01" \
        -H "content-type: application/json" \
        -d '{
          "events": [
            {
              "type": "user.message",
              "content": [
                {
                  "type": "text",
                  "text": "Write the output of \"uname -a\" to hello.txt in your working directory."
                }
              ]
            }
          ]
        }'
      ```

      ```bash CLI
      # Create a session
      ant beta:sessions create \
        --agent "$AGENT_ID" \
        --environment-id "$ANTHROPIC_ENVIRONMENT_ID"

      # Send it a task: SESSION_ID is the ID from the create response
      ant beta:sessions:events send --session-id "$SESSION_ID" <<'YAML'
      events:
        - type: user.message
          content:
            - type: text
              text: Write the output of "uname -a" to hello.txt in your working directory.
      YAML
      ```

      ```python Python
      session = client.beta.sessions.create(
          agent=agent_id,
          environment_id=environment_id,
      )

      client.beta.sessions.events.send(
          session.id,
          events=[
              {
                  "type": "user.message",
                  "content": [
                      {
                          "type": "text",
                          "text": 'Write the output of "uname -a" to hello.txt in your working directory.',
                      },
                  ],
              },
          ],
      )
      ```

      ```typescript TypeScript
      const session = await client.beta.sessions.create({
        agent: agentId,
        environment_id: environmentId
      });

      await client.beta.sessions.events.send(session.id, {
        events: [
          {
            type: "user.message",
            content: [
              {
                type: "text",
                text: 'Write the output of "uname -a" to hello.txt in your working directory.'
              }
            ]
          }
        ]
      });
      ```

      ```csharp C#
      var session = await client.Beta.Sessions.Create(new()
      {
          Agent = agentId,
          EnvironmentID = environmentId,
      });

      await client.Beta.Sessions.Events.Send(session.ID, new()
      {
          Events =
          [
              new BetaManagedAgentsUserMessageEventParams
              {
                  Content =
                  [
                      new BetaManagedAgentsTextBlock
                      {
                          Text = "Write the output of \"uname -a\" to hello.txt in your working directory.",
                      },
                  ],
              },
          ],
      });
      ```

      ```go Go
      session, err := client.Beta.Sessions.New(context.Background(), anthropic.BetaSessionNewParams{
      	Agent:         anthropic.BetaSessionNewParamsAgentUnion{OfString: anthropic.String(agentID)},
      	EnvironmentID: environmentID,
      })
      if err != nil {
      	panic(err)
      }

      _, err = client.Beta.Sessions.Events.Send(context.Background(), session.ID, anthropic.BetaSessionEventSendParams{
      	Events: []anthropic.BetaManagedAgentsEventParamsUnion{{
      		OfUserMessage: &anthropic.BetaManagedAgentsUserMessageEventParams{
      			Content: []anthropic.BetaManagedAgentsUserMessageEventParamsContentUnion{{
      				OfText: &anthropic.BetaManagedAgentsTextBlockParam{
      					Text: "Write the output of \"uname -a\" to hello.txt in your working directory.",
      				},
      			}},
      		},
      	}},
      })
      if err != nil {
      	panic(err)
      }
      ```

      ```java Java
      var session = client.beta().sessions().create(SessionCreateParams.builder()
          .agent(agentId)
          .environmentId(environmentId)
          .build());

      client.beta().sessions().events().send(
          session.id(),
          EventSendParams.builder()
              .addEvent(BetaManagedAgentsUserMessageEventParams.builder()
                  .addTextContent("Write the output of \"uname -a\" to hello.txt in your working directory.")
                  .build())
              .build());
      ```

      ```php PHP
      $session = $client->beta->sessions->create(
          agent: $agentId,
          environmentID: $environmentId,
      );

      $client->beta->sessions->events->send(
          $session->id,
          events: [
              [
                  'type' => 'user.message',
                  'content' => [['type' => 'text', 'text' => 'Write the output of "uname -a" to hello.txt in your working directory.']],
              ],
          ],
      );
      ```

      ```ruby Ruby
      session = client.beta.sessions.create(
        agent: agent_id,
        environment_id: environment_id
      )

      client.beta.sessions.events.send_(
        session.id,
        events: [
          {
            type: :"user.message",
            content: [{type: :text, text: 'Write the output of "uname -a" to hello.txt in your working directory.'}]
          }
        ]
      )
      ```

      ```rust Rust
      let params = SessionCreateParams::builder()
          .agent(agent_id)
          .environment_id(environment_id)
          .build();
      let session = client.beta().sessions().create(params).await?;

      let task = r#"Write the output of "uname -a" to hello.txt in your working directory."#;
      let params = EventSendParams::builder()
          .session_id(&session.id)
          .add_event(BetaManagedAgentsEventParams::user_message(task))
          .build();
      client.beta().sessions().events().send(params).await?;
      ```
    </CodeGroup>

    The session waits in the environment’s queue until a worker claims it. If no worker is connected, the session stays queued rather than failing.
  </Step>

  <Step title="Confirm the tools ran on your host">
    On the worker host, read the file the agent wrote:

    <Tabs>
      <Tab title="Linux">
        ```bash
        cat /workspace/hello.txt
        ```
      </Tab>

      <Tab title="macOS">
        ```bash
        cat ~/workspace/hello.txt
        ```
      </Tab>
    </Tabs>

    The file describes your own host’s kernel, so the agent’s tool calls ran there. To follow the agent’s work in real time, see [Session event stream](https://platform.claude.com/docs/en/managed-agents/events-and-streaming).
  </Step>
</Steps>

## Worker authentication on cloud platforms

If you use Managed Agents through one of the following cloud platforms, your worker authenticates with that platform’s credentials. Environment keys generated in the Claude Console don’t work there. The calls you make from your own machine also use the platform’s credentials instead of a Claude API key. For how those calls change, see [Making requests on Claude Models on Google Cloud (Anthropic managed)](https://platform.claude.com/docs/en/build-with-claude/claude-models-on-google-cloud/anthropic-managed#making-requests) or [Making requests on Claude Platform on AWS](https://platform.claude.com/docs/en/build-with-claude/claude-platform-on-aws#making-requests).

### Claude Platform on AWS

On [Claude Platform on AWS](https://platform.claude.com/docs/en/build-with-claude/claude-platform-on-aws), the worker authenticates with AWS IAM (SigV4) or an [API key generated in the AWS Console](https://platform.claude.com/docs/en/build-with-claude/claude-platform-on-aws#api-key-authentication).

Attach the [`AnthropicSelfHostedEnvironmentAccess`](https://platform.claude.com/docs/en/api/claude-platform-on-aws-iam-actions#managed-policies) managed policy to the IAM principal your worker runs as. That principal also needs two AWS Security Token Service (AWS STS) actions: `sts:GetWebIdentityToken` and `sts:TagGetWebIdentityToken`. Grant both in a policy of your own, as shown in [IAM policies](https://platform.claude.com/docs/en/build-with-claude/claude-platform-on-aws#iam-policies).

### Claude Models on Google Cloud (Anthropic managed)

On [Claude Models on Google Cloud (Anthropic managed)](https://platform.claude.com/docs/en/build-with-claude/claude-models-on-google-cloud/anthropic-managed), you write your own worker instead of running a prebuilt one. Your worker calls the [Environments Work endpoints](https://platform.claude.com/docs/en/api/beta/environments/work) directly and authenticates with [Google Cloud credentials](https://platform.claude.com/docs/en/build-with-claude/claude-models-on-google-cloud/anthropic-managed#authentication).

Grant the worker’s Google Cloud identity `roles/claude.user` on the project. That role includes every permission that a worker needs. For the permission that each call needs, see [IAM permissions for environments](https://platform.claude.com/docs/en/api/claude-models-on-google-cloud-anthropic-managed-iam-permissions#environments). Keep the worker’s credentials out of reach of tool calls, as [Worker credentials on cloud platforms](https://platform.claude.com/docs/en/managed-agents/self-hosted-sandboxes-security#worker-credentials-on-cloud-platforms) describes.

To follow [Run your first session](https://platform.claude.com/docs/en/managed-agents/self-hosted-sandboxes#run-your-first-session) with your own worker, make these changes:

* Skip “Generate an environment key,” “Install the ant CLI,” and “Start the worker.” Start your own worker instead, and give it the environment ID.
* Give your worker an ID that no other worker uses. Have it send that same ID in the `Anthropic-Worker-ID` header each time it [polls for work](https://platform.claude.com/docs/en/api/beta/environments/work/poll). The step “Verify the worker is connected” counts only workers that send this header.
* In the last step, look for the file in your worker’s working directory.

You still need the `ant` CLI or the SDK on your own machine, as [Prerequisites](https://platform.claude.com/docs/en/managed-agents/self-hosted-sandboxes#prerequisites) describes.

## Session resources

Self-hosted sandboxes support `memory_store` resources only. If a session on a self-hosted environment includes a `file` or `github_repository` resource, the API rejects it with a 400 error. The message refers to `resources` in general and doesn’t name the type:

```text wrap
Environment env_... is a self-hosted environment. `resources` are not supported with self-hosted environments.
```

[Scheduled deployments](https://platform.claude.com/docs/en/managed-agents/scheduled-deployments) that target a self-hosted environment follow the same rule. To give a session its own input files, see [Stage files for a session](https://platform.claude.com/docs/en/managed-agents/self-hosted-sandboxes-per-session#stage-files-for-a-session).

## Self-hosted sandboxes and MCP tunnels

Self-hosting controls *where the agent’s code runs*. [MCP tunnels](https://platform.claude.com/docs/en/agents-and-tools/mcp-tunnels/overview) control *how Anthropic reaches MCP servers in your network*. The two are independent:

* A session in Anthropic’s cloud sandboxes can reach private MCP servers through a tunnel. For example, a private MCP server might sit in front of a database or an internal API behind your firewall.
* A self-hosted session can use either tunneled or public MCP servers.

Use both when you want execution and tool access to stay inside your boundary. To skip the tunnel, [wrap the MCP server as custom tools](https://platform.claude.com/docs/en/managed-agents/self-hosted-sandboxes-custom-tools#wrap-an-mcp-server-as-custom-tools) that your worker serves.

## Platform guides

The self-hosted sandboxes pages describe how to build a worker on any sandboxing platform. For Kubernetes, use the Helm chart in [Run sandboxes on Kubernetes](https://platform.claude.com/docs/en/managed-agents/self-hosted-sandboxes-per-session#run-sandboxes-on-kubernetes). These providers also publish guides for their own platforms:

* [AWS Lambda MicroVMs](https://docs.aws.amazon.com/lambda/latest/dg/microvms-integrations-claude-managed-agents.html)
* [Blaxel](https://docs.blaxel.ai/Tutorials/Claude-Managed-Agents)
* [Cloudflare](https://developers.cloudflare.com/sandbox/claude-managed-agents/)
* [Daytona](https://www.daytona.io/docs/en/guides/claude/claude-managed-agents)
* [E2B](https://e2b.dev/docs/agents/claude-managed-agents)
* [Fly.io](https://docs.sprites.dev/integrations/claude-managed-agents/)
* [GKE Agent Sandbox](https://github.com/GoogleCloudPlatform/kubernetes-engine-samples/tree/main/ai-ml/anthropic-agent-sandbox)
* [Modal](https://github.com/modal-labs/claude-managed-agents-modal-sandbox)
* [Namespace](https://namespace.so/docs/integrations/claude)
* [Superserve](https://docs.superserve.ai/integrations/managed-agents/claude-managed-agents)
* [Vercel](https://vercel.com/kb/guide/run-claude-managed-agent-tools-with-vercel-sandbox)

## Next steps

<CardGroup cols={2}>
  <Card title="Deploy self-hosted workers" icon="play" href="https://platform.claude.com/docs/en/managed-agents/self-hosted-sandboxes-workers">
    Choose a deployment pattern, run an always-on worker, or trigger workers from webhooks.
  </Card>

  <Card title="Run one sandbox per session" icon="cube" href="https://platform.claude.com/docs/en/managed-agents/self-hosted-sandboxes-per-session">
    Launch sandboxes with the Helm chart on Kubernetes, a spawn script, or the SDK poller.
  </Card>

  <Card title="Memory stores in self-hosted sandboxes" icon="brain" href="https://platform.claude.com/docs/en/managed-agents/self-hosted-sandboxes-memory">
    Prepare the host, configure sync, and handle read-only stores and conflicts.
  </Card>

  <Card title="Custom tools in self-hosted sandboxes" icon="tool" href="https://platform.claude.com/docs/en/managed-agents/self-hosted-sandboxes-custom-tools">
    Serve your own tools from the worker, including tools from an MCP server inside your network.
  </Card>

  <Card title="Monitor and troubleshoot self-hosted workers" icon="lightning" href="https://platform.claude.com/docs/en/managed-agents/self-hosted-sandboxes-operations">
    Read queue depth, stop sessions and workers cleanly, and fix common failures.
  </Card>

  <Card title="Self-hosted worker reference" icon="book" href="https://platform.claude.com/docs/en/managed-agents/self-hosted-sandboxes-reference">
    CLI flags, environment variables, filesystem paths, and SDK helper options.
  </Card>

  <Card title="Security model" icon="lock" href="https://platform.claude.com/docs/en/managed-agents/self-hosted-sandboxes-security">
    Shared responsibility model for self-hosted sandbox environments.
  </Card>
</CardGroup>

## Availability

Self-hosted sandboxes are in beta on every model.

### API support

#### Claude API, [Claude Platform on AWS](https://platform.claude.com/docs/en/build-with-claude/claude-platform-on-aws)

| API | Status | Models |
| ----- | ----- | ----- |
| [Managed Agents](https://platform.claude.com/docs/en/managed-agents/overview) | Beta | [All models](https://platform.claude.com/docs/en/models/overview) |

#### [Claude Models on Google Cloud (Anthropic managed)](https://platform.claude.com/docs/en/build-with-claude/claude-models-on-google-cloud/anthropic-managed)

| API | Status | Models |
| ----- | ----- | ----- |
| [Managed Agents](https://platform.claude.com/docs/en/managed-agents/overview) | Beta<sup>1</sup> | All models |

1. You write your own worker, which calls the Environments Work endpoints.

### Required beta headers

[Beta headers overview](https://platform.claude.com/docs/en/api/beta-headers)

Beta headers allow you to access experimental features and new model capabilities before they become part of the standard API.

* `managed-agents-2026-04-01`

### Data handling

[Data handling overview](https://platform.claude.com/docs/en/manage-claude/api-and-data-retention#feature-eligibility)

| Item | Zero data retention | HIPAA |
| ----- | ----- | ----- |
| Status | Not eligible | Not eligible |
| Details | Not eligible for ZDR, except for self-hosted Managed Agents under Legacy ZDR. Sessions are stateful resources; transcripts persist until you delete them. [Learn more](https://platform.claude.com/docs/en/managed-agents/self-hosted-data-and-access#how-long-data-is-kept) | Not eligible for HIPAA. Applies to all Managed Agents sub-features. |

Applicable endpoints:

* `/v1/agents`
* `/v1/sessions`
* `/v1/environments`