---
title: Self-hosted worker reference
url: https://platform.claude.com/docs/en/managed-agents/self-hosted-sandboxes-reference
description: "Reference for self-hosted sandbox workers: ant CLI flags, environment variables, host requirements, filesystem paths, and SDK helper options."
featureMetadata:
  topic:
    title: Managed Agents
    url: https://platform.claude.com/docs/en/managed-agents/overview
  status: beta
  betaHeader: managed-agents-2026-04-01
  zdr:
    eligibility: not-eligible
    note: Not eligible for ZDR, except for self-hosted Managed Agents under Legacy ZDR. Sessions are stateful resources; transcripts persist until you delete them.
  supportedModels:
    - claude-fable-5-2
    - claude-mythos-5-2
    - claude-fable-5-1
    - claude-mythos-5-1
    - claude-fable-5
    - claude-mythos-5
    - claude-mythos-preview
    - claude-opus-5-6
    - claude-opus-5-5
    - claude-opus-5
    - claude-sonnet-5-6
    - claude-sonnet-5-5
    - claude-sonnet-5
    - claude-haiku-5-5
    - claude-haiku-4-5-20251001
    - claude-opus-4-8
    - claude-opus-4-7
    - claude-opus-4-6
    - claude-sonnet-4-6
    - claude-opus-4-5-20251101
  supportedPlatforms:
    Claude API: beta
    Claude Platform on AWS: beta
---

This page documents the prebuilt workers that serve a `self_hosted` environment. For task-oriented guides, start with [Self-hosted sandboxes](https://platform.claude.com/docs/en/managed-agents/self-hosted-sandboxes) and [Deploy self-hosted workers](https://platform.claude.com/docs/en/managed-agents/self-hosted-sandboxes-workers).

## CLI commands and flags

| Command | Description |
| ----- | ----- |
| `ant beta:worker poll` | Claims work items from the environment’s queue and runs each session in process. With `--on-work`, calls your script for each work item instead. |
| `ant beta:worker run` | Handles one claimed session and exits. Use it as the entrypoint of a per-session sandbox. |

| Flag | Description |
| ----- | ----- |
| `--environment-id` | The environment to poll for work. Also reads from `ANTHROPIC_ENVIRONMENT_ID`. |
| `--environment-key` | Authenticates the worker with this environment. Also reads from `ANTHROPIC_ENVIRONMENT_KEY`. |
| `--workdir` | Directory where the worker downloads skills and where tools read and write files. Defaults to `.` (the current directory). The directory must exist before the worker starts. |
| `--on-work` | Script to call for each claimed work item instead of running tools in process. Receives session details as environment variables and the work item as JSON on standard input. |
| `--max-idle` | How long the worker waits while a session is idle before `ant beta:worker run` exits or `ant beta:worker poll` moves on to the next work item. Idle time with a [`requires_action` stop reason](https://platform.claude.com/docs/en/managed-agents/events-and-streaming#respond-when-the-session-goes-idle) does not count. Defaults to `60s`. Set it to `0` to turn off the timeout. With an `--on-work` script, `ant beta:worker poll` ignores this flag. Pass it instead to the `ant beta:worker run` command that your script starts. |
| `--max-concurrent-calls` | How many tool calls of a session can run at the same time. Defaults to `1`, so calls run one at a time. With a higher value, calls run concurrently under the [same rules as in the SDK](https://platform.claude.com/docs/en/managed-agents/self-hosted-sandboxes-reference#environment-worker). Set it to `-1` to turn the limit off. With an `--on-work` script, `ant beta:worker poll` ignores this flag. Pass it instead to the `ant beta:worker run` command that your script starts. |
| `--log-format` | Log output format. Use `json` for structured log ingestion. Defaults to `text`. |

## Environment variables

| Variable | Description | Set by |
| ----- | ----- | ----- |
| `ANTHROPIC_ENVIRONMENT_ID` | The environment whose queue the worker serves. | You, on the worker host. The poller passes it to the `--on-work` script. |
| `ANTHROPIC_ENVIRONMENT_KEY` | Authenticates the worker to its queue. | You, on the worker host. The poller passes it to the `--on-work` script. |
| `ANTHROPIC_SESSION_ID` | The session that a claimed work item represents. | The poller, for the `--on-work` script. |
| `ANTHROPIC_WORK_ID` | The claimed work item. | The poller, for the `--on-work` script. |
| `ANTHROPIC_WORK_SECRET` | The work item’s secret for its session. | You. The poller does not set it. See [Forward the work item’s secret](https://platform.claude.com/docs/en/managed-agents/self-hosted-sandboxes-per-session#forward-the-work-items-secret). |
| `ANTHROPIC_BASE_URL` | Overrides the default API endpoint. Optional. | You, on the worker host. |
| `ANTHROPIC_WEBHOOK_SIGNING_KEY` | Verifies incoming webhook payloads. | You, on a webhook handler host. |

## Host requirements

| Worker | Requirement |
| ----- | ----- |
| All workers | A Linux or macOS host with `/bin/bash` at that exact path. The worker’s `bash` tool runs it directly, without consulting `PATH`. On macOS, that is the system Bash 3.2. |
| TypeScript SDK | `unzip` and `tar` on the `PATH`, and Node.js 22 or later. |
| Python and Go SDKs | No additional binaries. These SDKs use their standard libraries for archive extraction. |

[Memory stores](https://platform.claude.com/docs/en/managed-agents/self-hosted-sandboxes-memory#requirements) add their own requirements.

On macOS, the root volume is read-only, so `mkdir` can’t create `/workspace`. Set the worker’s working directory to one that you can write to, such as a `workspace` directory in your home directory. To use memory stores on macOS, first [prepare the macOS host](https://platform.claude.com/docs/en/managed-agents/self-hosted-sandboxes-memory#prepare-a-macos-host).

## Sandbox filesystem

| Path | Contents |
| ----- | ----- |
| `/workspace` | The working directory in the samples on the self-hosted sandboxes pages. It is not the worker’s default: the worker uses the current directory unless you set `--workdir` or `workdir` (go: `Workdir`). Anthropic’s cloud sandboxes keep skills and repositories in `/workspace`. If you use a different working directory, update your agent’s system prompt so Claude can locate the skill files. |
| `<workdir>/skills/<name>/` | The agent’s downloaded skills. |
| `/mnt/memory/<store>/` | A local copy of each attached memory store, one directory per store. The API returns each directory’s full path in the `mount_path` (java, php: `mountPath`; csharp, go: `MountPath`) field of the session’s memory store resource (for example, `/mnt/memory/user-preferences/`). |

The worker creates the memory store directories when it claims a session. It removes them when it finishes with that session or when you [stop the worker gracefully](https://platform.claude.com/docs/en/managed-agents/self-hosted-sandboxes-operations#stop-workers-gracefully). That removes only the local copies, and the memories stay in the store.

Skills can include executables that the agent can run directly. The CLI and SDK workers preserve the executable permissions recorded in the skill bundle when they extract it. If you download skills yourself, set their executable permissions yourself.

### When the worker finishes with a session

The worker finishes with a session in any of these cases:

* The session ends.
* You [stop the session’s work item](https://platform.claude.com/docs/en/managed-agents/self-hosted-sandboxes-operations#stop-a-session-gracefully).
* The session stays idle for the worker’s idle limit. The session itself stays open. When you then send it a new event, such as a user message, the same worker or another one claims it. That worker downloads the stores again.

The idle limit is 60 seconds by default. To change it, use [`--max-idle`](https://platform.claude.com/docs/en/managed-agents/self-hosted-sandboxes-reference#cli-commands-and-flags) for the `ant` CLI worker or [`max_idle` (typescript: `maxIdleMs`; go: `MaxIdle`)](https://platform.claude.com/docs/en/managed-agents/self-hosted-sandboxes-reference#environment-worker) for `EnvironmentWorker`. The [`cma-sandboxes` Helm chart](https://platform.claude.com/docs/en/managed-agents/self-hosted-sandboxes-per-session#run-sandboxes-on-kubernetes) starts its workers with a limit of 30 minutes instead. To change that limit, change the chart’s `sandbox.idleTimeout` setting.

### Final deliverables

Self-hosted sandboxes have no `/mnt/session/outputs` directory. On Anthropic’s cloud sandboxes, the session’s system prompt tells the agent to copy final deliverables there. On self-hosted environments, the system prompt leaves that instruction out. Final deliverables stay wherever the agent writes them, typically under the working directory, and the worker doesn’t upload them.

To collect final deliverables in one place, give the full path of a directory in your agent’s system prompt. Choose a directory that the worker’s file tools can write to:

* **Inside the working directory:** For example, `/workspace/outputs` if the working directory is `/workspace`.
* **Anywhere else, with an SDK worker only:** Add the directory to `allowed_roots` (typescript: `allowedRoots`; go: `AllowedRoots`). See [AgentToolContext and the agent toolset](https://platform.claude.com/docs/en/managed-agents/self-hosted-sandboxes-reference#agent-tool-context-and-the-agent-toolset).

## SDK helpers

The Python, TypeScript, and Go SDKs provide three helpers at different levels of control:

| Helper | What it does | Use it when |
| ----- | ----- | ----- |
| [`EnvironmentWorker`](https://platform.claude.com/docs/en/managed-agents/self-hosted-sandboxes-reference#environment-worker) | Handles polling, setup, and tool runs end to end. | Most cases. |
| [`work.poller()` (typescript: `new WorkPoller()`; go: `environments.NewWorkPoller()`)](https://platform.claude.com/docs/en/managed-agents/self-hosted-sandboxes-reference#work-poller) | Polls the work queue and gives you each claimed session. | You determine how to handle each session, for example by launching a sandbox rather than running tools in process. |
| [`client.beta.sessions.events.tool_runner()` (typescript: `client.beta.sessions.events.toolRunner()`; go: `client.Beta.Sessions.Events.NewToolRunner()`)](https://platform.claude.com/docs/en/managed-agents/self-hosted-sandboxes-reference#session-tool-runner) | Runs tool calls for a single session, given the session ID and a tool list. | You’ve already claimed the work and only need to run the tools. |

### EnvironmentWorker

| Method | Description |
| ----- | ----- |
| `run()` (go: `Run()`) | Runs indefinitely, picking up sessions as they arrive. |
| `handle_item()` (typescript: `handleItem()`; go: `HandleItem()`) | Handles one work item already claimed by a poller. The poller can be `ant beta:worker poll --on-work` or your own code. The method returns when the worker finishes with the item’s session. You can pass `work_id` (typescript: `workId`; go: `WorkID`), `session_id` (typescript: `sessionId`; go: `SessionID`), `environment_id` (typescript: `environmentId`; go: `EnvironmentID`), and `work_secret` (typescript: `workSecret`; go: `WorkSecret`). For each one that you leave out, the method reads the matching [`ANTHROPIC_*` variable](https://platform.claude.com/docs/en/managed-agents/self-hosted-sandboxes-reference#environment-variables). |

| Option | Description |
| ----- | ----- |
| `tools` (go: `ToolsFunc`) | A factory that receives the session’s `AgentToolContext` and returns the tool list. Defaults to the standard agent toolset. |
| `max_idle` (typescript: `maxIdleMs`; go: `MaxIdle`) | How long the worker waits while a session is idle before it finishes with the session. Idle time with a [`requires_action` stop reason](https://platform.claude.com/docs/en/managed-agents/events-and-streaming#respond-when-the-session-goes-idle) does not count. Defaults to 60 seconds. To wait 5 minutes, set it to `300` (typescript: `300_000`; go: `anthropic.Ptr(5 * time.Minute)`). To turn the limit off, set it to `None` (typescript: `0`; go: `new(time.Duration)`). |
| `max_concurrent_calls` (typescript: `maxConcurrentCalls`; go: `MaxConcurrentCalls`) | How many tool calls of a session can run at the same time. Defaults to 1, so calls run one at a time. With a higher value, the calls of different [session threads](https://platform.claude.com/docs/en/managed-agents/session-threads) run concurrently, so your tools must be safe to call concurrently. The calls of one thread still run one at a time, except in a session with [async tools](https://platform.claude.com/docs/en/managed-agents/async-tools). There, only calls to the same built-in tool run one at a time, and `write` and `edit` count as one tool. To turn the limit off, set it to `None` (typescript: `null`; go: `-1`). |
| `memory_sync_interval` (typescript: `memorySyncIntervalMs`; go: `MemorySyncInterval`) | The shortest time between two syncs of the attached memory stores while the session runs. The worker checks the interval after each call to a tool that runs in your sandbox, not on a timer. Defaults to 15 seconds. See [Sync interval](https://platform.claude.com/docs/en/managed-agents/self-hosted-sandboxes-memory#sync-interval). |
| `memory_sync_deletions` (typescript: `memorySyncDeletions`; go: `MemorySyncDeletions`) | Whether files the agent deletes locally are also deleted from the store. See [Deletions](https://platform.claude.com/docs/en/managed-agents/self-hosted-sandboxes-memory#deletions). |

`EnvironmentWorker` manages the `AgentToolContext` and the toolset automatically. Pass a `tools` (go: `ToolsFunc`) factory to customize the tool list:

<CodeGroup exclude="shell, csharp, java, php, ruby">
  <CodeGroupItem language="cURL">
    A worker is a long-running process, not a single HTTP request. To customize the tool list, use `EnvironmentWorker` in the Python, TypeScript, or Go SDK.
  </CodeGroupItem>

  <CodeGroupItem language="CLI">
    The `ant` CLI worker always uses the standard agent toolset. To customize the tool list, use `EnvironmentWorker` in the Python, TypeScript, or Go SDK.
  </CodeGroupItem>

  ```python Python
  import asyncio
  import contextlib
  import os
  import signal
  from anthropic import AsyncAnthropic, beta_async_tool
  from anthropic.lib.environments import EnvironmentWorker
  from anthropic.lib.tools.agent_toolset import beta_bash_tool


  @beta_async_tool
  async def get_order_status(order_id: str) -> str:
      """Look up an order in the internal fulfillment system by order ID."""
      return f"Order {order_id}: shipped"


  async def main() -> None:
      environment_key = os.environ["ANTHROPIC_ENVIRONMENT_KEY"]
      environment_id = os.environ["ANTHROPIC_ENVIRONMENT_ID"]
      async with AsyncAnthropic(auth_token=environment_key) as client:
          worker = EnvironmentWorker(
              client,
              environment_id=environment_id,
              environment_key=environment_key,
              # List every tool that the agent can call. The worker answers no other tool.
              tools=lambda env: [beta_bash_tool(env), get_order_status],
          )
          task = asyncio.create_task(worker.run())
          loop = asyncio.get_running_loop()
          for signum in (signal.SIGINT, signal.SIGTERM):
              loop.add_signal_handler(signum, task.cancel)
          with contextlib.suppress(asyncio.CancelledError):
              await task


  asyncio.run(main())
  ```

  ```typescript TypeScript
  import Anthropic from "@anthropic-ai/sdk";
  import { EnvironmentWorker } from "@anthropic-ai/sdk/helpers/beta/environments";
  import { betaTool } from "@anthropic-ai/sdk/helpers/beta/json-schema";
  import { betaBashTool } from "@anthropic-ai/sdk/tools/agent-toolset/node";

  const getOrderStatus = betaTool({
    name: "get_order_status",
    description: "Look up an order in the internal fulfillment system by order ID.",
    inputSchema: {
      type: "object",
      properties: { order_id: { type: "string", description: "The order ID" } },
      required: ["order_id"]
    },
    run: async ({ order_id }) => `Order ${order_id}: shipped`
  });

  const environmentKey = process.env.ANTHROPIC_ENVIRONMENT_KEY!;
  const environmentId = process.env.ANTHROPIC_ENVIRONMENT_ID!;
  const client = new Anthropic({ authToken: environmentKey });
  const controller = new AbortController();
  process.once("SIGINT", () => controller.abort());
  process.once("SIGTERM", () => controller.abort());

  await new EnvironmentWorker({
    client,
    environmentId,
    environmentKey,
    signal: controller.signal,
    // List every tool that the agent can call. The worker answers no other tool.
    tools: (ctx) => [betaBashTool(ctx), getOrderStatus]
  }).run();
  ```

  <CodeGroupItem language="C#">
    The C# SDK does not have `EnvironmentWorker`. To answer custom tool calls from your own code, send each result on the session’s event stream, as in [Return a custom tool result](https://platform.claude.com/docs/en/managed-agents/events-and-streaming#return-a-custom-tool-result).
  </CodeGroupItem>

  ```go Go
  package main

  import (
  	"context"
  	"log"
  	"os"
  	"os/signal"
  	"syscall"

  	"github.com/anthropics/anthropic-sdk-go/v2"
  	"github.com/anthropics/anthropic-sdk-go/v2/lib/environments"
  	"github.com/anthropics/anthropic-sdk-go/v2/option"
  	"github.com/anthropics/anthropic-sdk-go/v2/toolrunner"
  	"github.com/anthropics/anthropic-sdk-go/v2/tools/agenttoolset"
  )

  type orderStatusInput struct {
  	OrderID string `json:"order_id"`
  }

  func main() {
  	environmentKey := os.Getenv("ANTHROPIC_ENVIRONMENT_KEY")
  	environmentID := os.Getenv("ANTHROPIC_ENVIRONMENT_ID")

  	ctx, stop := signal.NotifyContext(context.Background(), os.Interrupt, syscall.SIGTERM)
  	defer stop()

  	getOrderStatus := toolrunner.NewBetaTool(
  		"get_order_status",
  		"Look up an order in the internal fulfillment system by order ID.",
  		anthropic.BetaToolInputSchemaParam{
  			Properties: map[string]any{
  				"order_id": map[string]any{"type": "string", "description": "The order ID"},
  			},
  			Required: []string{"order_id"},
  		},
  		func(ctx context.Context, input orderStatusInput) (anthropic.BetaToolResultBlockParamContentUnion, error) {
  			return anthropic.BetaToolResultBlockParamContentUnion{
  				OfText: &anthropic.BetaTextBlockParam{Text: "Order " + input.OrderID + ": shipped"},
  			}, nil
  		},
  	)

  	client := anthropic.NewClient(option.WithAuthToken(environmentKey))

  	worker := environments.NewEnvironmentWorker(client, environments.EnvironmentWorkerOptions{
  		EnvironmentID:  environmentID,
  		EnvironmentKey: environmentKey,
  		// List every tool that the agent can call. The worker answers no other tool.
  		ToolsFunc: func(env *agenttoolset.AgentToolContext) []anthropic.BetaTool {
  			return []anthropic.BetaTool{agenttoolset.BetaBashTool(env), getOrderStatus}
  		},
  	})
  	if err := worker.Run(ctx); err != nil {
  		log.Fatalf("worker: %v", err)
  	}
  }
  ```

  <CodeGroupItem language="Java">
    The Java SDK does not have `EnvironmentWorker`. To answer custom tool calls from your own code, send each result on the session’s event stream, as in [Return a custom tool result](https://platform.claude.com/docs/en/managed-agents/events-and-streaming#return-a-custom-tool-result).
  </CodeGroupItem>

  <CodeGroupItem language="PHP">
    The PHP SDK does not have `EnvironmentWorker`. To answer custom tool calls from your own code, send each result on the session’s event stream, as in [Return a custom tool result](https://platform.claude.com/docs/en/managed-agents/events-and-streaming#return-a-custom-tool-result).
  </CodeGroupItem>

  <CodeGroupItem language="Ruby">
    The Ruby SDK does not have `EnvironmentWorker`. To answer custom tool calls from your own code, send each result on the session’s event stream, as in [Return a custom tool result](https://platform.claude.com/docs/en/managed-agents/events-and-streaming#return-a-custom-tool-result).
  </CodeGroupItem>

  <CodeGroupItem language="Rust">
    The Rust SDK does not have `EnvironmentWorker`. To answer custom tool calls from your own code, send each result on the session’s event stream, as in [Return a custom tool result](https://platform.claude.com/docs/en/managed-agents/events-and-streaming#return-a-custom-tool-result).
  </CodeGroupItem>
</CodeGroup>

### Work poller

| Option | Description |
| ----- | ----- |
| `drain` (go: `Drain`) | Whether to stop polling once the queue is empty rather than waiting for new work. |
| `block_ms` (typescript: `blockMs`; go: `BlockMs`) | How long each poll waits for work to arrive before returning, in milliseconds. Must be between 1 and 999. The helper polls again automatically. Pass `null` (python: `None`; go: `param.Null[int64]()`) for a non-blocking check. Defaults to a 999ms long-poll. |
| `reclaim_older_than_ms` (typescript: `reclaimOlderThanMs`; go: `ReclaimOlderThanMs`) | Reclaims work items that were claimed but never acknowledged within this many milliseconds. |
| `auto_stop` (typescript: `autoStop`; go: `AutoStop`) | Whether the poller posts a stop signal for each work item once your loop body finishes with it. Defaults to `true` (python: `True`). Set it to `false` (python: `False`; go: `param.NewOpt(false)`) in the two cases that follow this table. |

Set `auto_stop` (typescript: `autoStop`; go: `AutoStop`) to `false` (python: `False`; go: `param.NewOpt(false)`) in two cases:

1. Your loop calls `handle_item()` (typescript: `handleItem()`; go: `HandleItem()`), which posts the stop itself.
2. Your loop launches a sandbox for the item and moves on. The worker in that sandbox must post the stop when the session’s work ends, as `ant beta:worker run` and `handle_item()` (typescript: `handleItem()`; go: `HandleItem()`) do.

For a complete example, see [Launch sandboxes from the SDK poller](https://platform.claude.com/docs/en/managed-agents/self-hosted-sandboxes-per-session#launch-sandboxes-from-the-sdk-poller).

### Session tool runner

`client.beta.sessions.events.tool_runner()` (typescript: `client.beta.sessions.events.toolRunner()`; go: `client.Beta.Sessions.Events.NewToolRunner()`) takes the same [`max_concurrent_calls` (typescript: `maxConcurrentCalls`; go: `MaxConcurrentCalls`)](https://platform.claude.com/docs/en/managed-agents/self-hosted-sandboxes-reference#environment-worker) option as `EnvironmentWorker`. It also takes a tool list as `tools` (go: `Tools`). To build that list, set up `AgentToolContext` yourself and call `beta_agent_toolset_20260401(env)` (typescript: `betaAgentToolset20260401(ctx)`; go: `agenttoolset.BetaAgentToolset20260401(env)`):

<CodeGroup exclude="shell, csharp, java, php, ruby">
  <CodeGroupItem language="cURL">
    `AgentToolContext` is a helper in the Python, TypeScript, and Go SDKs. cURL has no equivalent. Use one of those SDKs.
  </CodeGroupItem>

  <CodeGroupItem language="CLI">
    `AgentToolContext` is a helper in the Python, TypeScript, and Go SDKs. The `ant` CLI has no equivalent. Use one of those SDKs.
  </CodeGroupItem>

  ```python Python
  from anthropic.lib.tools.agent_toolset import (
      AgentToolContext,
      beta_agent_toolset_20260401,
  )

  async with AgentToolContext(
      workdir="/workspace", client=client, session_id=work.data.id
  ) as env:
      # skills downloaded to /workspace/skills/<name>/
      tools = beta_agent_toolset_20260401(env)
  ```

  ```typescript TypeScript
  import {
    setupSkills,
    betaAgentToolset20260401
  } from "@anthropic-ai/sdk/tools/agent-toolset/node";

  const ctx = { workdir: "/workspace", client, sessionId: work.data.id };
  await setupSkills(ctx);
  const tools = betaAgentToolset20260401(ctx);
  ```

  <CodeGroupItem language="C#">
    The C# SDK does not have `AgentToolContext`.
  </CodeGroupItem>

  ```go Go
  env := &agenttoolset.AgentToolContext{Workdir: "/workspace"}
  if err := env.SetupSkills(ctx, client, work.Data.ID); err != nil {
  	panic(err)
  }
  // skills downloaded to /workspace/skills/<name>/
  tools := agenttoolset.BetaAgentToolset20260401(env)
  ```

  <CodeGroupItem language="Java">
    The Java SDK does not have `AgentToolContext`.
  </CodeGroupItem>

  <CodeGroupItem language="PHP">
    The PHP SDK does not have `AgentToolContext`.
  </CodeGroupItem>

  <CodeGroupItem language="Ruby">
    The Ruby SDK does not have `AgentToolContext`.
  </CodeGroupItem>

  <CodeGroupItem language="Rust">
    The Rust SDK does not have `AgentToolContext`.
  </CodeGroupItem>
</CodeGroup>

### AgentToolContext and the agent toolset

`AgentToolContext` is the execution context for tool calls. It defines the working directory and path policy, and can download the session’s skills.

| Option | Description |
| ----- | ----- |
| `allowed_roots` (typescript: `allowedRoots`; go: `AllowedRoots`) | Directories, in addition to the working directory, that the file tools (`read`, `write`, `edit`, `glob`, `grep`) can reach. |
| `read_only_roots` (typescript: `readOnlyRoots`; go: `ReadOnlyRoots`) | Directories under which `write` and `edit` refuse paths. |

`EnvironmentWorker` adds the session’s memory store directories to `allowed_roots` (typescript: `allowedRoots`; go: `AllowedRoots`) itself, and the directories of stores attached with `access: "read_only"` to `read_only_roots` (typescript: `readOnlyRoots`; go: `ReadOnlyRoots`).

The confinement is a guardrail for the file tools only, not a sandbox. It does not constrain `bash`.

`beta_agent_toolset_20260401(env)` (typescript: `betaAgentToolset20260401(ctx)`; go: `agenttoolset.BetaAgentToolset20260401(env)`) takes an `AgentToolContext` and returns the standard tool implementations (`bash`, `read`, `write`, `edit`, `glob`, `grep`).
