---
title: Authenticate with vaults
url: https://platform.claude.com/docs/en/managed-agents/vaults
description: Register per-user credentials when creating sessions.
featureMetadata:
  topic:
    title: Managed Agents
    url: https://platform.claude.com/docs/en/managed-agents/overview
  status: beta
  betaHeader: managed-agents-2026-04-01
  zdr:
    eligibility: not-eligible
    note: Not eligible for ZDR, except for self-hosted Managed Agents under Legacy ZDR. Sessions are stateful resources; transcripts persist until you delete them.
  supportedModels:
    - claude-fable-5-2
    - claude-mythos-5-2
    - claude-fable-5-1
    - claude-mythos-5-1
    - claude-fable-5
    - claude-mythos-5
    - claude-mythos-preview
    - claude-opus-5-6
    - claude-opus-5-5
    - claude-opus-5
    - claude-sonnet-5-6
    - claude-sonnet-5-5
    - claude-sonnet-5
    - claude-haiku-5-5
    - claude-haiku-4-5-20251001
    - claude-opus-4-8
    - claude-opus-4-7
    - claude-opus-4-6
    - claude-sonnet-4-6
    - claude-opus-4-5-20251101
  supportedPlatforms:
    Claude API: beta
    Claude Platform on AWS: beta
    Claude Models on Google Cloud (Anthropic managed): beta
---

Vaults and credentials are authentication primitives that let you register credentials for third-party services once and reference them by ID at session creation. This means you don’t need to run your own secret store, transmit tokens on every call, or lose track of which end user an agent acted on behalf of.

The vault reference is a per-session parameter, so you can manage your product at the `agent` resource granularity and your users at the `session` resource granularity.

## Create a vault

<Warning>
  Vaults and credentials are workspace-scoped, meaning any API key with workspace access can reference them when creating a session. To revoke access, delete the vault or credential.
</Warning>

A vault is the collection of `credentials` associated with an end user. Give it a `display_name` (java, php: `displayName`; csharp, go: `DisplayName`) and optionally tag it with `metadata` (csharp, go: `Metadata`) so you can map it back to your own user records.

<CodeGroup>
  ```bash cURL
  curl --fail-with-body -sS https://api.anthropic.com/v1/vaults \
    -H "x-api-key: $ANTHROPIC_API_KEY" \
    -H "anthropic-version: 2026-10-21" \
    -H "anthropic-beta: managed-agents-2026-04-01" \
    -H "content-type: application/json" \
    -d '{
      "display_name": "Alice",
      "metadata": {"external_user_id": "usr_abc123"}
    }'
  ```

  <CodeGroupItem>
    ```bash CLI
    ant apply vaults/service_accounts.yaml
    ```

    <File filename="vaults/service_accounts.yaml">
      ```yaml
      # yaml-language-server: $schema=https://platform.claude.com/schemas/ant/beta/vault.json
      display_name: Service accounts
      ```
    </File>

    [`ant apply`](https://platform.claude.com/docs/en/cli-sdks-libraries/cli/apply) creates the vault from `vaults/service_accounts.yaml`, prints its ID, and records it in `claude-lock.json`. To see the vault record, run `ant beta:vaults retrieve`.
  </CodeGroupItem>

  ```python Python
  vault = client.beta.vaults.create(
      display_name="Alice",
      metadata={"external_user_id": "usr_abc123"},
  )
  print(vault.id)  # "vlt_01ABC..."
  ```

  ```typescript TypeScript
  const vault = await client.beta.vaults.create({
    display_name: "Alice",
    metadata: { external_user_id: "usr_abc123" }
  });
  console.log(vault.id); // "vlt_01ABC..."
  ```

  ```csharp C#
  var vault = await client.Beta.Vaults.Create(new()
  {
      DisplayName = "Alice",
      Metadata = new Dictionary<string, string> { ["external_user_id"] = "usr_abc123" },
  });
  Console.WriteLine(vault.ID); // "vlt_01ABC..."
  ```

  ```go Go
  vault, err := client.Beta.Vaults.New(ctx, anthropic.BetaVaultNewParams{
  	DisplayName: "Alice",
  	Metadata:    map[string]string{"external_user_id": "usr_abc123"},
  })
  if err != nil {
  	panic(err)
  }
  fmt.Println(vault.ID) // "vlt_01ABC..."
  ```

  ```java Java
  var vault = client.beta().vaults().create(VaultCreateParams.builder()
      .displayName("Alice")
      .metadata(VaultCreateParams.Metadata.builder()
          .putAdditionalProperty("external_user_id", JsonValue.from("usr_abc123"))
          .build())
      .build());
  IO.println(vault.id()); // "vlt_01ABC..."
  ```

  ```php PHP
  $vault = $client->beta->vaults->create(
      displayName: 'Alice',
      metadata: ['external_user_id' => 'usr_abc123'],
  );
  echo $vault->id . "\n"; // "vlt_01ABC..."
  ```

  ```ruby Ruby
  vault = client.beta.vaults.create(
    display_name: "Alice",
    metadata: {external_user_id: "usr_abc123"}
  )
  puts vault.id # "vlt_01ABC..."
  ```

  ```rust Rust
  let params = VaultCreateParams::new("Alice").metadata([("external_user_id", "usr_abc123")]);
  let vault = client.beta().vaults().create(params).await?;
  println!("{}", vault.id); // "vlt_01ABC..."
  ```

  ```hcl Terraform
  resource "anthropic_beta_vault" "service_accounts" {
    display_name = "Service accounts"
  }
  ```
</CodeGroup>

The response is the full vault record:

```json
{
  "type": "vault",
  "id": "vlt_01ABC...",
  "display_name": "Alice",
  "metadata": { "external_user_id": "usr_abc123" },
  "created_at": "2026-03-18T10:00:00Z",
  "updated_at": "2026-03-18T10:00:00Z",
  "archived_at": null
}
```

## Add a credential

Two credential categories are supported:

* **MCP credentials** (`mcp_oauth`, `static_bearer`, `wag`): each credential is keyed by an `mcp_server_url` (java: `mcpServerUrl`; php: `mcpServerURL`; csharp: `McpServerUrl`; go: `MCPServerURL`). When the agent connects to a server at that URL at session runtime, the token is injected automatically. With `wag`, you store no token, and the agent calls an OAuth-protected server as itself instead of as a user. To set it up, see [Workload authorization grants](https://platform.claude.com/docs/en/managed-agents/workload-authorization-grants).
* **Environment variables** (`environment_variable`): each credential is keyed by a `secret_name` (java, php: `secretName`; csharp, go: `SecretName`) (the environment variable name) and stored in the sandbox as an opaque placeholder. When the agent initiates an outbound request, the opaque placeholder is substituted with the real secret at egress. The agent never sees the secret value. Use this for any service that authenticates through an environment variable, such as CLIs, SDKs, or direct API calls.

The actual credential values you supply (`token` (csharp, go: `Token`), `access_token` (java, php: `accessToken`; csharp, go: `AccessToken`), `refresh_token` (java, php: `refreshToken`; csharp, go: `RefreshToken`), `client_secret` (java, php: `clientSecret`; csharp, go: `ClientSecret`), `secret_value` (java, php: `secretValue`; csharp, go: `SecretValue`)) are treated as sensitive, write-only fields and never returned in API responses.

<Note>
  Environment variable credentials (`environment_variable`) are not yet supported with [self-hosted sandboxes](https://platform.claude.com/docs/en/managed-agents/self-hosted-sandboxes).
</Note>

To get the same behavior with a self-hosted sandbox, you can run your own proxy that replaces placeholder values with the real secrets at egress.

<Tabs>
  <Tab title="MCP OAuth">
    Use `mcp_oauth` when the MCP server uses OAuth 2.0. If you supply a `refresh` (csharp, go: `Refresh`) block, Anthropic refreshes the access token on your behalf when it expires.

    The `refresh.token_endpoint_auth.type` field indicates how to authenticate the refresh call:

    * `none`: public client
    * `client_secret_basic`: HTTP Basic authentication with the client secret
    * `client_secret_post`: client secret in the POST body

    <CodeGroup>
      ```bash cURL
      curl --fail-with-body -sS "https://api.anthropic.com/v1/vaults/$VAULT_ID/credentials" \
        -H "x-api-key: $ANTHROPIC_API_KEY" \
        -H "anthropic-version: 2026-10-21" \
        -H "anthropic-beta: managed-agents-2026-04-01" \
        -H "content-type: application/json" \
        -d @- <<'EOF'
      {
        "display_name": "Alice's Slack",
        "auth": {
          "type": "mcp_oauth",
          "mcp_server_url": "https://mcp.slack.com/mcp",
          "access_token": "xoxp-...",
          "expires_at": "2099-12-31T23:59:59Z",
          "refresh": {
            "token_endpoint": "https://slack.com/api/oauth.v2.user.access",
            "client_id": "1234567890.0987654321",
            "scope": "channels:read chat:write",
            "refresh_token": "xoxe-1-...",
            "token_endpoint_auth": {"type": "client_secret_post", "client_secret": "abc123..."}
          }
        }
      }
      EOF
      ```

      ```bash CLI
      ant beta:vaults:credentials create \
        --vault-id "$VAULT_ID" \
        --display-name "Slack" <<'YAML'
      auth:
        type: mcp_oauth
        mcp_server_url: https://mcp.slack.com/mcp
        access_token: xoxp-...
        expires_at: "2099-12-31T23:59:59Z"
        refresh:
          token_endpoint: https://slack.com/api/oauth.v2.user.access
          client_id: "1234567890.0987654321"
          scope: channels:read chat:write
          refresh_token: xoxe-1-...
          token_endpoint_auth:
            type: client_secret_post
            client_secret: abc123...
      YAML
      ```

      ```python Python
      credential = client.beta.vaults.credentials.create(
          vault_id=vault.id,
          display_name="Alice's Slack",
          auth={
              "type": "mcp_oauth",
              "mcp_server_url": "https://mcp.slack.com/mcp",
              "access_token": "xoxp-...",
              "expires_at": "2099-12-31T23:59:59Z",
              "refresh": {
                  "token_endpoint": "https://slack.com/api/oauth.v2.user.access",
                  "client_id": "1234567890.0987654321",
                  "scope": "channels:read chat:write",
                  "refresh_token": "xoxe-1-...",
                  "token_endpoint_auth": {
                      "type": "client_secret_post",
                      "client_secret": "abc123...",
                  },
              },
          },
      )
      ```

      ```typescript TypeScript
      const credential = await client.beta.vaults.credentials.create(vault.id, {
        display_name: "Alice's Slack",
        auth: {
          type: "mcp_oauth",
          mcp_server_url: "https://mcp.slack.com/mcp",
          access_token: "xoxp-...",
          expires_at: "2099-12-31T23:59:59Z",
          refresh: {
            token_endpoint: "https://slack.com/api/oauth.v2.user.access",
            client_id: "1234567890.0987654321",
            scope: "channels:read chat:write",
            refresh_token: "xoxe-1-...",
            token_endpoint_auth: {
              type: "client_secret_post",
              client_secret: "abc123..."
            }
          }
        }
      });
      ```

      ```csharp C#
      var credential = await client.Beta.Vaults.Credentials.Create(vault.ID, new()
      {
          DisplayName = "Alice's Slack",
          Auth = new BetaManagedAgentsMcpOAuthCreateParams
          {
              McpServerUrl = "https://mcp.slack.com/mcp",
              AccessToken = "xoxp-...",
              ExpiresAt = DateTimeOffset.Parse("2099-12-31T23:59:59Z"),
              Refresh = new()
              {
                  TokenEndpoint = "https://slack.com/api/oauth.v2.user.access",
                  ClientID = "1234567890.0987654321",
                  Scope = "channels:read chat:write",
                  RefreshToken = "xoxe-1-...",
                  TokenEndpointAuth = new BetaManagedAgentsTokenEndpointAuthPostParam
                  {
                      ClientSecret = "abc123...",
                  },
              },
          },
      });
      ```

      ```go Go
      credential, err := client.Beta.Vaults.Credentials.New(ctx, vault.ID, anthropic.BetaVaultCredentialNewParams{
      	DisplayName: anthropic.String("Alice's Slack"),
      	Auth: anthropic.BetaVaultCredentialNewParamsAuthUnion{
      		OfMCPOAuth: &anthropic.BetaManagedAgentsMCPOAuthCreateParams{
      			MCPServerURL: "https://mcp.slack.com/mcp",
      			AccessToken:  "xoxp-...",
      			ExpiresAt:    anthropic.Time(time.Date(2099, time.December, 31, 23, 59, 59, 0, time.UTC)),
      			Refresh: anthropic.BetaManagedAgentsMCPOAuthRefreshParams{
      				TokenEndpoint: "https://slack.com/api/oauth.v2.user.access",
      				ClientID:      "1234567890.0987654321",
      				Scope:         anthropic.String("channels:read chat:write"),
      				RefreshToken:  "xoxe-1-...",
      				TokenEndpointAuth: anthropic.BetaManagedAgentsMCPOAuthRefreshParamsTokenEndpointAuthUnion{
      					OfClientSecretPost: &anthropic.BetaManagedAgentsTokenEndpointAuthPostParam{
      						ClientSecret: "abc123...",
      					},
      				},
      			},
      		},
      	},
      })
      if err != nil {
      	panic(err)
      }
      ```

      ```java Java
      var credential = client.beta().vaults().credentials().create(vault.id(),
          CredentialCreateParams.builder()
              .displayName("Alice's Slack")
              .auth(BetaManagedAgentsMcpOAuthCreateParams.builder()
                  .mcpServerUrl("https://mcp.slack.com/mcp")
                  .accessToken("xoxp-...")
                  .expiresAt(OffsetDateTime.parse("2099-12-31T23:59:59Z"))
                  .refresh(BetaManagedAgentsMcpOAuthRefreshParams.builder()
                      .tokenEndpoint("https://slack.com/api/oauth.v2.user.access")
                      .clientId("1234567890.0987654321")
                      .scope("channels:read chat:write")
                      .refreshToken("xoxe-1-...")
                      .clientSecretPostTokenEndpointAuth("abc123...")
                      .build())
                  .build())
              .build());
      ```

      ```php PHP
      $credential = $client->beta->vaults->credentials->create(
          vaultID: $vault->id,
          displayName: "Alice's Slack",
          auth: ManagedAgentsMCPOAuthCreateParams::with(
              mcpServerURL: 'https://mcp.slack.com/mcp',
              accessToken: 'xoxp-...',
              expiresAt: new \DateTimeImmutable('2099-12-31T23:59:59Z'),
              refresh: ManagedAgentsMCPOAuthRefreshParams::with(
                  tokenEndpoint: 'https://slack.com/api/oauth.v2.user.access',
                  clientID: '1234567890.0987654321',
                  scope: 'channels:read chat:write',
                  refreshToken: 'xoxe-1-...',
                  tokenEndpointAuth: ManagedAgentsTokenEndpointAuthPostParam::with(
                      clientSecret: 'abc123...',
                  ),
              ),
          ),
      );
      ```

      ```ruby Ruby
      credential = client.beta.vaults.credentials.create(
        vault.id,
        display_name: "Alice's Slack",
        auth: {
          type: "mcp_oauth",
          mcp_server_url: "https://mcp.slack.com/mcp",
          access_token: "xoxp-...",
          expires_at: "2099-12-31T23:59:59Z",
          refresh: {
            token_endpoint: "https://slack.com/api/oauth.v2.user.access",
            client_id: "1234567890.0987654321",
            scope: "channels:read chat:write",
            refresh_token: "xoxe-1-...",
            token_endpoint_auth: {
              type: "client_secret_post",
              client_secret: "abc123..."
            }
          }
        }
      )
      ```

      ```rust Rust
      let client_secret_post = BetaManagedAgentsTokenEndpointAuthPostParam::new("abc123...");
      let refresh = BetaManagedAgentsMcpOAuthRefreshParams::builder()
          .token_endpoint("https://slack.com/api/oauth.v2.user.access")
          .client_id("1234567890.0987654321")
          .scope("channels:read chat:write")
          .refresh_token("xoxe-1-...")
          .token_endpoint_auth(client_secret_post)
          .build();
      let auth = BetaManagedAgentsMcpOAuthCreateParams::builder()
          .mcp_server_url("https://mcp.slack.com/mcp")
          .access_token("xoxp-...")
          .expires_at("2099-12-31T23:59:59Z".parse::<Timestamp>()?)
          .refresh(refresh)
          .build();
      let params = CredentialCreateParams::builder()
          .vault_id(&vault.id)
          .display_name("Alice's Slack")
          .auth(auth)
          .build();
      let credential = client.beta().vaults().credentials().create(params).await?;
      ```

      ```hcl Terraform
      # Needs Terraform 1.11 or later for write-only arguments.
      variable "slack_access_token" {
        type      = string
        sensitive = true
        ephemeral = true
      }

      variable "slack_refresh_token" {
        type      = string
        sensitive = true
        ephemeral = true
      }

      variable "slack_client_secret" {
        type      = string
        sensitive = true
        ephemeral = true
      }

      resource "anthropic_beta_vault_credential" "slack" {
        vault_id     = anthropic_beta_vault.service_accounts.id
        display_name = "Slack"

        auth = {
          mcp_oauth = {
            mcp_server_url          = "https://mcp.slack.com/mcp"
            access_token_wo         = var.slack_access_token
            access_token_wo_version = 1
            refresh = {
              token_endpoint           = "https://slack.com/api/oauth.v2.user.access"
              client_id                = "1234567890.0987654321"
              scope                    = "channels:read chat:write"
              refresh_token_wo         = var.slack_refresh_token
              refresh_token_wo_version = 1
              token_endpoint_auth = {
                client_secret_post = {
                  client_secret_wo         = var.slack_client_secret
                  client_secret_wo_version = 1
                }
              }
            }
          }
        }
      }
      ```
    </CodeGroup>

    Set `refresh.token_endpoint` (java, php: `refresh.tokenEndpoint`; csharp, go: `Refresh.TokenEndpoint`) to the token endpoint of the OAuth flow that issued the refresh token, because Anthropic sends every refresh request to that URL and the field can’t be changed after the credential is created.
  </Tab>

  <Tab title="MCP static bearer">
    Use `static_bearer` when the MCP server accepts a fixed bearer token (API key, personal access token, or similar). No refresh flow is needed.

    <CodeGroup>
      ```bash cURL
      curl --fail-with-body -sS "https://api.anthropic.com/v1/vaults/$VAULT_ID/credentials" \
        -H "x-api-key: $ANTHROPIC_API_KEY" \
        -H "anthropic-version: 2026-10-21" \
        -H "anthropic-beta: managed-agents-2026-04-01" \
        -H "content-type: application/json" \
        -d @- <<'EOF'
      {
        "display_name": "Linear API key",
        "auth": {
          "type": "static_bearer",
          "mcp_server_url": "https://mcp.linear.app/mcp",
          "token": "lin_api_your_linear_key"
        }
      }
      EOF
      ```

      ```bash CLI
      ant beta:vaults:credentials create --vault-id "$VAULT_ID" <<'YAML'
      display_name: Linear API key
      auth:
        type: static_bearer
        mcp_server_url: https://mcp.linear.app/mcp
        token: lin_api_your_linear_key
      YAML
      ```

      ```python Python
      bearer_credential = client.beta.vaults.credentials.create(
          vault_id=vault.id,
          display_name="Linear API key",
          auth={
              "type": "static_bearer",
              "mcp_server_url": "https://mcp.linear.app/mcp",
              "token": "lin_api_your_linear_key",
          },
      )
      ```

      ```typescript TypeScript
      const bearerCredential = await client.beta.vaults.credentials.create(vault.id, {
        display_name: "Linear API key",
        auth: {
          type: "static_bearer",
          mcp_server_url: "https://mcp.linear.app/mcp",
          token: "lin_api_your_linear_key"
        }
      });
      ```

      ```csharp C#
      var bearerCredential = await client.Beta.Vaults.Credentials.Create(vault.ID, new()
      {
          DisplayName = "Linear API key",
          Auth = new BetaManagedAgentsStaticBearerCreateParams
          {
              McpServerUrl = "https://mcp.linear.app/mcp",
              Token = "lin_api_your_linear_key",
          },
      });
      ```

      ```go Go
      bearerCredential, err := client.Beta.Vaults.Credentials.New(ctx, vault.ID, anthropic.BetaVaultCredentialNewParams{
      	DisplayName: anthropic.String("Linear API key"),
      	Auth: anthropic.BetaVaultCredentialNewParamsAuthUnion{
      		OfStaticBearer: &anthropic.BetaManagedAgentsStaticBearerCreateParams{
      			MCPServerURL: "https://mcp.linear.app/mcp",
      			Token:        "lin_api_your_linear_key",
      		},
      	},
      })
      if err != nil {
      	panic(err)
      }
      ```

      ```java Java
      var bearerCredential = client.beta().vaults().credentials().create(vault.id(),
          CredentialCreateParams.builder()
              .displayName("Linear API key")
              .auth(BetaManagedAgentsStaticBearerCreateParams.builder()
                  .mcpServerUrl("https://mcp.linear.app/mcp")
                  .token("lin_api_your_linear_key")
                  .build())
              .build());
      ```

      ```php PHP
      $bearerCredential = $client->beta->vaults->credentials->create(
          vaultID: $vault->id,
          displayName: 'Linear API key',
          auth: ManagedAgentsStaticBearerCreateParams::with(
              mcpServerURL: 'https://mcp.linear.app/mcp',
              token: 'lin_api_your_linear_key',
          ),
      );
      ```

      ```ruby Ruby
      bearer_credential = client.beta.vaults.credentials.create(
        vault.id,
        display_name: "Linear API key",
        auth: {
          type: "static_bearer",
          mcp_server_url: "https://mcp.linear.app/mcp",
          token: "lin_api_your_linear_key"
        }
      )
      ```

      ```rust Rust
      let auth = BetaManagedAgentsStaticBearerCreateParams::builder()
          .mcp_server_url("https://mcp.linear.app/mcp")
          .token("lin_api_your_linear_key")
          .build();
      let params = CredentialCreateParams::builder()
          .vault_id(&vault.id)
          .display_name("Linear API key")
          .auth(auth)
          .build();
      let bearer_credential = client.beta().vaults().credentials().create(params).await?;
      ```

      ```hcl Terraform
      # Needs Terraform 1.11 or later for write-only arguments.
      variable "linear_api_key" {
        type      = string
        sensitive = true
        ephemeral = true
      }

      resource "anthropic_beta_vault_credential" "linear" {
        vault_id     = anthropic_beta_vault.service_accounts.id
        display_name = "Linear API key"

        auth = {
          static_bearer = {
            mcp_server_url   = "https://mcp.linear.app/mcp"
            token_wo         = var.linear_api_key
            token_wo_version = 1
          }
        }
      }
      ```
    </CodeGroup>
  </Tab>

  <Tab title="Environment variable">
    Use `environment_variable` to authenticate to external services through an environment variable, such as CLIs, SDKs, or direct API calls. Environment variable credentials work for clients that send the secret value verbatim in an outbound request, so check the client eligibility criteria in this tab before configuring one.

    The `allowed_hosts` (java, php: `allowedHosts`; csharp, go: `AllowedHosts`) array in `networking` (csharp, go: `Networking`) controls which outbound hosts the secret can be substituted for. Use `"type": "limited"` with a specific list, or `"type": "unrestricted"` if the caller reaches domains you can’t enumerate in advance.

    Limiting domains is strongly recommended for security purposes, and prevents your key from ever being shared with unauthorized hosts.

    <Note>
      `allowed_hosts` (java, php: `allowedHosts`; csharp, go: `AllowedHosts`) in `networking` (csharp, go: `Networking`) on a vault credential controls which requests use the secret, not which requests are allowed. For the agent to actually reach a domain, it must also be allowed at the [environment level](https://platform.claude.com/docs/en/managed-agents/environments). Both levels must include the domain (either through `unrestricted` networking or by explicitly listing the domain in `allowed_hosts` (java, php: `allowedHosts`; csharp, go: `AllowedHosts`)) for a secret-substituted request to succeed.
    </Note>

    The optional `injection_location` (java, php: `injectionLocation`; csharp, go: `InjectionLocation`) field scopes where the secret is substituted; the full semantics follow the example.

    <CodeGroup>
      ```bash cURL
      curl --fail-with-body -sS "https://api.anthropic.com/v1/vaults/$VAULT_ID/credentials" \
        -H "x-api-key: $ANTHROPIC_API_KEY" \
        -H "anthropic-version: 2026-10-21" \
        -H "anthropic-beta: managed-agents-2026-04-01" \
        -H "content-type: application/json" \
        -d @- <<'EOF'
      {
        "auth": {
          "type": "environment_variable",
          "secret_name": "NOTION_API_KEY",
          "secret_value": "ntn_your-secret-here",
          "networking": {
            "type": "limited",
            "allowed_hosts": ["api.notion.com"]
          },
          "injection_location": {"header": true}
        },
        "display_name": "Notion API key for sandbox"
      }
      EOF
      ```

      ```bash CLI
      ant beta:vaults:credentials create --vault-id "$VAULT_ID" <<'YAML'
      display_name: Notion API key for sandbox
      auth:
        type: environment_variable
        secret_name: NOTION_API_KEY
        secret_value: ntn_your-secret-here
        injection_location:
          header: true
        networking:
          type: limited
          allowed_hosts: [api.notion.com]
      YAML
      ```

      ```python Python
      env_credential = client.beta.vaults.credentials.create(
          vault_id=vault.id,
          display_name="Notion API key for sandbox",
          auth={
              "type": "environment_variable",
              "secret_name": "NOTION_API_KEY",
              "secret_value": "ntn_your-secret-here",
              "networking": {
                  "type": "limited",
                  "allowed_hosts": ["api.notion.com"],
              },
              "injection_location": {"header": True},
          },
      )
      if env_credential.auth.type == "environment_variable":
          location = env_credential.auth.injection_location
          print(
              f"header: {location.header}, body: {location.body}"
          )  # header: True, body: False
      ```

      ```typescript TypeScript
      const envVarCredential = await client.beta.vaults.credentials.create(vault.id, {
        display_name: "Notion API key for sandbox",
        auth: {
          type: "environment_variable",
          secret_name: "NOTION_API_KEY",
          secret_value: "ntn_your-secret-here",
          networking: {
            type: "limited",
            allowed_hosts: ["api.notion.com"]
          },
          injection_location: { header: true }
        }
      });
      if (envVarCredential.auth.type === "environment_variable") {
        console.log(envVarCredential.auth.injection_location); // { header: true, body: false }
      }
      ```

      ```csharp C#
      var envVarCredential = await client.Beta.Vaults.Credentials.Create(vault.ID, new()
      {
          DisplayName = "Notion API key for sandbox",
          Auth = new BetaManagedAgentsEnvironmentVariableCreateParams
          {
              SecretName = "NOTION_API_KEY",
              SecretValue = "ntn_your-secret-here",
              Networking = new BetaManagedAgentsLimitedCredentialNetworkingParams
              {
                  AllowedHosts = ["api.notion.com"],
              },
              InjectionLocation = new() { Header = true },
          },
      });
      if (envVarCredential.Auth.TryPickBetaManagedAgentsEnvironmentVariableAuthResponse(out var envVarAuth))
      {
          var injectionLocation = envVarAuth.InjectionLocation;
          Console.WriteLine($"Header: {injectionLocation.Header}, Body: {injectionLocation.Body}"); // "Header: True, Body: False"
      }
      ```

      ```go Go
      envVarCredential, err := client.Beta.Vaults.Credentials.New(ctx, vault.ID, anthropic.BetaVaultCredentialNewParams{
      	DisplayName: anthropic.String("Notion API key for sandbox"),
      	Auth: anthropic.BetaVaultCredentialNewParamsAuthUnion{
      		OfEnvironmentVariable: &anthropic.BetaManagedAgentsEnvironmentVariableCreateParams{
      			SecretName:  "NOTION_API_KEY",
      			SecretValue: "ntn_your-secret-here",
      			Networking: anthropic.BetaManagedAgentsCredentialNetworkingParamsUnion{
      				OfLimited: &anthropic.BetaManagedAgentsLimitedCredentialNetworkingParams{
      					AllowedHosts: []string{"api.notion.com"},
      				},
      			},
      			InjectionLocation: anthropic.BetaManagedAgentsInjectionLocationParams{
      				Header: anthropic.Bool(true),
      			},
      		},
      	},
      })
      if err != nil {
      	panic(err)
      }
      if envVarAuth, ok := envVarCredential.Auth.AsAny().(anthropic.BetaManagedAgentsEnvironmentVariableAuthResponse); ok {
      	injectionLocation := envVarAuth.InjectionLocation
      	fmt.Printf("Header:%t Body:%t\n", injectionLocation.Header, injectionLocation.Body) // "Header:true Body:false"
      }
      ```

      ```java Java
      var envVarCredential = client.beta().vaults().credentials().create(vault.id(),
          CredentialCreateParams.builder()
              .displayName("Notion API key for sandbox")
              .auth(BetaManagedAgentsEnvironmentVariableCreateParams.builder()
                  .secretName("NOTION_API_KEY")
                  .secretValue("ntn_your-secret-here")
                  .limitedNetworking(List.of("api.notion.com"))
                  .injectionLocation(BetaManagedAgentsInjectionLocationParams.builder()
                      .header(true)
                      .build())
                  .build())
              .build());
      envVarCredential.auth().environmentVariable().ifPresent(envVarAuth -> {
          var injectionLocation = envVarAuth.injectionLocation();
          IO.println("header=" + injectionLocation.header() + " body=" + injectionLocation.body()); // header=true body=false
      });
      ```

      ```php PHP
      $envVarCredential = $client->beta->vaults->credentials->create(
          vaultID: $vault->id,
          displayName: 'Notion API key for sandbox',
          auth: ManagedAgentsEnvironmentVariableCreateParams::with(
              secretName: 'NOTION_API_KEY',
              secretValue: 'ntn_your-secret-here',
              networking: ManagedAgentsLimitedCredentialNetworkingParams::with(
                  allowedHosts: ['api.notion.com'],
              ),
              injectionLocation: ManagedAgentsInjectionLocationParams::with(header: true),
          ),
      );
      if ($envVarCredential->auth instanceof \Anthropic\Beta\Vaults\Credentials\ManagedAgentsEnvironmentVariableAuthResponse) {
          $injectionLocation = $envVarCredential->auth->injectionLocation;
          echo 'header: ' . json_encode($injectionLocation->header) . "\n"; // header: true
          echo 'body: ' . json_encode($injectionLocation->body) . "\n"; // body: false
      }
      ```

      ```ruby Ruby
      env_credential = client.beta.vaults.credentials.create(
        vault.id,
        display_name: "Notion API key for sandbox",
        auth: {
          type: "environment_variable",
          secret_name: "NOTION_API_KEY",
          secret_value: "ntn_your-secret-here",
          networking: {
            type: "limited",
            allowed_hosts: ["api.notion.com"]
          },
          injection_location: {header: true}
        }
      )
      if env_credential.auth.type == :environment_variable
        env_credential.auth.injection_location => {header:, body:}
        puts "header: #{header}, body: #{body}" # header: true, body: false
      end
      ```

      ```rust Rust
      let networking = BetaManagedAgentsCredentialNetworkingParams::limited(["api.notion.com"]);
      let auth = BetaManagedAgentsEnvironmentVariableCreateParams::builder()
          .secret_name("NOTION_API_KEY")
          .secret_value("ntn_your-secret-here")
          .networking(networking)
          .injection_location(BetaManagedAgentsInjectionLocationParams::new().header(true))
          .build();
      let params = CredentialCreateParams::builder()
          .vault_id(&vault.id)
          .display_name("Notion API key for sandbox")
          .auth(auth)
          .build();
      let env_credential = client.beta().vaults().credentials().create(params).await?;

      if let BetaManagedAgentsCredentialAuth::EnvironmentVariable(auth) = env_credential.auth {
          let location = auth.injection_location;
          // header: true, body: false
          println!("header: {}, body: {}", location.header, location.body);
      }
      ```

      ```hcl Terraform
      # Needs Terraform 1.11 or later for write-only arguments.
      variable "notion_api_key" {
        type      = string
        sensitive = true
        ephemeral = true
      }

      resource "anthropic_beta_vault_credential" "notion" {
        vault_id     = anthropic_beta_vault.service_accounts.id
        display_name = "Notion API key for sandbox"

        auth = {
          environment_variable = {
            secret_name             = "NOTION_API_KEY"
            secret_value_wo         = var.notion_api_key
            secret_value_wo_version = 1
            injection_location = {
              header = true
            }
            networking = {
              limited = {
                allowed_hosts = ["api.notion.com"]
              }
            }
          }
        }
      }
      ```
    </CodeGroup>

    Request payloads are often assembled from content the agent is working with, so the request body is the broader exposure surface. Most services read an API key from a request header, so enabling only `header` (csharp, go: `Header`) is the narrower configuration. It scopes substitution to request header values for that credential.

    The credential’s `injection_location` (java, php: `injectionLocation`; csharp, go: `InjectionLocation`) controls which parts of an outbound request the secret is substituted into. It is an optional object, a sibling of `networking` (csharp, go: `Networking`), with two boolean fields: `header` (csharp, go: `Header`) (request headers) and `body` (csharp, go: `Body`) (request body). `injection_location` (java, php: `injectionLocation`; csharp, go: `InjectionLocation`) is independent of `allowed_hosts` (java, php: `allowedHosts`; csharp, go: `AllowedHosts`) in `networking` (csharp, go: `Networking`): `allowed_hosts` (java, php: `allowedHosts`; csharp, go: `AllowedHosts`) scopes which hosts the secret is substituted for, and `injection_location` (java, php: `injectionLocation`; csharp, go: `InjectionLocation`) scopes which parts of the request it is substituted into.

    `injection_location` (java, php: `injectionLocation`; csharp, go: `InjectionLocation`) behaves differently on create and on update:

    | Operation | `injection_location` behavior |
    | ----- | ----- |
    | Create credential | If you provide the object, any field you omit inside it defaults to `false`: `{"header": true}` creates a header-only credential. Omit the object entirely and both locations are enabled. |
    | Update credential | Fields merge individually: `{"body": false}` disables body substitution and leaves `header` unchanged. |

    A credential must have at least one location enabled, so a create or update that would disable both locations returns a 400 error. Passing an explicit `null` for the `injection_location` (java, php: `injectionLocation`; csharp, go: `InjectionLocation`) object or for either field also returns a 400 error (“omit the field instead”). The response always returns both fields with their resolved values.

    A placeholder in a disabled location is neither substituted nor stripped. The request is sent to the third party with the literal opaque placeholder string in that location. If a request arrives at the third party containing the literal placeholder string, either that location is disabled for the credential or the destination host is not covered by the `allowed_hosts` (java, php: `allowedHosts`; csharp, go: `AllowedHosts`) in the credential’s `networking` (csharp, go: `Networking`).

    <Note>
      Credentials created in the Claude Console enable header injection only. If your client sends the secret in the request body, such as a form-encoded token request, the placeholder passes through literally and the service rejects it with its own authentication error. Enable body injection in the Console form when you create the credential, or update the credential with `{"injection_location": {"body": true}}`.
    </Note>

    The substitution occurs at egress, not inside the sandbox. Anything that processes the credential locally sees the opaque placeholder, not the real value: clients that validate the credential format at startup might reject it, and clients that compute a request signature from the secret (for example, AWS SigV4) produce an invalid signature. Environment variable credentials work for clients that send the secret value verbatim in an outbound request, in a location the credential’s `injection_location` (java, php: `injectionLocation`; csharp, go: `InjectionLocation`) enables.

    Substitution is outbound only. If a client uses the stored secret to fetch a session token (for example, an OAuth client-credentials grant), the returned token arrives in the sandbox unredacted. For exchange-based flows, perform the exchange yourself and store the resulting token in the vault instead.

    <Tip>
      Scope the API key to only the permissions the agent needs. The agent can do anything the key allows, so a key with broader permissions than necessary increases the potential damage if the agent behaves unexpectedly.
    </Tip>
  </Tab>
</Tabs>

Credentials are stored as provided and are not validated until session runtime. An invalid credential surfaces as an authentication or downstream error during the session, which is emitted but does not block the session from continuing.

Constraints:

* **Unique key per vault.** `mcp_server_url` (java: `mcpServerUrl`; php: `mcpServerURL`; csharp: `McpServerUrl`; go: `MCPServerURL`) (MCP credentials) and `secret_name` (java, php: `secretName`; csharp, go: `SecretName`) (environment variable credentials) must be unique among active credentials in a vault. Creating a duplicate returns a 409.
* **Keys are immutable.** To change `mcp_server_url` (java: `mcpServerUrl`; php: `mcpServerURL`; csharp: `McpServerUrl`; go: `MCPServerURL`) or `secret_name` (java, php: `secretName`; csharp, go: `SecretName`), archive the credential and create a new one.
* **Maximum 20 credentials per vault.**

## Reference the vault at session creation

Pass `vault_ids` (java: `vaultIds`; php: `vaultIDs`; csharp: `VaultIds`; go: `VaultIDs`) when creating a session:

<CodeGroup>
  ```bash cURL
  curl --fail-with-body -sS https://api.anthropic.com/v1/sessions \
    -H "x-api-key: $ANTHROPIC_API_KEY" \
    -H "anthropic-version: 2026-10-21" \
    -H "anthropic-beta: managed-agents-2026-04-01" \
    -H "content-type: application/json" \
    -d '{
      "agent": "'"$AGENT_ID"'",
      "environment_id": "'"$ENVIRONMENT_ID"'",
      "vault_ids": ["'"$VAULT_ID"'"],
      "title": "Slack digest for Alice"
    }'
  ```

  ```bash CLI
  ant beta:sessions create \
    --agent "$AGENT_ID" \
    --environment-id "$ENVIRONMENT_ID" \
    --vault-id "$VAULT_ID" \
    --title "Slack digest"
  ```

  ```python Python
  session = client.beta.sessions.create(
      agent=agent.id,
      environment_id=environment.id,
      vault_ids=[vault.id],
      title="Alice's Slack digest",
  )
  ```

  ```typescript TypeScript
  const session = await client.beta.sessions.create({
    agent: agent.id,
    environment_id: environment.id,
    vault_ids: [vault.id],
    title: "Alice's Slack digest"
  });
  ```

  ```csharp C#
  var session = await client.Beta.Sessions.Create(new()
  {
      Agent = agent.ID,
      EnvironmentID = environment.ID,
      VaultIds = [vault.ID],
      Title = "Alice's Slack digest",
  });
  ```

  ```go Go
  session, err := client.Beta.Sessions.New(ctx, anthropic.BetaSessionNewParams{
  	Agent: anthropic.BetaSessionNewParamsAgentUnion{
  		OfString: anthropic.String(agent.ID),
  	},
  	EnvironmentID: environment.ID,
  	VaultIDs:      []string{vault.ID},
  	Title:         anthropic.String("Alice's Slack digest"),
  })
  if err != nil {
  	panic(err)
  }
  ```

  ```java Java
  var session = client.beta().sessions().create(SessionCreateParams.builder()
      .agent(agent.id())
      .environmentId(environment.id())
      .vaultIds(List.of(vault.id()))
      .title("Alice's Slack digest")
      .build());
  ```

  ```php PHP
  $session = $client->beta->sessions->create(
      agent: $agent->id,
      environmentID: $environment->id,
      vaultIDs: [$vault->id],
      title: "Alice's Slack digest",
  );
  ```

  ```ruby Ruby
  session = client.beta.sessions.create(
    agent: agent.id,
    environment_id: environment.id,
    vault_ids: [vault.id],
    title: "Alice's Slack digest"
  )
  ```

  ```rust Rust
  let params = SessionCreateParams::builder()
      .agent(&agent.id)
      .environment_id(&environment.id)
      .add_vault_id(&vault.id)
      .title("Alice's Slack digest")
      .build();
  let session = client.beta().sessions().create(params).await?;
  ```
</CodeGroup>

Runtime behavior:

* When no MCP credential matches by `mcp_server_url` (java: `mcpServerUrl`; php: `mcpServerURL`; csharp: `McpServerUrl`; go: `MCPServerURL`), the connection is attempted unauthenticated and will error if the server requires authentication.
* When multiple vaults contain a matching credential, the first vault with a match wins.
* In [multiagent sessions](https://platform.claude.com/docs/en/managed-agents/multiagent-orchestration), vault credentials apply to every thread. An agent whose own definition declares the matching MCP server authenticates with these credentials. See [Connect agents to MCP servers](https://platform.claude.com/docs/en/managed-agents/multiagent-orchestration#connect-agents-to-mcp-servers).

## Rotate a credential

Secret values, `display_name` (java, php: `displayName`; csharp, go: `DisplayName`), and (on environment variable credentials) `injection_location` (java, php: `injectionLocation`; csharp, go: `InjectionLocation`) can be updated. `injection_location` (java, php: `injectionLocation`; csharp, go: `InjectionLocation`) updates merge field by field, as described in the **Environment variable** tab of [Add a credential](https://platform.claude.com/docs/en/managed-agents/vaults#add-a-credential). For a running session, an `injection_location` (java, php: `injectionLocation`; csharp, go: `InjectionLocation`) update takes effect the same way as a secret rotation: the session’s credentials are re-resolved without a restart, as described in [Credential lifecycle](https://platform.claude.com/docs/en/managed-agents/vaults#credential-lifecycle), and the updated locations apply to the session’s subsequent outbound requests. Structural fields (`mcp_server_url` (java: `mcpServerUrl`; php: `mcpServerURL`; csharp: `McpServerUrl`; go: `MCPServerURL`), `secret_name` (java, php: `secretName`; csharp, go: `SecretName`), `token_endpoint` (java, php: `tokenEndpoint`; csharp, go: `TokenEndpoint`), `client_id` (java: `clientId`; php: `clientID`; csharp, go: `ClientID`)) are locked after creation. To change them, archive the credential and create a new one.

<CodeGroup>
  ```bash cURL
  curl --fail-with-body -sS \
    "https://api.anthropic.com/v1/vaults/$VAULT_ID/credentials/$CREDENTIAL_ID" \
    -H "x-api-key: $ANTHROPIC_API_KEY" \
    -H "anthropic-version: 2026-10-21" \
    -H "anthropic-beta: managed-agents-2026-04-01" \
    -H "content-type: application/json" \
    -d @- <<'EOF'
  {
    "auth": {
      "type": "mcp_oauth",
      "access_token": "xoxp-new-...",
      "expires_at": "2099-12-31T23:59:59Z",
      "refresh": {"refresh_token": "xoxe-1-new-..."}
    }
  }
  EOF
  ```

  ```bash CLI
  ant beta:vaults:credentials update \
    --vault-id "$VAULT_ID" \
    --credential-id "$CREDENTIAL_ID" <<'YAML'
  auth:
    type: mcp_oauth
    access_token: xoxp-new-...
    expires_at: "2099-12-31T23:59:59Z"
    refresh:
      refresh_token: xoxe-1-new-...
  YAML
  ```

  ```python Python
  client.beta.vaults.credentials.update(
      credential.id,
      vault_id=vault.id,
      auth={
          "type": "mcp_oauth",
          "access_token": "xoxp-new-...",
          "expires_at": "2099-12-31T23:59:59Z",
          "refresh": {"refresh_token": "xoxe-1-new-..."},
      },
  )
  ```

  ```typescript TypeScript
  await client.beta.vaults.credentials.update(credential.id, {
    vault_id: vault.id,
    auth: {
      type: "mcp_oauth",
      access_token: "xoxp-new-...",
      expires_at: "2099-12-31T23:59:59Z",
      refresh: {
        refresh_token: "xoxe-1-new-..."
      }
    }
  });
  ```

  ```csharp C#
  await client.Beta.Vaults.Credentials.Update(credential.ID, new()
  {
      VaultID = vault.ID,
      Auth = new BetaManagedAgentsMcpOAuthUpdateParams
      {
          AccessToken = "xoxp-new-...",
          ExpiresAt = DateTimeOffset.Parse("2099-12-31T23:59:59Z"),
          Refresh = new() { RefreshToken = "xoxe-1-new-..." },
      },
  });
  ```

  ```go Go
  _, err = client.Beta.Vaults.Credentials.Update(ctx, credential.ID, anthropic.BetaVaultCredentialUpdateParams{
  	VaultID: vault.ID,
  	Auth: anthropic.BetaVaultCredentialUpdateParamsAuthUnion{
  		OfMCPOAuth: &anthropic.BetaManagedAgentsMCPOAuthUpdateParams{
  			AccessToken: anthropic.String("xoxp-new-..."),
  			ExpiresAt:   anthropic.Time(time.Date(2099, time.December, 31, 23, 59, 59, 0, time.UTC)),
  			Refresh: anthropic.BetaManagedAgentsMCPOAuthRefreshUpdateParams{
  				RefreshToken: anthropic.String("xoxe-1-new-..."),
  			},
  		},
  	},
  })
  if err != nil {
  	panic(err)
  }
  ```

  ```java Java
  client.beta().vaults().credentials().update(credential.id(),
      CredentialUpdateParams.builder()
          .vaultId(vault.id())
          .auth(BetaManagedAgentsMcpOAuthUpdateParams.builder()
              .accessToken("xoxp-new-...")
              .expiresAt(OffsetDateTime.parse("2099-12-31T23:59:59Z"))
              .refresh(BetaManagedAgentsMcpOAuthRefreshUpdateParams.builder()
                  .refreshToken("xoxe-1-new-...")
                  .build())
              .build())
          .build());
  ```

  ```php PHP
  $client->beta->vaults->credentials->update(
      $credential->id,
      vaultID: $vault->id,
      auth: ManagedAgentsMCPOAuthUpdateParams::with(
          accessToken: 'xoxp-new-...',
          expiresAt: new \DateTimeImmutable('2099-12-31T23:59:59Z'),
          refresh: ManagedAgentsMCPOAuthRefreshUpdateParams::with(refreshToken: 'xoxe-1-new-...'),
      ),
  );
  ```

  ```ruby Ruby
  client.beta.vaults.credentials.update(
    credential.id,
    vault_id: vault.id,
    auth: {
      type: "mcp_oauth",
      access_token: "xoxp-new-...",
      expires_at: "2099-12-31T23:59:59Z",
      refresh: {refresh_token: "xoxe-1-new-..."}
    }
  )
  ```

  ```rust Rust
  let refresh =
      BetaManagedAgentsMcpOAuthRefreshUpdateParams::new().refresh_token("xoxe-1-new-...");
  let auth = BetaManagedAgentsMcpOAuthUpdateParams::new()
      .access_token("xoxp-new-...")
      .expires_at("2099-12-31T23:59:59Z".parse::<Timestamp>()?)
      .refresh(refresh);
  let params = CredentialUpdateParams::builder()
      .vault_id(&vault.id)
      .credential_id(&credential.id)
      .auth(auth)
      .build();
  client.beta().vaults().credentials().update(params).await?;
  ```
</CodeGroup>

## Credential lifecycle

Credentials are re-resolved periodically, both during a session and during the vault lifecycle. This ensures that credential rotation, archival, or deletion takes effect in running sessions without a restart.

To be notified if a credential is archived, deleted, or fails to refresh, you can subscribe to the vault and credential [webhooks](https://platform.claude.com/docs/en/managed-agents/webhooks) associated with those lifecycle changes.

| Event | Trigger |
| ----- | ----- |
| `vault.archived` | Vault archived. A `vault_credential.archived` event is also emitted for each underlying credential. |
| `vault.deleted` | Vault deleted. A `vault_credential.deleted` event is also emitted for each underlying credential. |
| `vault_credential.archived` | Credential archived, either directly or as a result of vault archival. |
| `vault_credential.deleted` | Credential deleted, either directly or as a result of vault deletion. |
| `vault_credential.refresh_failed` | An `mcp_oauth` credential cannot be refreshed (invalid refresh token, or irrecoverable error from the OAuth server). |

<Note>
  This is a non-exhaustive list of webhooks; see [Subscribe to webhooks](https://platform.claude.com/docs/en/managed-agents/webhooks) for the complete list.
</Note>

For `mcp_oauth` credentials, re-resolution also refreshes the access token if it has expired. If the refresh fails, a `vault_credential.refresh_failed` event is emitted.

### Diagnose an OAuth refresh failure

To diagnose why a refresh failed, call `POST /v1/vaults/{vault_id}/credentials/{credential_id}/mcp_oauth_validate` (or `client.beta.vaults.credentials.mcp_oauth_validate(...)` (typescript: `client.beta.vaults.credentials.mcpOAuthValidate(...)`; csharp: `client.Beta.Vaults.Credentials.McpOAuthValidate(...)`; go: `client.Beta.Vaults.Credentials.MCPOAuthValidate(...)`; java: `client.beta().vaults().credentials().mcpOAuthValidate(...)`; php: `$client->beta->vaults->credentials->mcpOAuthValidate(...)`; rust: `client.beta().vaults().credentials().mcp_oauth_validate(...)`) in the SDK). This lets you decide how to handle the failure; the right action depends on the error type.

The top-level `status` (csharp, go: `Status`) tells you what to do next:

* `valid`: the token works; no action needed.
* `invalid`: the grant is gone or the OAuth server rejected the refresh with a 4xx. Prompt the end user to re-authorize.
* `unknown`: a transient error (5xx, 429, or network failure). Wait and retry.

<CodeGroup>
  ```bash cURL
  curl --fail-with-body -sS -X POST \
    "https://api.anthropic.com/v1/vaults/$VAULT_ID/credentials/$CREDENTIAL_ID/mcp_oauth_validate?beta=true" \
    -H "x-api-key: $ANTHROPIC_API_KEY" \
    -H "anthropic-version: 2026-10-21" \
    -H "anthropic-beta: managed-agents-2026-04-01"
  ```

  ```bash CLI
  ant beta:vaults:credentials mcp-oauth-validate \
    --vault-id "$VAULT_ID" \
    --credential-id "$CREDENTIAL_ID"
  ```

  ```python Python
  validation = client.beta.vaults.credentials.mcp_oauth_validate(
      credential.id,
      vault_id=vault.id,
  )
  print(validation.status)  # "valid", "invalid", or "unknown"
  ```

  ```typescript TypeScript
  const validation = await client.beta.vaults.credentials.mcpOAuthValidate(credential.id, {
    vault_id: vault.id
  });
  console.log(validation.status); // "valid", "invalid", or "unknown"
  ```

  ```csharp C#
  var validation = await client.Beta.Vaults.Credentials.McpOAuthValidate(credential.ID, new()
  {
      VaultID = vault.ID,
  });
  Console.WriteLine(validation.Status.Raw()); // "valid", "invalid", or "unknown"
  ```

  ```go Go
  validation, err := client.Beta.Vaults.Credentials.MCPOAuthValidate(ctx, credential.ID, anthropic.BetaVaultCredentialMCPOAuthValidateParams{
  	VaultID: vault.ID,
  })
  if err != nil {
  	panic(err)
  }
  fmt.Println(validation.Status) // "valid", "invalid", or "unknown"
  ```

  ```java Java
  var validation = client.beta().vaults().credentials().mcpOAuthValidate(credential.id(),
      CredentialMcpOAuthValidateParams.builder()
          .vaultId(vault.id())
          .build());
  IO.println(validation.status()); // valid, invalid, or unknown
  ```

  ```php PHP
  $validation = $client->beta->vaults->credentials->mcpOAuthValidate(
      $credential->id,
      vaultID: $vault->id,
  );
  echo $validation->status . "\n"; // "valid", "invalid", or "unknown"
  ```

  ```ruby Ruby
  validation = client.beta.vaults.credentials.mcp_oauth_validate(
    credential.id,
    vault_id: vault.id
  )
  puts validation.status # :valid, :invalid, or :unknown
  ```

  ```rust Rust
  let credentials = client.beta().vaults().credentials();
  let params = CredentialMcpOAuthValidateParams::builder()
      .vault_id(&vault.id)
      .credential_id(&credential.id)
      .build();
  let validation = credentials.mcp_oauth_validate(params).await?;
  println!("{}", validation.status); // "valid", "invalid", or "unknown"
  ```
</CodeGroup>

The response is a `vault_credential_validation` object. `mcp_probe` includes the failed MCP handshake step; `refresh` includes the outcome of the attempted refresh.

```json
{
  "type": "vault_credential_validation",
  "credential_id": "vcrd_01ABC...",
  "vault_id": "vlt_01XYZ...",
  "validated_at": "2026-04-29T17:12:00Z",
  "has_refresh_token": false,
  "status": "invalid",
  "mcp_probe": {
    "method": "initialize",
    "http_response": {
      "status_code": 401,
      "content_type": "application/json",
      "body": "{\"error\":\"invalid_token\"}",
      "body_truncated": false
    }
  },
  "refresh": {
    "status": "no_refresh_token",
    "http_response": null
  }
}
```

## Other operations

* **List vaults or credentials:** Paginated, newest first. Archived records are excluded by default (pass `include_archived=true` to include them).
* **Archive a vault:** `POST /v1/vaults/{id}/archive`. Cascades to all credentials. Secrets are purged; records are retained for auditing. Future sessions referencing this vault fail; running sessions continue.
* **Archive a credential:** `POST /v1/vaults/{id}/credentials/{cred_id}/archive`. Purges the secret payload; the credential key (`mcp_server_url` or `secret_name`) remains visible and is freed for a replacement credential.
* **Delete a vault or credential:** Hard delete. The record is not retained. Use archive if you need an audit trail.

## Availability

Vaults are in beta on every model.

### API support

#### Claude API, [Claude Platform on AWS](https://platform.claude.com/docs/en/build-with-claude/claude-platform-on-aws), [Claude Models on Google Cloud (Anthropic managed)](https://platform.claude.com/docs/en/build-with-claude/claude-models-on-google-cloud/anthropic-managed)

| API | Status | Models |
| ----- | ----- | ----- |
| [Managed Agents](https://platform.claude.com/docs/en/managed-agents/overview) | Beta | [All models](https://platform.claude.com/docs/en/models/overview) |

### Required beta headers

[Beta headers overview](https://platform.claude.com/docs/en/api/beta-headers)

Beta headers allow you to access experimental features and new model capabilities before they become part of the standard API.

* `managed-agents-2026-04-01`

### Data handling

[Data handling overview](https://platform.claude.com/docs/en/manage-claude/api-and-data-retention#feature-eligibility)

| Item | Zero data retention | HIPAA |
| ----- | ----- | ----- |
| Status | Not eligible | Not eligible |
| Details | Not eligible for ZDR, except for self-hosted Managed Agents under Legacy ZDR. Sessions are stateful resources; transcripts persist until you delete them. [Learn more](https://platform.claude.com/docs/en/managed-agents/self-hosted-data-and-access#how-long-data-is-kept) | Not eligible for HIPAA. Applies to all Managed Agents sub-features. |

Applicable endpoints:

* `/v1/agents`
* `/v1/sessions`
* `/v1/environments`