---
title: Define outcomes
url: https://platform.claude.com/docs/en/managed-agents/define-outcomes
description: Tell the agent what 'done' looks like, and let it iterate until it gets there.
featureMetadata:
  topic:
    title: Managed Agents
    url: https://platform.claude.com/docs/en/managed-agents/overview
  status: beta
  betaHeader: managed-agents-2026-04-01
  zdr:
    eligibility: not-eligible
    note: Not eligible for ZDR, except for self-hosted Managed Agents under Legacy ZDR. Sessions are stateful resources; transcripts persist until you delete them.
  supportedModels:
    - claude-fable-5-2
    - claude-mythos-5-2
    - claude-fable-5-1
    - claude-mythos-5-1
    - claude-fable-5
    - claude-mythos-5
    - claude-mythos-preview
    - claude-opus-5-6
    - claude-opus-5-5
    - claude-opus-5
    - claude-sonnet-5-6
    - claude-sonnet-5-5
    - claude-sonnet-5
    - claude-haiku-5-5
    - claude-haiku-4-5-20251001
    - claude-opus-4-8
    - claude-opus-4-7
    - claude-opus-4-6
    - claude-sonnet-4-6
    - claude-opus-4-5-20251101
  supportedPlatforms:
    Claude API: beta
    Claude Platform on AWS: beta
    Claude Models on Google Cloud (Anthropic managed): beta
---

An outcome tells the session what the end result should look like and how to measure its quality. The agent works toward that target, self-evaluating and iterating until the outcome is met.

When you define an outcome, the harness automatically provisions a *grader* to evaluate the artifact against a rubric. The grader uses a separate context window to avoid being influenced by the main agent’s implementation choices.

The grader returns an explanation summarizing which criteria passed or failed, or confirming that the artifact satisfies the rubric. That feedback is handed back to the agent for the next iteration.

## Create a rubric

A rubric is a markdown document describing per-criterion scoring. The rubric is required.

<Accordion title="Tips for writing effective rubrics">
  Structure the rubric as explicit, gradeable criteria, such as “The CSV contains a price column with numeric values” rather than “The data looks good.” The grader scores each criterion independently, so vague criteria produce noisy evaluations.

  If you don’t have a rubric, try giving Claude an example of a known-good artifact and asking it to analyze what makes that content good, then turn that analysis into a rubric. This middle-ground approach often produces better results than writing criteria with no example to start from.
</Accordion>

Example rubric:

```markdown
# DCF Model Rubric

## Revenue Projections
- Uses historical revenue data from the last 5 fiscal years
- Projects revenue for at least 5 years forward
- Growth rate assumptions are explicitly stated and reasonable

## Cost Structure
- COGS and operating expenses are modeled separately
- Margins are consistent with historical trends or deviations are justified

## Discount Rate
- WACC is calculated with stated assumptions for cost of equity and cost of debt
- Beta, risk-free rate, and equity risk premium are sourced or justified

## Terminal Value
- Uses either perpetuity growth or exit multiple method (stated which)
- Terminal growth rate does not exceed long-term GDP growth

## Output Quality
- All figures are in a single .xlsx file with clearly labeled sheets
- Key assumptions are on a separate "Assumptions" sheet
- Sensitivity analysis on WACC and terminal growth rate is included
```

Pass the rubric as inline text on `user.define_outcome` (see [Create a session with an outcome](https://platform.claude.com/docs/en/managed-agents/define-outcomes#create-a-session-with-an-outcome)), or upload it through the Files API for reuse across sessions.

<CodeGroup>
  ```bash cURL
  curl -fsSL https://api.anthropic.com/v1/files \
    -H "x-api-key: $ANTHROPIC_API_KEY" \
    -H "anthropic-version: 2026-10-21" \
    -F file=@/tmp/rubric.md
  ```

  ```bash CLI
  ant files upload --file /tmp/rubric.md
  ```

  ```python Python
  import time
  from pathlib import Path

  from anthropic import Anthropic

  client = Anthropic()

  RUBRIC = """# DCF Model Rubric

  ## Revenue Projections
  - Uses historical revenue data from the last 5 fiscal years
  - Projects revenue for at least 5 years forward

  ## Output Quality
  - All figures are in a single .xlsx file with clearly labeled sheets
  """
  Path("/tmp/rubric.md").write_text(RUBRIC)

  rubric = client.files.upload(file=Path("/tmp/rubric.md"))
  print(f"Uploaded rubric: {rubric.id}")
  ```

  ```typescript TypeScript
  import { writeFile, readFile } from "node:fs/promises";

  import Anthropic from "@anthropic-ai/sdk";
  import { toFile } from "@anthropic-ai/sdk";

  const client = new Anthropic();

  const RUBRIC = `# DCF Model Rubric

  ## Revenue Projections
  - Uses historical revenue data from the last 5 fiscal years
  - Projects revenue for at least 5 years forward

  ## Output Quality
  - All figures are in a single .xlsx file with clearly labeled sheets
  `;
  await writeFile("/tmp/rubric.md", RUBRIC);

  const rubric = await client.files.upload({
    file: await toFile(readFile("/tmp/rubric.md"), "/tmp/rubric.md")
  });
  console.log(`Uploaded rubric: ${rubric.id}`);
  ```

  ```csharp C#
  using Anthropic;
  using Anthropic.Models.Beta.Agents;
  using Anthropic.Models.Beta.Environments;
  using Anthropic.Models.Beta.Sessions;
  using Anthropic.Models.Beta.Sessions.Events;
  using Anthropic.Models.Files;

  var client = new AnthropicClient();

  const string Rubric = """
      # DCF Model Rubric

      ## Revenue Projections
      - Uses historical revenue data from the last 5 fiscal years
      - Projects revenue for at least 5 years forward

      ## Output Quality
      - All figures are in a single .xlsx file with clearly labeled sheets
      """;
  await File.WriteAllTextAsync("/tmp/rubric.md", Rubric);

  var rubric = await client.Files.Upload(new()
  {
      File = File.OpenRead("/tmp/rubric.md"),
  });
  Console.WriteLine($"Uploaded rubric: {rubric.ID}");
  ```

  ```go Go
  package main

  import (
  	"context"
  	"fmt"
  	"io"
  	"os"
  	"time"

  	"github.com/anthropics/anthropic-sdk-go/v2"
  )

  const rubric = `# DCF Model Rubric

  ## Revenue Projections
  - Uses historical revenue data from the last 5 fiscal years
  - Projects revenue for at least 5 years forward

  ## Output Quality
  - All figures are in a single .xlsx file with clearly labeled sheets
  `

  func main() {
  	ctx := context.Background()
  	client := anthropic.NewClient()

  	if err := os.WriteFile("/tmp/rubric.md", []byte(rubric), 0o644); err != nil {
  		panic(err)
  	}

  	f, err := os.Open("/tmp/rubric.md")
  	if err != nil {
  		panic(err)
  	}

  	uploaded, err := client.Files.Upload(ctx, anthropic.FileUploadParams{
  		File: anthropic.File(f, "rubric.md", "text/markdown"),
  	})
  	if err != nil {
  		panic(err)
  	}
  	fmt.Printf("Uploaded rubric: %s\n", uploaded.ID)
  ```

  ```java Java
  import com.anthropic.client.okhttp.AnthropicOkHttpClient;
  import com.anthropic.core.http.HttpResponse;
  import com.anthropic.models.beta.AnthropicBeta;
  import com.anthropic.models.beta.agents.AgentCreateParams;
  import com.anthropic.models.beta.agents.BetaManagedAgentsAgentToolset20260401Params;
  import com.anthropic.models.beta.agents.BetaManagedAgentsModel;
  import com.anthropic.models.beta.environments.BetaCloudConfigParams;
  import com.anthropic.models.beta.environments.BetaLimitedNetworkParams;
  import com.anthropic.models.beta.environments.EnvironmentCreateParams;
  import com.anthropic.models.beta.files.FileListParams;
  import com.anthropic.models.beta.sessions.SessionCreateParams;
  import com.anthropic.models.beta.sessions.events.BetaManagedAgentsTextRubricParams;
  import com.anthropic.models.beta.sessions.events.BetaManagedAgentsUserDefineOutcomeEventParams;
  import com.anthropic.models.beta.sessions.events.BetaManagedAgentsUserInterruptEventParams;
  import com.anthropic.models.beta.sessions.events.EventSendParams;
  import com.anthropic.models.files.FileUploadParams;

  import java.io.InputStream;
  import java.nio.file.Files;
  import java.nio.file.Path;
  import java.nio.file.StandardCopyOption;

  void main() throws Exception {
      var client = AnthropicOkHttpClient.fromEnv();

      var RUBRIC = """
          # DCF Model Rubric

          ## Revenue Projections
          - Uses historical revenue data from the last 5 fiscal years
          - Projects revenue for at least 5 years forward

          ## Output Quality
          - All figures are in a single .xlsx file with clearly labeled sheets
          """;
      Files.writeString(Path.of("/tmp/rubric.md"), RUBRIC);

      var rubric = client.files().upload(
          FileUploadParams.builder()
              .file(Path.of("/tmp/rubric.md"))
              .build());
      IO.println("Uploaded rubric: " + rubric.id());
  ```

  ```php PHP
  use Anthropic\Client;
  use Anthropic\Core\FileParam;

  $client = new Client();

  $rubricText = <<<'MD'
  # DCF Model Rubric

  ## Revenue Projections
  - Uses historical revenue data from the last 5 fiscal years
  - Projects revenue for at least 5 years forward

  ## Output Quality
  - All figures are in a single .xlsx file with clearly labeled sheets
  MD;
  file_put_contents('/tmp/rubric.md', $rubricText);

  $rubric = $client->files->upload(
      file: FileParam::fromResource(fopen('/tmp/rubric.md', 'r'), contentType: 'text/markdown'),
  );
  echo "Uploaded rubric: {$rubric->id}\n";
  ```

  ```ruby Ruby
  require "anthropic"
  require "pathname"

  client = Anthropic::Client.new

  RUBRIC = <<~MD
    # DCF Model Rubric

    ## Revenue Projections
    - Uses historical revenue data from the last 5 fiscal years
    - Projects revenue for at least 5 years forward

    ## Output Quality
    - All figures are in a single .xlsx file with clearly labeled sheets
  MD
  File.write("/tmp/rubric.md", RUBRIC)

  rubric = client.files.upload(file: Pathname.new("/tmp/rubric.md"))
  puts "Uploaded rubric: #{rubric.id}"
  ```

  ```rust Rust
  use anthropic::Upload;
  use indoc::indoc;

  let client = anthropic::Client::from_env()?;

  let rubric_text = indoc! {"
      # DCF Model Rubric

      ## Revenue Projections
      - Uses historical revenue data from the last 5 fiscal years
      - Projects revenue for at least 5 years forward

      ## Output Quality
      - All figures are in a single .xlsx file with clearly labeled sheets
  "};
  std::fs::write("/tmp/rubric.md", rubric_text)?;

  let upload = Upload::from_path("/tmp/rubric.md").await?;
  let rubric = client.files().upload(upload).await?;
  println!("Uploaded rubric: {}", rubric.id);
  ```
</CodeGroup>

## Create a session with an outcome

The following examples create a [session](https://platform.claude.com/docs/en/managed-agents/sessions) for an existing [agent](https://platform.claude.com/docs/en/managed-agents/agent-setup) and [environment](https://platform.claude.com/docs/en/managed-agents/environments) (both created separately), then send a `user.define_outcome` event. The agent starts work immediately. No additional user message event is required.

<CodeGroup>
  ```bash cURL
  # Create a session
  curl -fsSL https://api.anthropic.com/v1/sessions \
    -H "x-api-key: $ANTHROPIC_API_KEY" \
    -H "anthropic-version: 2026-10-21" \
    -H "anthropic-beta: managed-agents-2026-04-01" \
    --json '{
      "agent": "'"$AGENT_ID"'",
      "environment_id": "'"$ENVIRONMENT_ID"'",
      "title": "Financial analysis on Costco"
    }'

  # Define the outcome: SESSION_ID is the ID from the create response
  # The agent starts working when it receives the event
  # For an uploaded rubric, set type to file in the rubric object, and replace its content
  # field with a file_id field that holds the ID from the upload response.
  # max_iterations is optional. The default is 3 and the maximum is 20.
  curl -fsSL "https://api.anthropic.com/v1/sessions/$SESSION_ID/events" \
    -H "x-api-key: $ANTHROPIC_API_KEY" \
    -H "anthropic-version: 2026-10-21" \
    -H "anthropic-beta: managed-agents-2026-04-01" \
    --json '{
      "events": [
        {
          "type": "user.define_outcome",
          "description": "Build a DCF model for Costco in .xlsx",
          "rubric": {"type": "text", "content": "# DCF Model Rubric\n..."},
          "max_iterations": 5
        }
      ]
    }'
  ```

  ```bash CLI
  # Create a session
  ant beta:sessions create \
    --agent "$AGENT_ID" \
    --environment-id "$ENVIRONMENT_ID" \
    --title "Financial analysis on Costco"

  # Define the outcome: SESSION_ID is the ID from the create response
  # The agent starts working when it receives the event
  ant beta:sessions:events send --session-id "$SESSION_ID" <<YAML
  events:
    - type: user.define_outcome
      description: Build a DCF model for Costco in .xlsx
      rubric: {type: file, file_id: $RUBRIC_ID}
      # or: rubric: {type: text, content: "..."}
      max_iterations: 5  # optional; default 3, max 20
  YAML
  ```

  ```python Python
  # Create a session
  session = client.beta.sessions.create(
      agent=agent.id,
      environment_id=environment.id,
      title="Financial analysis on Costco",
  )

  # Define the outcome. The agent starts working on receipt.
  client.beta.sessions.events.send(
      session_id=session.id,
      events=[
          {
              "type": "user.define_outcome",
              "description": "Build a DCF model for Costco in .xlsx",
              "rubric": {"type": "text", "content": RUBRIC},
              # or: "rubric": {"type": "file", "file_id": rubric.id},
              "max_iterations": 5,  # optional; default 3, max 20
          }
      ],
  )
  ```

  ```typescript TypeScript
  // Create a session
  const session = await client.beta.sessions.create({
    agent: agent.id,
    environment_id: environment.id,
    title: "Financial analysis on Costco"
  });

  // Define the outcome. The agent starts working on receipt.
  await client.beta.sessions.events.send(session.id, {
    events: [
      {
        type: "user.define_outcome",
        description: "Build a DCF model for Costco in .xlsx",
        rubric: { type: "text", content: RUBRIC },
        // or: rubric: { type: "file", file_id: rubric.id },
        max_iterations: 5 // optional; default 3, max 20
      }
    ]
  });
  ```

  ```csharp C#
  // Create a session
  var session = await client.Beta.Sessions.Create(new()
  {
      Agent = agent.ID,
      EnvironmentID = environment.ID,
      Title = "Financial analysis on Costco",
  });

  // Define the outcome. The agent starts working on receipt.
  await client.Beta.Sessions.Events.Send(session.ID, new()
  {
      Events =
      [
          new BetaManagedAgentsUserDefineOutcomeEventParams
          {
              Description = "Build a DCF model for Costco in .xlsx",
              Rubric = new BetaManagedAgentsTextRubricParams { Content = Rubric },
              // or: Rubric = new BetaManagedAgentsFileRubricParams { FileID = rubric.ID },
              MaxIterations = 5, // optional; default 3, max 20
          },
      ],
  });
  ```

  ```go Go
  // Create a session
  session, err := client.Beta.Sessions.New(ctx, anthropic.BetaSessionNewParams{
  	Agent: anthropic.BetaSessionNewParamsAgentUnion{
  		OfString: anthropic.String(agent.ID),
  	},
  	EnvironmentID: environment.ID,
  	Title:         anthropic.String("Financial analysis on Costco"),
  })
  if err != nil {
  	panic(err)
  }

  // Define the outcome. The agent starts working on receipt.
  _, err = client.Beta.Sessions.Events.Send(ctx, session.ID, anthropic.BetaSessionEventSendParams{
  	Events: []anthropic.BetaManagedAgentsEventParamsUnion{{
  		OfUserDefineOutcome: &anthropic.BetaManagedAgentsUserDefineOutcomeEventParams{
  			Description: "Build a DCF model for Costco in .xlsx",
  			Rubric: anthropic.BetaManagedAgentsUserDefineOutcomeEventParamsRubricUnion{
  				OfText: &anthropic.BetaManagedAgentsTextRubricParams{
  					Content: rubric,
  				},
  			},
  			// or: OfFile: &anthropic.BetaManagedAgentsFileRubricParams{FileID: uploaded.ID},
  			MaxIterations: anthropic.Int(5), // optional; default 3, max 20
  		},
  	}},
  })
  if err != nil {
  	panic(err)
  }
  ```

  ```java Java
  // Create a session
  var session = client.beta().sessions().create(
      SessionCreateParams.builder()
          .agent(agent.id())
          .environmentId(environment.id())
          .title("Financial analysis on Costco")
          .build());

  // Define the outcome. The agent starts working on receipt.
  client.beta().sessions().events().send(
      session.id(),
      EventSendParams.builder()
          .addEvent(BetaManagedAgentsUserDefineOutcomeEventParams.builder()
              .description("Build a DCF model for Costco in .xlsx")
              .rubric(BetaManagedAgentsTextRubricParams.builder()
                  .content(RUBRIC)
                  .build())
              // or: .rubric(BetaManagedAgentsFileRubricParams.builder().fileId(rubric.id()).build())
              .maxIterations(5) // optional; default 3, max 20
              .build())
          .build());
  ```

  ```php PHP
  // Create a session
  $session = $client->beta->sessions->create(
      agent: $agent->id,
      environmentID: $environment->id,
      title: 'Financial analysis on Costco',
  );

  // Define the outcome. The agent starts working on receipt.
  $client->beta->sessions->events->send(
      $session->id,
      events: [
          [
              'type' => 'user.define_outcome',
              'description' => 'Build a DCF model for Costco in .xlsx',
              'rubric' => ['type' => 'text', 'content' => $rubricText],
              // or: 'rubric' => ['type' => 'file', 'file_id' => $rubric->id],
              'max_iterations' => 5, // optional; default 3, max 20
          ],
      ],
  );
  ```

  ```ruby Ruby
  # Create a session
  session = client.beta.sessions.create(
    agent: agent.id,
    environment_id: environment.id,
    title: "Financial analysis on Costco"
  )

  # Define the outcome. The agent starts working on receipt.
  client.beta.sessions.events.send_(
    session.id,
    events: [
      {
        type: "user.define_outcome",
        description: "Build a DCF model for Costco in .xlsx",
        rubric: {type: "text", content: RUBRIC},
        # or: rubric: {type: "file", file_id: rubric.id},
        max_iterations: 5 # optional; default 3, max 20
      }
    ]
  )
  ```

  ```rust Rust
  // Create a session
  let params = SessionCreateParams::builder()
      .agent(&agent.id)
      .environment_id(&environment.id)
      .title("Financial analysis on Costco")
      .build();
  let session = client.beta().sessions().create(params).await?;

  // Define the outcome. The agent starts working on receipt.
  let outcome = BetaManagedAgentsUserDefineOutcomeEventParams::builder()
      .description("Build a DCF model for Costco in .xlsx")
      .rubric(BetaManagedAgentsRubricParams::text(rubric_text))
      // or: .rubric(BetaManagedAgentsRubricParams::file(&rubric.id))
      .max_iterations(5) // optional; default 3, max 20
      .build();
  let params = EventSendParams::builder()
      .session_id(&session.id)
      .add_event(outcome)
      .build();
  client.beta().sessions().events().send(params).await?;
  ```
</CodeGroup>

<Note>
  You can also define the outcome in the create request itself: pass a single `user.define_outcome` event in [`initial_events` (java, php: `initialEvents`; csharp, go: `InitialEvents`)](https://platform.claude.com/docs/en/managed-agents/sessions#seed-the-session-with-initial-events) to create the session and start work toward the outcome in one call.
</Note>

## Outcome events

Progress on an outcome-oriented session is surfaced on the events [stream](https://platform.claude.com/docs/en/managed-agents/events-and-streaming).

* `agent.*` events (such as messages and tool use) show progress toward the outcome.
* `span.outcome_evaluation_*` events are only emitted for outcome-oriented sessions and show the number of iteration loops and the grader’s feedback process.
* You can also send `user.message` [events](https://platform.claude.com/docs/en/managed-agents/reference#event-types) to an outcome-oriented session to direct the agent’s work as it progresses, but it isn’t required: the agent works toward the outcome on its own, iterating until it succeeds or runs out of iterations.
* A `user.interrupt` event pauses work on the current outcome and marks the `result` (csharp, go: `Result`) of the `span.outcome_evaluation_end` event as `interrupted`, allowing you to start a new outcome.
* After the final outcome evaluation, the session can be continued as a conversational session, or a new outcome can be started. The session retains history of the prior outcome.

### Define outcome user event

<Note>
  Only one outcome is supported at a time, but you can chain outcomes in sequence. To do this, send a new `user.define_outcome` event after the terminal `span.outcome_evaluation_end` event of the previous outcome.
</Note>

This is the event you send to initiate an outcome. It is echoed back on receipt, including a `processed_at` (java, php: `processedAt`; csharp, go: `ProcessedAt`) timestamp and `outcome_id` (java: `outcomeId`; php: `outcomeID`; csharp, go: `OutcomeID`).

```json
{
  "type": "user.define_outcome",
  "description": "Build a DCF model for Costco in .xlsx",
  "rubric": { "type": "file", "file_id": "file_01..." },
  "max_iterations": 5
}
```

### Outcome evaluation start

Emitted once the grader starts an evaluation over one iteration loop. The `iteration` field is a 0-indexed revision counter: `0` is the first evaluation, `1` is the re-evaluation after the first revision, and so on.

```json
{
  "type": "span.outcome_evaluation_start",
  "id": "sevt_01def...",
  "outcome_id": "outc_01a...",
  "iteration": 0,
  "processed_at": "2026-03-25T14:01:45Z"
}
```

### Outcome evaluation ongoing

Heartbeat emitted while the grader runs. The grader’s internal reasoning is opaque: the event shows only that the grader is working.

```json
{
  "type": "span.outcome_evaluation_ongoing",
  "id": "sevt_01ghi...",
  "outcome_id": "outc_01a...",
  "iteration": 0,
  "processed_at": "2026-03-25T14:02:10Z"
}
```

### Outcome evaluation end

Emitted when an outcome evaluation cycle ends: after the grader finishes evaluating one iteration, or when the session is interrupted while an outcome is active. The `result` field indicates what occurs next.

| Result | Next |
| ----- | ----- |
| `satisfied` | Session transitions to `idle`. |
| `needs_revision` | Agent starts a new iteration cycle. |
| `max_iterations_reached` | One final acknowledgment turn follows before the session transitions to `idle`. No further evaluation runs. |
| `failed` | Session transitions to `idle`. Returned when the rubric does not apply to the deliverables, for example if the description and rubric contradict each other. |
| `interrupted` | Emitted when the session is interrupted while an outcome is active, even if evaluation hadn’t started yet. If no `outcome_evaluation_start` fired before the interrupt, `outcome_evaluation_start_id` is an empty string. |

```json
{
  "type": "span.outcome_evaluation_end",
  "id": "sevt_01jkl...",
  "outcome_evaluation_start_id": "sevt_01def...",
  "outcome_id": "outc_01a...",
  "result": "satisfied",
  "explanation": "All 12 criteria met: revenue projections use 5 years of historical data, WACC assumptions are stated, sensitivity table is included...",
  "iteration": 0,
  "usage": {
    "input_tokens": 2400,
    "output_tokens": 350,
    "cache_creation_input_tokens": 0,
    "cache_read_input_tokens": 1800
  },
  "processed_at": "2026-03-25T14:03:00Z"
}
```

## Check outcome status

You can either listen on the [event stream](https://platform.claude.com/docs/en/managed-agents/events-and-streaming) for `span.outcome_evaluation_end`, or poll `GET /v1/sessions/{session_id}` and read `outcome_evaluations[].result`. Until an evaluation completes, `result` reports `pending`, `running`, or `evaluating`:

<CodeGroup>
  ```bash cURL
  curl -fsSL "https://api.anthropic.com/v1/sessions/$SESSION_ID" \
    -H "x-api-key: $ANTHROPIC_API_KEY" \
    -H "anthropic-version: 2026-10-21" \
    -H "anthropic-beta: managed-agents-2026-04-01"
  ```

  ```bash CLI
  ant beta:sessions retrieve --session-id "$SESSION_ID"
  ```

  ```python Python
  session = client.beta.sessions.retrieve(session.id)

  for outcome in session.outcome_evaluations:
      print(f"{outcome.outcome_id}: {outcome.result}")
      # outc_01a...: satisfied
  ```

  ```typescript TypeScript
  const retrieved = await client.beta.sessions.retrieve(session.id);

  for (const outcome of retrieved.outcome_evaluations) {
    console.log(`${outcome.outcome_id}: ${outcome.result}`);
    // outc_01a...: satisfied
  }
  ```

  ```csharp C#
  session = await client.Beta.Sessions.Retrieve(session.ID);

  foreach (var outcome in session.OutcomeEvaluations)
  {
      Console.WriteLine($"{outcome.OutcomeID}: {outcome.Result}");
      // outc_01a...: satisfied
  }
  ```

  ```go Go
  session, err = client.Beta.Sessions.Get(ctx, session.ID, anthropic.BetaSessionGetParams{})
  if err != nil {
  	panic(err)
  }

  for _, outcome := range session.OutcomeEvaluations {
  	fmt.Printf("%s: %s\n", outcome.OutcomeID, outcome.Result)
  	// outc_01a...: satisfied
  }
  ```

  ```java Java
  var retrieved = client.beta().sessions().retrieve(session.id());

  for (var outcome : retrieved.outcomeEvaluations()) {
      IO.println(outcome.outcomeId() + ": " + outcome.result());
      // outc_01a...: satisfied
  }
  ```

  ```php PHP
  $session = $client->beta->sessions->retrieve($session->id);

  foreach ($session->outcomeEvaluations as $outcome) {
      echo "{$outcome->outcomeID}: {$outcome->result}\n";
      // outc_01a...: satisfied
  }
  ```

  ```ruby Ruby
  session = client.beta.sessions.retrieve(session.id)

  session.outcome_evaluations.each do
    puts "#{it.outcome_id}: #{it.result}"
    # outc_01a...: satisfied
  end
  ```

  ```rust Rust
  let session = client.beta().sessions().retrieve(&session.id).await?;

  for outcome in &session.outcome_evaluations {
      println!("{}: {}", outcome.outcome_id, outcome.result);
      // outc_01a...: satisfied
  }
  ```
</CodeGroup>

## Retrieve deliverables

The agent writes output files to `/mnt/session/outputs/` inside the sandbox. To retrieve them, list files through the [Files API](https://platform.claude.com/docs/en/build-with-claude/files) with the session ID as the `scope_id` (java: `scopeId`; php: `scopeID`; csharp, go: `ScopeID`), then download them by ID. Filtering by `scope_id` (java: `scopeId`; php: `scopeID`; csharp, go: `ScopeID`) requires the `managed-agents-2026-04-01` beta header on the list request, so the SDK and CLI examples make that call through the `beta` namespace and pass the header explicitly. Files appear in the list shortly after the agent finishes writing them, sometimes a few seconds after the session goes idle. If a file you expect is not listed yet, list again after a short delay; once it appears in the list, its upload is complete.

<CodeGroup>
  ```bash cURL
  # List files produced by this session
  # scope_id filtering requires the managed-agents beta
  curl -fsSL "https://api.anthropic.com/v1/files?scope_id=$SESSION_ID" \
    -H "x-api-key: $ANTHROPIC_API_KEY" \
    -H "anthropic-version: 2026-10-21" \
    -H "anthropic-beta: managed-agents-2026-04-01"

  # Download a file by the ID from the list
  curl -fsSL "https://api.anthropic.com/v1/files/$FILE_ID/content" \
    -H "x-api-key: $ANTHROPIC_API_KEY" \
    -H "anthropic-version: 2026-10-21" \
    -o /tmp/output.txt
  ```

  ```bash CLI
  # List files produced by this session
  # scope_id filtering requires the managed-agents beta on the files request
  ant beta:files list --scope-id "$SESSION_ID" --beta managed-agents-2026-04-01

  # Download a file by the ID from the list
  ant files download --file-id "$FILE_ID" --output /tmp/output.txt
  ```

  ```python Python
  # List files produced by this session
  # scope_id filtering requires the managed-agents beta on the files request
  files = client.beta.files.list(scope_id=session.id, betas=["managed-agents-2026-04-01"])
  for file in files:
      print(file.id, file.filename)

  # Download a file
  if files.data:
      content = client.files.download(files.data[0].id)
      content.write_to_file("/tmp/output.txt")
  ```

  ```typescript TypeScript
  // List files produced by this session
  // scope_id filtering requires the managed-agents beta on the files request
  const files = await client.beta.files.list({
    scope_id: session.id,
    betas: ["managed-agents-2026-04-01"]
  });
  for (const file of files.data) {
    console.log(file.id, file.filename);
  }

  // Download a file
  if (files.data.length > 0) {
    const content = await client.files.download(files.data[0].id);
    await writeFile("/tmp/output.txt", new Uint8Array(await content.arrayBuffer()));
  }
  ```

  ```csharp C#
  // List files produced by this session
  // (scope_id filtering requires the managed-agents beta on the files request)
  var files = await client.Beta.Files.List(new()
  {
      ScopeID = session.ID,
      Betas = ["managed-agents-2026-04-01"],
  });
  foreach (var file in files.Items)
  {
      Console.WriteLine($"{file.ID} {file.Filename}");
  }

  // Download a file
  if (files.Items.Count > 0)
  {
      using var download = await client.Files.Download(files.Items[0].ID);
      await using var output = File.Create("/tmp/output.txt");
      await (await download.ReadAsStream()).CopyToAsync(output);
  }
  ```

  ```go Go
  // List files produced by this session
  // (scope_id filtering requires the managed-agents beta on the files request)
  files, err := client.Beta.Files.List(ctx, anthropic.BetaFileListParams{
  	ScopeID: anthropic.String(session.ID),
  	Betas:   []anthropic.AnthropicBeta{anthropic.AnthropicBetaManagedAgents2026_04_01},
  })
  if err != nil {
  	panic(err)
  }
  for _, file := range files.Data {
  	fmt.Println(file.ID, file.Filename)
  }

  // Download a file
  if len(files.Data) > 0 {
  	resp, err := client.Files.Download(ctx, files.Data[0].ID, anthropic.FileDownloadParams{})
  	if err != nil {
  		panic(err)
  	}
  	defer resp.Body.Close()
  	out, err := os.Create("/tmp/output.txt")
  	if err != nil {
  		panic(err)
  	}
  	defer out.Close()
  	if _, err := io.Copy(out, resp.Body); err != nil {
  		panic(err)
  	}
  }
  ```

  ```java Java
  // List files produced by this session
  // (scope_id filtering requires the managed-agents beta on the files request)
  var files = client.beta().files().list(
      FileListParams.builder()
          .scopeId(session.id())
          .addBeta(AnthropicBeta.MANAGED_AGENTS_2026_04_01)
          .build());
  for (var file : files.data()) {
      IO.println(file.id() + " " + file.filename());
  }

  // Download a file
  if (!files.data().isEmpty()) {
      try (HttpResponse response = client.files().download(files.data().getFirst().id())) {
          try (InputStream body = response.body()) {
              Files.copy(body, Path.of("/tmp/output.txt"), StandardCopyOption.REPLACE_EXISTING);
          }
      }
  }
  ```

  ```php PHP
  // List files produced by this session
  // scope_id filtering requires the managed-agents beta on the files request
  $files = $client->beta->files->list(scopeID: $session->id, betas: ['managed-agents-2026-04-01']);
  foreach ($files->getItems() as $file) {
      echo "{$file->id} {$file->filename}\n";
  }

  // Download a file
  if (count($files->getItems()) > 0) {
      $content = $client->files->download($files->getItems()[0]->id);
      file_put_contents('/tmp/output.txt', $content);
  }
  ```

  ```ruby Ruby
  # List files produced by this session
  # scope_id filtering requires the managed-agents beta on the files request
  files = client.beta.files.list(scope_id: session.id, betas: ["managed-agents-2026-04-01"])
  files.data.each { |file| puts "#{file.id} #{file.filename}" }

  # Download a file
  if (first = files.data.first)
    content = client.files.download(first.id)
    File.binwrite("/tmp/output.txt", content.read)
  end
  ```

  ```rust Rust
  // List files produced by this session
  // scope_id filtering requires the managed-agents beta on the files request
  let params = FileListParams::new()
      .scope_id(&session.id)
      .add_beta(AnthropicBeta::ManagedAgents2026_04_01);
  let files = client.beta().files().list(params).await?;
  for file in &files.data {
      println!("{} {}", file.id, file.filename);
  }

  // Download a file
  if let Some(file) = files.data.first() {
      let content = client.files().download(&file.id).await?;
      content.save_to("/tmp/output.txt").await?;
  }
  ```
</CodeGroup>

## Next steps

<CardGroup cols={3}>
  <Card title="Authenticate with vaults" icon="fingerprint" href="https://platform.claude.com/docs/en/managed-agents/vaults">
    Register per-user credentials when creating sessions.
  </Card>

  <Card title="Session event stream" icon="lightning" href="https://platform.claude.com/docs/en/managed-agents/events-and-streaming">
    Send events, stream responses, and interrupt or redirect your session while it runs.
  </Card>

  <Card title="Adding files" icon="file" href="https://platform.claude.com/docs/en/managed-agents/files">
    Upload files and mount them in your sandbox for reading and processing.
  </Card>
</CardGroup>

## Availability

Outcomes are in beta on every model.

### API support

#### Claude API, [Claude Platform on AWS](https://platform.claude.com/docs/en/build-with-claude/claude-platform-on-aws), [Claude Models on Google Cloud (Anthropic managed)](https://platform.claude.com/docs/en/build-with-claude/claude-models-on-google-cloud/anthropic-managed)

| API | Status | Models |
| ----- | ----- | ----- |
| [Managed Agents](https://platform.claude.com/docs/en/managed-agents/overview) | Beta | [All models](https://platform.claude.com/docs/en/models/overview) |

### Required beta headers

[Beta headers overview](https://platform.claude.com/docs/en/api/beta-headers)

Beta headers allow you to access experimental features and new model capabilities before they become part of the standard API.

* `managed-agents-2026-04-01`

### Data handling

[Data handling overview](https://platform.claude.com/docs/en/manage-claude/api-and-data-retention#feature-eligibility)

| Item | Zero data retention | HIPAA |
| ----- | ----- | ----- |
| Status | Not eligible | Not eligible |
| Details | Not eligible for ZDR, except for self-hosted Managed Agents under Legacy ZDR. Sessions are stateful resources; transcripts persist until you delete them. [Learn more](https://platform.claude.com/docs/en/managed-agents/self-hosted-data-and-access#how-long-data-is-kept) | Not eligible for HIPAA. Applies to all Managed Agents sub-features. |

Applicable endpoints:

* `/v1/agents`
* `/v1/sessions`
* `/v1/environments`