---
title: Inspect sessions and track usage
url: https://platform.claude.com/docs/en/managed-agents/session-observability
description: Inspect a session in the Claude Console, read its token usage and list cost, and debug unexpected agent behavior.
featureMetadata:
  topic:
    title: Managed Agents
    url: https://platform.claude.com/docs/en/managed-agents/overview
  status: beta
  betaHeader: managed-agents-2026-04-01
  zdr:
    eligibility: not-eligible
    note: Not eligible for ZDR, except for self-hosted Managed Agents under Legacy ZDR. Sessions are stateful resources; transcripts persist until you delete them.
  supportedModels:
    - claude-fable-5-2
    - claude-mythos-5-2
    - claude-fable-5-1
    - claude-mythos-5-1
    - claude-fable-5
    - claude-mythos-5
    - claude-mythos-preview
    - claude-opus-5-6
    - claude-opus-5-5
    - claude-opus-5
    - claude-sonnet-5-6
    - claude-sonnet-5-5
    - claude-sonnet-5
    - claude-haiku-5-5
    - claude-haiku-4-5-20251001
    - claude-opus-4-8
    - claude-opus-4-7
    - claude-opus-4-6
    - claude-sonnet-4-6
    - claude-opus-4-5-20251101
  supportedPlatforms:
    Claude API: beta
    Claude Platform on AWS: beta
---

Use the session viewer in the Claude Console to inspect what an agent did in a session, without writing any code. Use the session’s `usage` (csharp, go: `Usage`) totals to see what that work consumed. To see a session’s turns, model requests, and tool uses in your observability platform, set up [OpenTelemetry tracing](https://platform.claude.com/docs/en/manage-claude/opentelemetry).

## Inspect a session in the Console

The session viewer is only accessible to Developers and Admins. To open it, go to the [Sessions](https://platform.claude.com/sessions) page (`platform.claude.com/sessions`) in the Claude Console. The list shows every session in the workspace with its status, agent, token usage, cost, creator, and creation time. Select a session to open it.

The session viewer shows:

* **Timeline minimap:** A zoomable overview of the session’s activity over time, with one lane for each thread in [multiagent](https://platform.claude.com/docs/en/managed-agents/multiagent-orchestration) sessions. Select a lane to view that thread, or select a mark to jump to its event.
* **Transcript:** The conversation grouped by model request, including thinking, tool calls with their inputs and results, and message text as it streams. You can filter the events and copy or download them as JSON.
* **Inspector:** A resizable side panel with details about the session, in five tabs.

| Inspector tab | What it shows |
| ----- | ----- |
| **Session** | The session’s details and metadata, its cumulative cost over time, and spend against the session’s [budget](https://platform.claude.com/docs/en/managed-agents/budgets) when one is set. |
| **Events** | Every raw event on the current thread, in the order the server sent it. Select an event to see its JSON. A message that streamed while the page was open also has a **Deltas** view of its [event deltas](https://platform.claude.com/docs/en/managed-agents/event-deltas). |
| **Tools** | The tools the session’s agents are configured with, along with call counts, failures, and median duration. Select a tool to see its calls and jump to one in the transcript. |
| **Resources** | Mounted [files](https://platform.claude.com/docs/en/managed-agents/files), [repositories](https://platform.claude.com/docs/en/managed-agents/github), and [memory stores](https://platform.claude.com/docs/en/managed-agents/memory) at their container paths, including the memories in each store and the changes this session made to them. Also lists files the agent wrote to `/mnt/session/outputs` and the [skills](https://platform.claude.com/docs/en/managed-agents/skills) attached to the session’s agents. |
| **Threads** | Every thread with its status, context size, and cost. Select a thread to view its details, such as the agent, model, context usage, and cost. |

Append `?event={event_id}` to a session URL to open the session at a specific event.

With `ant beta:sessions connect`, you can open the same viewer from the `ant` CLI or follow the session in your terminal. See [Connect to a Managed Agents session from your terminal](https://platform.claude.com/docs/en/cli-sdks-libraries/cli/sessions-connect).

## Track usage

The session object includes a `usage` field with the session’s cumulative usage: token counts, server tool use, active time, and the tracked list cost. Fetch the session after it goes idle to read the latest totals.

```json
{
  "id": "sesn_01...",
  "status": "idle",
  "usage": {
    "input_tokens": 5000,
    "output_tokens": 3200,
    "cache_read_input_tokens": 20000,
    "cache_creation": {
      "ephemeral_5m_input_tokens": 2000,
      "ephemeral_1h_input_tokens": 0
    },
    "list_cost": {
      "amount": "187",
      "currency": "USD"
    },
    "active_seconds": 342.5,
    "server_tool_use": {
      "web_search_requests": 3,
      "web_fetch_requests": 0
    }
  }
}
```

| Field | Description |
| ----- | ----- |
| `input_tokens` | Uncached input tokens across all model calls in the session. |
| `output_tokens` | Total output tokens across all model calls in the session. |
| `cache_read_input_tokens` | Tokens read from the prompt cache. |
| `cache_creation` | Cache-creation tokens, broken down by cache lifetime (`ephemeral_5m_input_tokens` and `ephemeral_1h_input_tokens`). |
| `list_cost` | The session’s cumulative consumption priced at public list rates, as a whole number of cents in a string, with a currency code. |
| `active_seconds` | The cumulative time during which the session had at least one thread running. Overlapping activity from concurrent threads is counted once. The session’s runtime cost is priced on this duration. |
| `server_tool_use` | Counts of server-executed tool requests, for pricing. Web search requests are priced into list cost per request. Web fetch requests carry no per-request charge and aren’t metered, so `web_fetch_requests` reads `0`. |

Cache entries use a 5-minute TTL by default, so back-to-back turns within that window benefit from cache reads, which reduce per-token cost.

The session’s `stats` object has its own `active_seconds`, which sums each thread’s own active time instead of counting overlapping activity once.

### Per-thread usage

Each [session thread](https://platform.claude.com/docs/en/managed-agents/session-threads)’s own `usage` (csharp, go: `Usage`) carries `list_cost` (java, php: `listCost`; csharp, go: `ListCost`) and `active_seconds` (java, php: `activeSeconds`; csharp, go: `ActiveSeconds`) too. Per-thread figures are rounded independently and exclude the session’s running-time cost, so they don’t sum exactly to the session’s `list_cost` (java, php: `listCost`; csharp, go: `ListCost`). The session figure is the authoritative one.

### Read usage from the stream

You don’t have to poll the session to observe these totals. The `session.usage` event carries the same cumulative snapshot on the session stream and in the event history. The snapshot holds the `usage` (csharp, go: `Usage`) object, plus the session’s `budget` (csharp, go: `Budget`) if the session has one.

The event is emitted on idle transitions rather than on a timer:

* The session emits one immediately before it goes idle, whatever the stop reason.
* The session emits one when a thread pauses at a [session budget](https://platform.claude.com/docs/en/managed-agents/budgets).

### Enforce a spend limit

To enforce a spend limit, set a session budget rather than polling usage and stopping the session yourself. The platform prices the session’s consumption continuously, and pauses each thread before its next model request once the list cost reaches the cap. See [When a session reaches its budget](https://platform.claude.com/docs/en/managed-agents/budgets#when-a-session-reaches-its-budget) for what that looks like on the stream.

### Find session usage across your organization

Session usage counts toward your organization’s totals on the [Usage](https://platform.claude.com/spending/api-usage) page (`platform.claude.com/spending/api-usage`) and the [Cost](https://platform.claude.com/spending/cost) page (`platform.claude.com/spending/cost`) in the Claude Console. To see token usage by agent, set **Group by** to **Agent** on the **Usage** page.

To see session usage by agent or by session, use the [Usage and Cost Analytics API](https://platform.claude.com/docs/en/manage-claude/usage-cost-analytics-api) and group by `agent_id` or `session_id`. Session usage also appears in the [usage report](https://platform.claude.com/docs/en/api/beta/organization/usage_report/retrieve_messages) from the legacy [Usage and Cost API](https://platform.claude.com/docs/en/manage-claude/usage-cost-api). To see which account it’s reported under, group that report by one of these fields:

* **`account_id`:** the ID of the member who started the session. This covers sessions started in the Console or with a [personal key](https://platform.claude.com/docs/en/manage-claude/api-keys#key-types) scoped to a single workspace.
* **`service_account_id`:** the ID of an Anthropic-managed service account (`svac_...`). This covers sessions started with a workspace key or by a [deployment](https://platform.claude.com/docs/en/managed-agents/scheduled-deployments). For this usage, `api_key_id` and `account_id` are `null`.

Anthropic creates one of these service accounts in each workspace where sessions run. It isn’t listed with the service accounts that you create, and the Admin API’s service account endpoints don’t return it. On the **Usage** page, the **Account** filter lists it by its ID. When you set **Group by** to **API key**, its usage is labeled **Managed Agents**.

To see who started a session, check the **Created by** column on the [Sessions](https://platform.claude.com/sessions) page.

## Debugging tips

* **Check session events:** The session reports errors through [`session.error`](https://platform.claude.com/docs/en/managed-agents/reference#event-types) events.
* **Review tool results:** Tool failures often explain unexpected agent behavior. The Inspector’s **Tools** tab shows each tool’s failures.
* **Use system prompts:** Add logging instructions to the system prompt so the agent summarizes what it did and what it found.
* **Troubleshoot previews:** If a stream that opts in to event deltas doesn’t behave as you expect, see [Troubleshoot previews](https://platform.claude.com/docs/en/managed-agents/event-deltas#troubleshoot-previews).

## Next steps

<CardGroup cols={2}>
  <Card title="Session event stream" icon="lightning" href="https://platform.claude.com/docs/en/managed-agents/events-and-streaming">
    Send events, stream responses, and interrupt or redirect your session while it runs.
  </Card>

  <Card title="Session budgets" icon="coins" href="https://platform.claude.com/docs/en/managed-agents/budgets">
    Cap a session’s spend with a hard dollar budget enforced at public list rates.
  </Card>
</CardGroup>

## Availability

Session viewer is in beta on every model.

### API support

* **[Managed Agents](https://platform.claude.com/docs/en/managed-agents/overview)**: Always on.

#### Claude API, [Claude Platform on AWS](https://platform.claude.com/docs/en/build-with-claude/claude-platform-on-aws)

| API | Status | Models |
| ----- | ----- | ----- |
| [Managed Agents](https://platform.claude.com/docs/en/managed-agents/overview) | Beta | [All models](https://platform.claude.com/docs/en/models/overview) |

### Required beta headers

[Beta headers overview](https://platform.claude.com/docs/en/api/beta-headers)

Beta headers allow you to access experimental features and new model capabilities before they become part of the standard API.

* `managed-agents-2026-04-01`

### Data handling

[Data handling overview](https://platform.claude.com/docs/en/manage-claude/api-and-data-retention#feature-eligibility)

| Item | Zero data retention | HIPAA |
| ----- | ----- | ----- |
| Status | Not eligible | Not eligible |
| Details | Not eligible for ZDR, except for self-hosted Managed Agents under Legacy ZDR. Sessions are stateful resources; transcripts persist until you delete them. [Learn more](https://platform.claude.com/docs/en/managed-agents/self-hosted-data-and-access#how-long-data-is-kept) | Not eligible for HIPAA. Applies to all Managed Agents sub-features. |

Applicable endpoints:

* `/v1/agents`
* `/v1/sessions`
* `/v1/environments`