---
title: Preview responses with event deltas
url: https://platform.claude.com/docs/en/managed-agents/event-deltas
description: Render the agent's response text as a live preview while the model is still generating it.
featureMetadata:
  topic:
    title: Managed Agents
    url: https://platform.claude.com/docs/en/managed-agents/overview
  status: beta
  betaHeader: managed-agents-2026-04-01
  zdr:
    eligibility: not-eligible
    note: Not eligible for ZDR, except for self-hosted Managed Agents under Legacy ZDR. Sessions are stateful resources; transcripts persist until you delete them.
  supportedModels:
    - claude-fable-5-2
    - claude-mythos-5-2
    - claude-fable-5-1
    - claude-mythos-5-1
    - claude-fable-5
    - claude-mythos-5
    - claude-mythos-preview
    - claude-opus-5-6
    - claude-opus-5-5
    - claude-opus-5
    - claude-sonnet-5-6
    - claude-sonnet-5-5
    - claude-sonnet-5
    - claude-haiku-5-5
    - claude-haiku-4-5-20251001
    - claude-opus-4-8
    - claude-opus-4-7
    - claude-opus-4-6
    - claude-sonnet-4-6
    - claude-opus-4-5-20251101
  supportedPlatforms:
    Claude API: beta
    Amazon Bedrock: beta
    Claude Platform on AWS: beta
    Claude Models on Google Cloud (Anthropic managed): beta
---

By default, the agent’s response text reaches the [session event stream](https://platform.claude.com/docs/en/managed-agents/events-and-streaming) as buffered `agent.message` events. Each one is emitted only after the model request that produced it completes. Event deltas let you render that text incrementally, as a live preview, while the model is still generating it.

Previews are a best-effort display aid, and the buffered `agent.message` is always the authoritative record. A client that ignores previews still receives a complete, correct stream.

## Opt in to previews

Previews are opt-in for each stream connection. Add the `event_deltas[]` query parameter to the stream you’re reading, and repeat it once for each event type you want previewed. The accepted values are `agent.message` and `agent.thinking`. Any other value returns a 400 error, as does a request with more than 100 values.

Both stream endpoints accept the parameter:

* **Session-level stream:** `GET /v1/sessions/{session_id}/events/stream`
* **Session thread stream:** `GET /v1/sessions/{session_id}/threads/{thread_id}/stream`

A subagent’s previews appear on [that subagent’s own thread stream](https://platform.claude.com/docs/en/managed-agents/event-deltas#preview-session-thread-events).

`[]` is a shell glob pattern, so quote the URL whenever you build the request in a shell. The examples percent-encode the brackets as `%5B%5D`, which also works.

### Preview events

When a previewed event starts, the stream emits an `event_start` carrying the upcoming event’s type and `id`:

```json
{
  "type": "event_start",
  "event": {
    "type": "agent.message",
    "id": "sevt_01abc..."
  }
}
```

For `agent.message`, the start is followed by `event_delta` events carrying incremental text. Each delta names the event it extends in `event_id` and the content block it extends in `delta.index`:

```json
{
  "type": "event_delta",
  "event_id": "sevt_01abc...",
  "delta": {
    "type": "content_delta",
    "index": 0,
    "content": {
      "type": "text",
      "text": "Here is the summary"
    }
  }
}
```

For `agent.thinking`, only the `event_start` is emitted, as a signal that a thinking block has started. No `event_delta` events follow. The buffered `agent.thinking` event that concludes the preview is a progress signal and carries no thinking content.

Unlike persisted events, `event_start` and `event_delta` have no `id` or `processed_at` of their own. The only identifier they carry is the `id` of the event they preview. Their type strings are also the exception to the `{domain}.{action}` naming convention of persisted events.

<Note>
  Event deltas use a different wire format from [Streaming messages](https://platform.claude.com/docs/en/build-with-claude/streaming), and the difference is intentional. A previewed `agent.message` gets a single `event_start` followed only by `event_delta` events. There are no per-content-block start or stop events and no stop event for the previewed event itself. The delta type is `content_delta`, not `content_block_delta`. Accumulator code written for the Messages API does not carry over unchanged.
</Note>

## Accumulate and reconcile

Every SDK that supports event deltas includes an [accumulator helper](https://platform.claude.com/docs/en/managed-agents/event-deltas#sdk-accumulator-helpers) that handles the `index` (csharp, go: `Index`) bookkeeping for you. The manual pattern in this section works in every language when you need custom bookkeeping. Apply it to the generated event types.

In the manual pattern, hold preview text in a temporary map keyed by `(event_id, index)`, and treat the buffered event as the record. Reconcile the two for each model request.

A turn opens with a single `session.status_running` event. On a turn that completes normally, each model request then produces these events, in order:

1. `span.model_request_start`
2. `event_start`
3. The `event_delta` events
4. The buffered `agent.message`
5. [`span.model_request_end`](https://platform.claude.com/docs/en/managed-agents/reference#event-types) (in the **Span events** tab)

On the wire, this is the previewed portion of that sequence, interleaved with the connection’s other buffered events:

```text wrap
event_start     {"event": {"type": "agent.message", "id": "sevt_01abc..."}}
event_delta     {"event_id": "sevt_01abc...", "delta": {"type": "content_delta", "index": 0, "content": {"type": "text", "text": "..."}}}
...
agent.message   {"id": "sevt_01abc...", "content": [...]}
```

The `event_delta` line repeats once for each text fragment. Process each event as it arrives:

1. On `event_start`, note the announced `id`. The identifiers always line up: `event_start.event.id`, every `event_delta.event_id`, and the buffered `agent.message`’s `id` are the same value.
2. On each `event_delta`, append `delta.content.text` to the entry at `(event_id, delta.index)` and render the running text. The first delta for an `index` creates that entry.
3. When the buffered `agent.message` arrives, match it by `id`, discard the accumulated preview, and render the message’s content instead.
4. On `span.model_request_end`, close any preview that has not been reconciled by its buffered event. No more deltas are coming for it. If the turn errors or is interrupted, the buffered event might never arrive, but `span.model_request_end` still does.

The pattern relies on two guarantees:

* Concatenating a preview’s deltas in arrival order, keyed by `(event_id, index)`, gives a prefix of `content[index].text` in the buffered event. It is not necessarily the whole text, because deltas might be [shed under load](https://platform.claude.com/docs/en/managed-agents/event-deltas#limitations).
* A connection emits at most one `event_start` for each `event_id`, and the buffered event is the last thing that connection delivers for that `id`.

### SDK accumulator helpers

Each SDK’s helper handles the `index` (csharp, go: `Index`) bookkeeping. The Go, Java, Ruby, and C# helpers also key the accumulating preview by the event’s `id` (csharp, go: `ID`). With the Python, TypeScript, and PHP helpers, keep that map yourself and fold each delta into the entry for its `id` (csharp, go: `ID`).

The following examples opt in to `agent.message` previews and reconcile them with the buffered event:

<CodeGroup exclude="shell:cURL, shell:CLI">
  <CodeGroupItem language="cURL">
    This workflow needs more logic than a single shell command. Use the [Anthropic SDK](https://platform.claude.com/docs/en/cli-sdks-libraries/overview) to run it.
  </CodeGroupItem>

  <CodeGroupItem language="CLI">
    This workflow needs more logic than a single shell command. Use the [Anthropic SDK](https://platform.claude.com/docs/en/cli-sdks-libraries/overview) to run it.
  </CodeGroupItem>

  ```python Python
  # Preview snapshots, keyed by event ID. accumulate_managed_agents_event folds each
  # event_start / event_delta into an agent.message snapshot; the buffered
  # agent.message replaces it.
  previews: dict[str, BetaManagedAgentsAgentMessageEvent] = {}

  # Opt in to agent.message previews on this connection
  with client.beta.sessions.events.stream(
      session.id, event_deltas=["agent.message"]
  ) as stream:
      client.beta.sessions.events.send(
          session.id,
          events=[
              {
                  "type": "user.message",
                  "content": [
                      {"type": "text", "text": "Describe the repo in one sentence."}
                  ],
              },
          ],
      )

      for event in stream:
          match event.type:
              case "event_start":
                  snapshot = accumulate_managed_agents_event(None, event)
                  if snapshot is not None:
                      previews[event.event.id] = snapshot
                  print(f"event_start             {event.event.type} {event.event.id}")
              case "event_delta":
                  preview = accumulate_managed_agents_event(
                      previews.get(event.event_id), event
                  )
                  if preview is not None:
                      previews[event.event_id] = preview
                      text = "".join(block.text for block in preview.content)
                      print(f"event_delta             preview: {text!r}")
              case "agent.message":
                  # The buffered event is the record: it replaces and closes the preview
                  preview = accumulate_managed_agents_event(
                      previews.pop(event.id, None), event
                  )
                  text = "".join(block.text for block in preview.content)
                  print(f"agent.message           {event.id} {text!r}")
              case "span.model_request_end":
                  # No more deltas are coming. Close any preview whose
                  # buffered event never arrived.
                  for event_id in previews:
                      print(f"span.model_request_end  closing preview for {event_id}")
                  previews.clear()
              case "session.status_idle":
                  break
  ```

  ```typescript TypeScript
  // Preview snapshots, keyed by event ID. `accumulateManagedAgentsEvent`
  // folds event_start / event_delta previews into an agent.message snapshot.
  const previews = new Map<string, BetaManagedAgentsAgentMessageEvent>();

  // Opt in to agent.message previews for this connection only
  const stream = await client.beta.sessions.events.stream(session.id, {
    event_deltas: ["agent.message"]
  });
  await client.beta.sessions.events.send(session.id, {
    events: [
      {
        type: "user.message",
        content: [{ type: "text", text: "Summarize the repo README" }]
      }
    ]
  });

  deltas: for await (const event of stream) {
    switch (event.type) {
      case "event_start": {
        // 1. Note the announced ID and open the snapshot. Deltas and the
        //    buffered event carry the same ID.
        const preview = accumulateManagedAgentsEvent(undefined, event);
        if (preview) {
          previews.set(event.event.id, preview);
        }
        console.log(`event_start             ${event.event.type} ${event.event.id}`);
        break;
      }
      case "event_delta": {
        // 2. Fold the fragment into the snapshot and render it
        const preview = accumulateManagedAgentsEvent(previews.get(event.event_id), event);
        if (preview) {
          previews.set(event.event_id, preview);
          const text = preview.content
            .map((block) => (block.type === "text" ? block.text : ""))
            .join("");
          console.log(`event_delta             preview: ${JSON.stringify(text)}`);
        }
        break;
      }
      case "agent.message": {
        // 3. The buffered event is the record: it replaces and closes the preview
        const message = accumulateManagedAgentsEvent(previews.get(event.id), event);
        previews.delete(event.id);
        const text = message.content
          .map((block) => (block.type === "text" ? block.text : ""))
          .join("");
        console.log(`agent.message           ${event.id} ${JSON.stringify(text)}`);
        break;
      }
      case "span.model_request_end":
        // 4. No more deltas are coming. Close any preview that was never reconciled.
        for (const eventId of previews.keys()) {
          console.log(`span.model_request_end  closing preview for ${eventId}`);
        }
        previews.clear();
        break;
      case "session.status_idle":
        break deltas;
    }
  }
  stream.controller.abort();
  ```

  ```csharp C#
  // Opt in to event deltas: agent.message events are previewed as they are produced.
  using var stream = await client.Beta.Sessions.Events.WithRawResponse.StreamStreaming(
      session.ID,
      new() { EventDeltas = [BetaManagedAgentsDeltaType.AgentMessage] }
  );
  await client.Beta.Sessions.Events.Send(session.ID, new()
  {
      Events =
      [
          new BetaManagedAgentsUserMessageEventParams
          {
              Content =
              [
                  new BetaManagedAgentsTextBlock { Text = "Write a haiku about event streams." },
              ],
          },
      ],
  });

  // Accumulate preview fragments for each (event ID, content index). The buffered
  // agent.message that follows carries the complete content, so it replaces the
  // accumulated preview rather than appending to it.
  Dictionary<string, SortedDictionary<long, string>> previews = [];

  await foreach (var streamEvent in stream.Enumerate())
  {
      if (streamEvent.TryPickStartEvent(out var start))
      {
          // A preview opened for the event with this ID. This stream only opts in
          // to agent.message deltas; TryPick* returns false instead of throwing,
          // so other preview types (including ones added later) are skipped.
          if (start.Event.TryPickAgentMessage(out var preview))
          {
              Console.WriteLine($"event_start             {preview.Type.GetString()} {preview.ID}");
          }
      }
      else if (streamEvent.TryPickDeltaEvent(out var delta))
      {
          // Insert at a new index, append at an existing one
          if (!previews.TryGetValue(delta.EventID, out var fragments))
          {
              previews[delta.EventID] = fragments = [];
          }
          var index = delta.Delta.Index ?? 0;
          fragments[index] = fragments.GetValueOrDefault(index, "") + delta.Delta.Content.Text;
          Console.WriteLine($"event_delta             preview: {fragments[index]}");
      }
      else if (streamEvent.TryPickAgentMessageEvent(out var message))
      {
          // Deltas are best-effort: discard the preview and use the buffered event
          previews.Remove(message.ID);
          var text = string.Concat(message.Content.Select(block =>
              block.TryPickBetaManagedAgentsTextBlock(out var textBlock) ? textBlock.Text : ""));
          Console.WriteLine($"agent.message           {message.ID} {text}");
      }
      else if (streamEvent.TryPickSpanModelRequestEndEvent(out _))
      {
          // No more deltas are coming; close any preview that was never reconciled.
          foreach (var eventId in previews.Keys)
          {
              Console.WriteLine($"span.model_request_end  closing preview for {eventId}");
          }
          previews.Clear();
      }
      else if (streamEvent.TryPickSessionStatusIdleEvent(out _))
      {
          break;
      }
  }
  ```

  ```go Go
  	// Opt in to incremental previews of agent.message events
  	stream := client.Beta.Sessions.Events.StreamEvents(ctx, session.ID, anthropic.BetaSessionEventStreamParams{
  		EventDeltas: []anthropic.BetaManagedAgentsDeltaType{
  			anthropic.BetaManagedAgentsDeltaTypeAgentMessage,
  		},
  	})

  	if _, err := client.Beta.Sessions.Events.Send(ctx, session.ID, anthropic.BetaSessionEventSendParams{
  		Events: []anthropic.BetaManagedAgentsEventParamsUnion{{
  			OfUserMessage: &anthropic.BetaManagedAgentsUserMessageEventParams{
  				Content: []anthropic.BetaManagedAgentsUserMessageEventParamsContentUnion{{
  					OfText: &anthropic.BetaManagedAgentsTextBlockParam{
  						Text: "Write a haiku about the ocean.",
  					},
  				}},
  			},
  		}},
  	}); err != nil {
  		panic(err)
  	}

  	// The accumulator folds event_start / event_delta fragments into
  	// agent.message snapshots, one for each event ID. The zero value is ready to use.
  	var previews anthropic.BetaManagedAgentsEventAccumulator

  deltas:
  	for stream.Next() {
  		event := stream.Current()
  		previews.Accumulate(event)

  		switch event := event.AsAny().(type) {
  		case anthropic.BetaManagedAgentsStartEvent:
  			fmt.Printf("event_start             %s %s\n", event.Event.Type, event.Event.ID)
  		case anthropic.BetaManagedAgentsDeltaEvent:
  			fmt.Printf("event_delta             preview: %q\n", previews.AgentMessageText(event.EventID))
  		case anthropic.BetaManagedAgentsAgentMessageEvent:
  			// The buffered event carries the complete content: the accumulator
  			// replaces the preview with it
  			fmt.Printf("agent.message           %s %q\n", event.ID, previews.AgentMessageText(event.ID))
  		case anthropic.BetaManagedAgentsSpanModelRequestEndEvent:
  			// No more deltas are coming for this request. The accumulator
  			// drops its snapshots here, closing any preview that was never
  			// reconciled by a buffered agent.message.
  			fmt.Println("span.model_request_end  no more deltas for this request")
  		case anthropic.BetaManagedAgentsSessionStatusIdleEvent:
  			break deltas
  		}
  	}
  	if err := stream.Err(); err != nil {
  		panic(err)
  	}
  	stream.Close()
  ```

  ```java Java
  // Preview text, keyed by event ID then content index. The buffered agent.message replaces it.
  Map<String, Map<Long, StringBuilder>> previews = new HashMap<>();

  // Opt in to agent.message previews on this connection
  try (var stream = client.beta().sessions().events().streamStreaming(
          session.id(),
          EventStreamParams.builder()
              .addEventDelta(BetaManagedAgentsDeltaType.AGENT_MESSAGE)
              .build()
  )) {
      client.beta().sessions().events().send(
          session.id(),
          EventSendParams.builder()
              .addEvent(BetaManagedAgentsUserMessageEventParams.builder()
                  .addTextContent("Describe the repo in one sentence.")
                  .build())
              .build()
      );

      deltas:
      for (var event : stream) {
          switch (event.type().value()) {
              case EVENT_START -> {
                  if (event.asEventStart().event().isAgentMessage()) {
                      var preview = event.asEventStart().event().asAgentMessage();
                      IO.println("event_start             " + preview._type() + " " + preview.id());
                  }
              }
              case EVENT_DELTA -> {
                  var eventDelta = event.asEventDelta();
                  var fragment = eventDelta.delta();
                  var buffer = previews
                      .computeIfAbsent(eventDelta.eventId(), _ -> new HashMap<>())
                      .computeIfAbsent(fragment.index().orElse(0L), _ -> new StringBuilder());
                  buffer.append(fragment.content().text());
                  IO.println("event_delta             preview: " + buffer);
              }
              case AGENT_MESSAGE -> {
                  // The buffered event is the record: drop its preview, render its content
                  var message = event.asAgentMessage();
                  previews.remove(message.id());
                  var text = message.content().stream()
                      .flatMap(block -> block.text().stream())
                      .map(textBlock -> textBlock.text())
                      .collect(Collectors.joining());
                  IO.println("agent.message           " + message.id() + " " + text);
              }
              case SPAN_MODEL_REQUEST_END -> {
                  // No more deltas are coming. Close any preview whose buffered event never arrived.
                  previews.keySet().forEach(eventId ->
                      IO.println("span.model_request_end  closing preview for " + eventId));
                  previews.clear();
              }
              case SESSION_STATUS_IDLE -> {
                  break deltas;
              }
          }
      }
  }
  ```

  ```php PHP
  use Anthropic\Beta\Sessions\BetaManagedAgentsDeltaEvent;
  use Anthropic\Beta\Sessions\BetaManagedAgentsDeltaType;
  use Anthropic\Beta\Sessions\BetaManagedAgentsStartEvent;
  use Anthropic\Beta\Sessions\Events\ManagedAgentsAgentMessageEvent;
  use Anthropic\Beta\Sessions\Events\ManagedAgentsSessionStatusIdleEvent;
  use Anthropic\Beta\Sessions\Events\ManagedAgentsSpanModelRequestEndEvent;
  use Anthropic\Beta\Sessions\Events\ManagedAgentsTextBlock;
  use Anthropic\Lib\Sessions\EventAccumulator;

  // Preview snapshots, keyed by event ID. EventAccumulator::accumulate() adds each
  // event_start / event_delta to an agent.message snapshot; the buffered
  // agent.message replaces it.
  $previews = [];

  // The text of an agent.message snapshot or event
  $textOf = fn (ManagedAgentsAgentMessageEvent $message): string => implode(
      '',
      array_map(
          fn ($block) => $block->text,
          array_filter(
              $message->content,
              fn ($block) => $block instanceof ManagedAgentsTextBlock,
          ),
      ),
  );

  // Opt in to agent.message previews on this connection
  $stream = $client->beta->sessions->events->streamStream(
      $session->id,
      eventDeltas: [BetaManagedAgentsDeltaType::AGENT_MESSAGE],
  );

  $client->beta->sessions->events->send(
      $session->id,
      events: [
          [
              'type' => 'user.message',
              'content' => [['type' => 'text', 'text' => 'Describe the repo in one sentence.']],
          ],
      ],
  );

  foreach ($stream as $event) {
      switch (true) {
          case $event instanceof BetaManagedAgentsStartEvent:
              $snapshot = EventAccumulator::accumulate(null, $event);
              if ($snapshot !== null) {
                  $previews[$event->event->id] = $snapshot;
              }
              printf("event_start             %s %s\n", $event->event->type, $event->event->id);
              break;
          case $event instanceof BetaManagedAgentsDeltaEvent:
              // Skip a late delta for a preview that was already replaced or closed
              if (!isset($previews[$event->eventID])) {
                  break; // Break switch statement
              }
              $previews[$event->eventID] = EventAccumulator::accumulate($previews[$event->eventID], $event);
              printf("event_delta             preview: %s\n", json_encode($textOf($previews[$event->eventID])));
              break;
          case $event instanceof ManagedAgentsAgentMessageEvent:
              // The buffered event is the record: it replaces and closes the preview
              unset($previews[$event->id]);
              printf("agent.message           %s %s\n", $event->id, json_encode($textOf($event)));
              break;
          case $event instanceof ManagedAgentsSpanModelRequestEndEvent:
              // No more deltas are coming. Close any preview whose
              // buffered event never arrived.
              foreach (array_keys($previews) as $eventID) {
                  printf("span.model_request_end  closing preview for %s\n", $eventID);
              }
              $previews = [];
              break;
          case $event instanceof ManagedAgentsSessionStatusIdleEvent:
              break 2; // Break foreach loop
      }
  }
  $stream->close();
  ```

  ```ruby Ruby
  # Opt in to event deltas: agent.message previews stream as incremental fragments.
  stream = client.beta.sessions.events.stream_events(
    session.id,
    event_deltas: [Anthropic::Beta::BetaManagedAgentsDeltaType::AGENT_MESSAGE]
  )

  client.beta.sessions.events.send_(
    session.id,
    events: [{
      type: "user.message",
      content: [{type: "text", text: "Give a one-sentence project tagline."}]
    }]
  )

  # Accumulate preview fragments by (event_id, index) into explicitly mutable
  # (`+""`) buffers so `<<` can append in place. The buffered agent.message with
  # the same ID is authoritative and replaces whatever the deltas built up.
  buffers = Hash.new do |by_event, event_id|
    by_event[event_id] = Hash.new { |fragments, index| fragments[index] = +"" }
  end

  stream.each do |event|
    case event
    when Anthropic::Beta::BetaManagedAgentsStartEvent
      puts "event_start             #{event.event.type} #{event.event.id}"
    when Anthropic::Beta::BetaManagedAgentsDeltaEvent
      delta = event.delta
      fragment = delta.content.text
      buffers[event.event_id][delta.index || 0] << fragment
      puts "event_delta             preview: #{buffers[event.event_id][delta.index || 0].inspect}"
    when Anthropic::Beta::Sessions::BetaManagedAgentsAgentMessageEvent
      # Replace: drop the accumulated preview and render the complete event.
      buffers.delete(event.id)
      puts "agent.message           #{event.id} #{event.content.map(&:text).join.inspect}"
    when Anthropic::Beta::Sessions::BetaManagedAgentsSpanModelRequestEndEvent
      # No more deltas are coming. Close any preview that was never reconciled.
      buffers.each_key { |event_id| puts "span.model_request_end  closing preview for #{event_id}" }
      buffers.clear
    when Anthropic::Beta::Sessions::BetaManagedAgentsSessionStatusIdleEvent
      break
    else
      # ignore other event types
    end
  end
  ```

  ```rust Rust
  use anthropic::types::beta::sessions::{
      BetaManagedAgentsEventDelta as Delta,
      events::{
          BetaManagedAgentsAgentMessageContentBlock as Block,
          BetaManagedAgentsStreamSessionEvents as Event,
      },
  };

  // Opt in to agent.message previews on this connection
  let events = client.beta().sessions().events();
  let params = EventStreamParams::new(&session.id)
      .add_event_delta(BetaManagedAgentsDeltaType::AgentMessage);
  let mut stream = events.stream(params).await?;

  let message =
      BetaManagedAgentsEventParams::user_message("Describe the repo in one sentence.");
  let params = EventSendParams::builder()
      .session_id(&session.id)
      .events([message])
      .build();
  events.send(params).await?;

  // The Rust SDK has no accumulator helper for these events, so keep the
  // preview text by event ID, then by content index.
  let mut previews: HashMap<String, BTreeMap<i64, String>> = HashMap::new();

  while let Some(event) = stream.try_next().await? {
      match event {
          Event::EventStart(start) => {
              let id = start.event.id().unwrap_or_default();
              println!("event_start             {} {id}", start.event.kind());
          }
          Event::EventDelta(event) => {
              if let Delta::Content(delta) = event.delta {
                  let preview = previews.entry(event.event_id).or_default();
                  let block = preview.entry(delta.index.unwrap_or(0)).or_default();
                  block.push_str(&delta.content.text);
                  let text: String = preview.values().map(String::as_str).collect();
                  println!("event_delta             preview: {text:?}");
              }
          }
          Event::AgentMessage(event) => {
              // The buffered event is the record: it replaces and closes the preview
              previews.remove(&event.id);
              let mut text = String::new();
              for block in event.content {
                  if let Block::Text(block) = block {
                      text.push_str(&block.text);
                  }
              }
              println!("agent.message           {} {text:?}", event.id);
          }
          Event::SpanModelRequestEnd(_) => {
              // No more deltas are coming. Close any preview whose
              // buffered event never arrived.
              for (event_id, _) in previews.drain() {
                  println!("span.model_request_end  closing preview for {event_id}");
              }
          }
          Event::SessionStatusIdle(_) => break,
          _ => {}
      }
  }
  ```
</CodeGroup>

## Preview session thread events

In a [multiagent](https://platform.claude.com/docs/en/managed-agents/multiagent-orchestration) session, every session thread has its own event stream. It takes the same `event_deltas[]` parameter with the same values.

A connection previews only the thread it’s reading. The session-level stream previews the primary thread, and a child thread’s previews are never cross-posted to it. To watch a subagent’s text as the model generates it, open that subagent’s thread stream.

A thread stream’s path ends in `/threads/{thread_id}/stream`. `/events/stream` exists only at the session level, so there is no `/threads/{thread_id}/events/stream` endpoint.

`event_start` and `event_delta` have the same shape on a thread stream as on the session-level stream, and the [accumulate and reconcile](https://platform.claude.com/docs/en/managed-agents/event-deltas#accumulate-and-reconcile) pattern applies as written. Run one accumulator instance for each stream connection.

<CodeGroup>
  ```bash cURL
  # The thread stream takes the same event_deltas[] parameter as the session stream.
  # Percent-encode the brackets (%5B%5D) and quote the URL.
  curl --fail-with-body -sS -N \
    "https://api.anthropic.com/v1/sessions/$SESSION_ID/threads/$THREAD_ID/stream?beta=true&event_deltas%5B%5D=agent.message" \
    -H "x-api-key: $ANTHROPIC_API_KEY" \
    -H "anthropic-version: 2026-10-21" \
    -H "anthropic-beta: managed-agents-2026-04-01" \
    -H "accept: text/event-stream"
  ```

  ```bash CLI
  # The thread stream takes the same event_deltas parameter as the session stream,
  # one --event-delta flag for each event type to preview.
  ant beta:sessions:threads:events stream \
    --session-id "$SESSION_ID" \
    --thread-id "$THREAD_ID" \
    --event-delta agent.message
  ```

  ```python Python
  # List the session's threads and pick a child: child threads have a non-null
  # parent_thread_id, and the primary thread's parent_thread_id is null.
  child_thread = next(
      thread
      for thread in client.beta.sessions.threads.list(session.id)
      if thread.parent_thread_id is not None
  )

  # The child thread's stream takes the same event_deltas parameter as the
  # session stream.
  with client.beta.sessions.threads.events.stream(
      child_thread.id,
      session_id=session.id,
      event_deltas=["agent.message"],
  ) as stream:
      for event in stream:
          match event.type:
              case "event_delta":
                  print(event.delta.content.text, end="")
              case "agent.message":
                  # The buffered event is the authoritative record; render its content.
                  print()
                  for block in event.content:
                      if block.type == "text":
                          print(block.text, end="")
                  print()
              case "session.thread_status_idle":
                  break
  ```

  ```typescript TypeScript
  // List the session's threads and pick a child: child threads have a non-null
  // parent_thread_id, and the primary thread's parent_thread_id is null.
  let childThreadId: string | undefined;
  for await (const thread of client.beta.sessions.threads.list(session.id)) {
    if (thread.parent_thread_id !== null) {
      childThreadId = thread.id;
      break;
    }
  }
  if (!childThreadId) {
    throw new Error("No child thread found");
  }

  // The child thread's stream takes the same event_deltas parameter as the
  // session stream.
  const stream = await client.beta.sessions.threads.events.stream(childThreadId, {
    session_id: session.id,
    event_deltas: ["agent.message"]
  });

  threadDeltas: for await (const event of stream) {
    switch (event.type) {
      case "event_delta":
        process.stdout.write(event.delta.content.text);
        break;
      case "agent.message": {
        // The buffered event is the authoritative record; render its content.
        process.stdout.write("\n");
        const text = event.content
          .map((block) => (block.type === "text" ? block.text : ""))
          .join("");
        console.log(text);
        break;
      }
      case "session.thread_status_idle":
        break threadDeltas;
    }
  }
  stream.controller.abort();
  ```

  ```csharp C#
  // List the session's threads and pick a child: child threads have a non-null
  // parent_thread_id, and the primary thread's parent_thread_id is null.
  var threads = await client.Beta.Sessions.Threads.List(session.ID);
  var childThread = threads.Items.First(thread => thread.ParentThreadID is not null);

  // The child thread's stream takes the same event_deltas parameter as the
  // session stream.
  using var stream = await client.Beta.Sessions.Threads.Events.WithRawResponse.StreamStreaming(
      childThread.ID,
      new() { SessionID = session.ID, EventDeltas = [BetaManagedAgentsDeltaType.AgentMessage] }
  );

  await foreach (var streamEvent in stream.Enumerate())
  {
      if (streamEvent.TryPickDeltaEvent(out var delta))
      {
          Console.Write(delta.Delta.Content.Text);
      }
      else if (streamEvent.TryPickAgentMessageEvent(out var message))
      {
          // The buffered event is the authoritative record; render its content.
          Console.WriteLine();
          var text = string.Concat(message.Content.Select(block =>
              block.TryPickBetaManagedAgentsTextBlock(out var textBlock) ? textBlock.Text : ""));
          Console.WriteLine(text);
      }
      else if (streamEvent.TryPickSessionThreadStatusIdleEvent(out _))
      {
          break;
      }
  }
  ```

  ```go Go
  	// List the session's threads and pick a child: child threads have a non-null
  	// parent_thread_id, and the primary thread's parent_thread_id is null.
  	var childThreadID string
  	threads := client.Beta.Sessions.Threads.ListAutoPaging(ctx, session.ID, anthropic.BetaSessionThreadListParams{})
  	for threads.Next() {
  		if thread := threads.Current(); thread.ParentThreadID != "" {
  			childThreadID = thread.ID
  			break
  		}
  	}
  	if err := threads.Err(); err != nil {
  		panic(err)
  	}

  	// The child thread's stream takes the same event_deltas parameter as the
  	// session stream; run one read loop for each stream connection.
  	stream := client.Beta.Sessions.Threads.Events.StreamEvents(ctx, childThreadID, anthropic.BetaSessionThreadEventStreamParams{
  		SessionID: session.ID,
  		EventDeltas: []anthropic.BetaManagedAgentsDeltaType{
  			anthropic.BetaManagedAgentsDeltaTypeAgentMessage,
  		},
  	})

  threadDeltas:
  	for stream.Next() {
  		switch event := stream.Current().AsAny().(type) {
  		case anthropic.BetaManagedAgentsDeltaEvent:
  			fmt.Print(event.Delta.Content.Text)
  		case anthropic.BetaManagedAgentsAgentMessageEvent:
  			// The buffered event is the authoritative record; render its content.
  			fmt.Println()
  			// concrete-typed list: BetaManagedAgentsTextBlock
  			for _, block := range event.Content {
  				fmt.Print(block.Text)
  			}
  			fmt.Println()
  		case anthropic.BetaManagedAgentsSessionThreadStatusIdleEvent:
  			break threadDeltas
  		}
  	}
  	if err := stream.Err(); err != nil {
  		panic(err)
  	}
  	stream.Close()
  ```

  ```java Java
  // List the session's threads and pick a child: child threads have a non-null
  // parent_thread_id, and the primary thread's parent_thread_id is null.
  var childThread = client.beta().sessions().threads().list(session.id()).autoPager().stream()
      .filter(thread -> thread.parentThreadId().isPresent())
      .findFirst()
      .orElseThrow();

  // The child thread's stream takes the same event_deltas parameter as the session
  // stream. Its params class shares the session-level one's simple name, so qualify it.
  try (var stream = client.beta().sessions().threads().events().streamStreaming(
          childThread.id(),
          com.anthropic.models.beta.sessions.threads.events.EventStreamParams.builder()
              .sessionId(session.id())
              .addEventDelta(BetaManagedAgentsDeltaType.AGENT_MESSAGE)
              .build()
  )) {
      threadDeltas:
      for (var event : stream) {
          switch (event.type().value()) {
              case EVENT_DELTA -> IO.print(event.asEventDelta().delta().content().text());
              case AGENT_MESSAGE -> {
                  // The buffered event is the authoritative record; render its content.
                  IO.println();
                  event.asAgentMessage().content().forEach(block -> block.text().ifPresent(textBlock -> IO.print(textBlock.text())));
                  IO.println();
              }
              case SESSION_THREAD_STATUS_IDLE -> {
                  break threadDeltas;
              }
          }
      }
  }
  ```

  ```php PHP
  use Anthropic\Beta\Sessions\BetaManagedAgentsDeltaEvent;
  use Anthropic\Beta\Sessions\BetaManagedAgentsDeltaType;
  use Anthropic\Beta\Sessions\Events\ManagedAgentsAgentMessageEvent;
  use Anthropic\Beta\Sessions\Events\ManagedAgentsSessionThreadStatusIdleEvent;
  use Anthropic\Beta\Sessions\Events\ManagedAgentsTextBlock;

  // List the session's threads and pick a child: child threads have a non-null
  // parentThreadID, and the primary thread's parentThreadID is null.
  $childThread = null;
  foreach ($client->beta->sessions->threads->list($session->id)->pagingEachItem() as $thread) {
      if ($thread->parentThreadID !== null) {
          $childThread = $thread;
          break;
      }
  }

  // The child thread's stream takes the same eventDeltas parameter as the
  // session stream.
  $stream = $client->beta->sessions->threads->events->streamStream(
      $childThread->id,
      sessionID: $session->id,
      eventDeltas: [BetaManagedAgentsDeltaType::AGENT_MESSAGE],
  );

  foreach ($stream as $event) {
      switch (true) {
          case $event instanceof BetaManagedAgentsDeltaEvent:
              echo $event->delta->content->text;
              break;
          case $event instanceof ManagedAgentsAgentMessageEvent:
              // The buffered event is the authoritative record; render its content.
              echo "\n";
              foreach ($event->content as $block) {
                  if ($block instanceof ManagedAgentsTextBlock) {
                      echo $block->text;
                  }
              }
              echo "\n";
              break;
          case $event instanceof ManagedAgentsSessionThreadStatusIdleEvent:
              break 2; // Break foreach loop
      }
  }
  $stream->close();
  ```

  ```ruby Ruby
  # List the session's threads and pick a child: child threads have a non-null
  # parent_thread_id, and the primary thread's parent_thread_id is null.
  child_thread = client.beta.sessions.threads.list(session.id).to_enum.find { it.parent_thread_id }

  # The child thread's stream takes the same event_deltas parameter as the
  # session stream.
  stream = client.beta.sessions.threads.events.stream_events(
    child_thread.id,
    session_id: session.id,
    event_deltas: [Anthropic::Beta::BetaManagedAgentsDeltaType::AGENT_MESSAGE]
  )

  stream.each do |event|
    case event
    when Anthropic::Beta::BetaManagedAgentsDeltaEvent
      print event.delta.content.text
    when Anthropic::Beta::Sessions::BetaManagedAgentsAgentMessageEvent
      # The buffered event is the authoritative record; render its content.
      puts
      event.content.each { print it.text }
      puts
    when Anthropic::Beta::Sessions::BetaManagedAgentsSessionThreadStatusIdleEvent
      break
    else
      # ignore other event types
    end
  end
  ```

  ```rust Rust
  use anthropic::types::beta::sessions::{
      BetaManagedAgentsEventDelta as Delta,
      events::BetaManagedAgentsAgentMessageContentBlock as Block,
      threads::BetaManagedAgentsStreamSessionThreadEvents as Event,
  };

  // List the session's threads and pick a child: child threads have a
  // parent_thread_id, and the primary thread's parent_thread_id is None.
  let threads = client.beta().sessions().threads();
  let mut listed = threads.list(&session.id).auto_pager();
  let child_thread = loop {
      match listed.try_next().await? {
          Some(thread) if thread.parent_thread_id.is_some() => break thread,
          Some(_) => {}
          None => anyhow::bail!("The session has no child thread"),
      }
  };

  // The child thread's stream takes the same event_deltas parameter as the
  // session stream.
  let params = EventStreamParams::builder()
      .session_id(&session.id)
      .thread_id(&child_thread.id)
      .add_event_delta(BetaManagedAgentsDeltaType::AgentMessage)
      .build();
  let mut stream = threads.events().stream(params).await?;
  while let Some(event) = stream.try_next().await? {
      match event {
          Event::EventDelta(event) => {
              if let Delta::Content(delta) = event.delta {
                  print!("{}", delta.content.text);
              }
          }
          Event::AgentMessage(event) => {
              // The buffered event is the authoritative record; render its content.
              println!();
              for block in event.content {
                  if let Block::Text(block) = block {
                      print!("{}", block.text);
                  }
              }
              println!();
          }
          Event::SessionThreadStatusIdle(_) => break,
          _ => {}
      }
  }
  ```
</CodeGroup>

The read loop exits on [`session.thread_status_idle`](https://platform.claude.com/docs/en/managed-agents/reference#event-types), the event emitted when the session thread’s turn completes and the thread goes idle.

## Limitations

* **Best effort:** Under load, the server might shed deltas for an event. When it does, you receive a contiguous prefix of the text and then no further deltas for that event. The buffered `agent.message` still arrives complete. Never treat an accumulated preview as final.
* **No replay on reconnect:** Deltas are delivered only to the connection that opted in, while it is open. This applies to the session-level stream and to each session thread stream alike. A connection opened after a model request started receives no deltas for that in-flight event. There is no way to re-request missed deltas.
* **One thread, text only:** Previews cover assistant text on [the thread the connection is reading](https://platform.claude.com/docs/en/managed-agents/event-deltas#preview-session-thread-events). Tool use, tool results, and MCP results are never previewed.
* **Never persisted:** `event_start` and `event_delta` exist only on the live stream. They do not appear in the session’s event history (`GET /v1/sessions/{session_id}/events`) or in any session thread’s event history.

## Troubleshoot previews

| You see | What it means |
| ----- | ----- |
| A stream with buffered events but no `event_start` or `event_delta` | The connection you’re reading didn’t opt in, or the turn never touched the thread you’re streaming. `event_deltas[]` applies per connection, not per session. To find which thread ran, list the session’s threads (`GET /v1/sessions/{session_id}/threads`). |
| A stream that drops during a preview | Deltas are not replayed. Follow the [reconnect procedure](https://platform.claude.com/docs/en/managed-agents/events-and-streaming#reconnect-without-missing-events): reopen the stream and list the event history. The history includes any buffered events emitted while you were disconnected, including the `agent.message` your preview was waiting for. |
| A 404 on the stream URL | The path or an ID is wrong, or the request carries no managed-agents beta header at all. The thread endpoints are beta-gated, so without the header they don’t exist. |
| A 400 naming `event_deltas` | Only `agent.message` and `agent.thinking` are accepted. |

## Next steps

<CardGroup cols={2}>
  <Card title="Session event stream" icon="lightning" href="https://platform.claude.com/docs/en/managed-agents/events-and-streaming">
    Send events, stream responses, and interrupt or redirect your session while it runs.
  </Card>

  <Card title="Multiagent orchestration" icon="stack" href="https://platform.claude.com/docs/en/managed-agents/multiagent-orchestration">
    Coordinate multiple agents within a single session.
  </Card>
</CardGroup>

## Availability

Event deltas are in beta on every model.

### API support

#### Claude API, [Amazon Bedrock](https://platform.claude.com/docs/en/build-with-claude/claude-in-amazon-bedrock), [Claude Platform on AWS](https://platform.claude.com/docs/en/build-with-claude/claude-platform-on-aws), [Claude Models on Google Cloud (Anthropic managed)](https://platform.claude.com/docs/en/build-with-claude/claude-models-on-google-cloud/anthropic-managed)

| API | Status | Models |
| ----- | ----- | ----- |
| [Managed Agents](https://platform.claude.com/docs/en/managed-agents/overview) | Beta | [All models](https://platform.claude.com/docs/en/models/overview) |

### Required beta headers

[Beta headers overview](https://platform.claude.com/docs/en/api/beta-headers)

Beta headers allow you to access experimental features and new model capabilities before they become part of the standard API.

* `managed-agents-2026-04-01`

### Data handling

[Data handling overview](https://platform.claude.com/docs/en/manage-claude/api-and-data-retention#feature-eligibility)

| Item | Zero data retention | HIPAA |
| ----- | ----- | ----- |
| Status | Not eligible | Not eligible |
| Details | Not eligible for ZDR, except for self-hosted Managed Agents under Legacy ZDR. Sessions are stateful resources; transcripts persist until you delete them. [Learn more](https://platform.claude.com/docs/en/managed-agents/self-hosted-data-and-access#how-long-data-is-kept) | Not eligible for HIPAA. Applies to all Managed Agents sub-features. |

Applicable endpoints:

* `/v1/agents`
* `/v1/sessions`
* `/v1/environments`