---
title: Session budgets
url: https://platform.claude.com/docs/en/managed-agents/budgets
description: Cap a session's spend with a hard dollar budget enforced at public list rates.
featureMetadata:
  topic:
    title: Managed Agents
    url: https://platform.claude.com/docs/en/managed-agents/overview
  status: beta
  betaHeader: managed-agents-2026-04-01
  zdr:
    eligibility: not-eligible
    note: Not eligible for ZDR, except for self-hosted Managed Agents under Legacy ZDR. Sessions are stateful resources; transcripts persist until you delete them.
  supportedModels:
    - claude-fable-5-2
    - claude-mythos-5-2
    - claude-fable-5-1
    - claude-mythos-5-1
    - claude-fable-5
    - claude-mythos-5
    - claude-mythos-preview
    - claude-opus-5-6
    - claude-opus-5-5
    - claude-opus-5
    - claude-sonnet-5-6
    - claude-sonnet-5-5
    - claude-sonnet-5
    - claude-haiku-5-5
    - claude-haiku-4-5-20251001
    - claude-opus-4-8
    - claude-opus-4-7
    - claude-opus-4-6
    - claude-sonnet-4-6
    - claude-opus-4-5-20251101
  supportedPlatforms:
    Claude API: beta
    Claude Platform on AWS: beta
    Claude Models on Google Cloud (Anthropic managed): beta
---

A session budget is an optional hard spend ceiling you set when you [create a session](https://platform.claude.com/docs/en/managed-agents/sessions). The platform continuously prices everything the session consumes at public list rates (the session’s **list cost**) and stops issuing new model requests once that cost reaches the budget. The request in flight when the cap is crossed still completes, so the final list cost can land [a fraction past the budget](https://platform.claude.com/docs/en/managed-agents/budgets#when-a-session-reaches-its-budget). A session at its budget pauses and goes [idle](https://platform.claude.com/docs/en/managed-agents/session-operations#session-statuses) rather than terminating; changing or removing the budget resumes the work that the budget paused. Deployments accept the same budget and apply it to each session they start; see [Budgets on deployments](https://platform.claude.com/docs/en/managed-agents/budgets#budgets-on-deployments).

## Set a budget at session creation

Pass the optional `budget` (csharp, go: `Budget`) field when you create the session:

<CodeGroup>
  ```bash cURL
  curl -sS --fail-with-body https://api.anthropic.com/v1/sessions \
    -H "x-api-key: $ANTHROPIC_API_KEY" \
    -H "anthropic-version: 2026-10-21" \
    -H "anthropic-beta: managed-agents-2026-04-01" \
    -H "content-type: application/json" \
    -d '{
      "agent": "'"$AGENT_ID"'",
      "environment_id": "'"$ENVIRONMENT_ID"'",
      "budget": {
        "type": "limit",
        "max_list_cost": {"amount": "125", "currency": "USD"}
      }
    }'
  ```

  ```bash CLI
  # Keep the amount quoted so it is sent as a string, not a number.
  ant beta:sessions create \
    --agent "$AGENT_ID" \
    --environment-id "$ENVIRONMENT_ID" \
    --budget '{type: limit, max_list_cost: {amount: "125", currency: USD}}'
  ```

  ```python Python
  session = client.beta.sessions.create(
      agent=agent.id,
      environment_id=environment.id,
      budget={
          "type": "limit",
          "max_list_cost": {"amount": "125", "currency": "USD"},
      },
  )
  print(session.id, session.budget.max_list_cost.amount)  # sesn_01... 125
  ```

  ```typescript TypeScript
  const session = await client.beta.sessions.create({
    agent: agent.id,
    environment_id: environment.id,
    budget: {
      type: "limit",
      max_list_cost: { amount: "125", currency: "USD" }
    }
  });
  console.log(session.id, session.budget?.max_list_cost.amount); // sesn_01... 125
  ```

  ```csharp C#
  var session = await client.Beta.Sessions.Create(new()
  {
      Agent = agent.ID,
      EnvironmentID = environment.ID,
      Budget = new()
      {
          MaxListCost = new() { Amount = "125", Currency = BetaCurrency.Usd },
      },
  });
  Console.WriteLine($"{session.ID} {session.Budget?.MaxListCost.Amount}");  // sesn_01... 125
  ```

  ```go Go
  session, err := client.Beta.Sessions.New(ctx, anthropic.BetaSessionNewParams{
  	Agent: anthropic.BetaSessionNewParamsAgentUnion{
  		OfString: anthropic.String(agent.ID),
  	},
  	EnvironmentID: environment.ID,
  	Budget: anthropic.BetaManagedAgentsBudgetLimitParam{
  		MaxListCost: anthropic.BetaMonetaryAmountParam{
  			Amount:   "125",
  			Currency: anthropic.BetaCurrencyUsd,
  		},
  	},
  })
  if err != nil {
  	panic(err)
  }
  fmt.Println(session.ID, session.Budget.MaxListCost.Amount) // sesn_01... 125
  ```

  ```java Java
  var session = client.beta().sessions().create(SessionCreateParams.builder()
      .agent(agent.id())
      .environmentId(environment.id())
      .budget(BetaManagedAgentsBudgetLimit.builder()
          .maxListCost(BetaMonetaryAmount.builder()
              .amount("125")
              .currency(BetaCurrency.USD)
              .build())
          .build())
      .build());
  IO.println(session.id() + " " + session.budget().orElseThrow().maxListCost().amount());  // sesn_01... 125
  ```

  ```php PHP
  $session = $client->beta->sessions->create(
      agent: $agent->id,
      environmentID: $environment->id,
      budget: [
          'type' => 'limit',
          'max_list_cost' => ['amount' => '125', 'currency' => 'USD'],
      ],
  );
  echo "{$session->id} {$session->budget->maxListCost->amount}\n"; // sesn_01... 125
  ```

  ```ruby Ruby
  session = client.beta.sessions.create(
    agent: agent.id,
    environment_id: environment.id,
    budget: {
      type: "limit",
      max_list_cost: {amount: "125", currency: "USD"}
    }
  )
  puts "#{session.id} #{session.budget.max_list_cost.amount}" # sesn_01... 125
  ```

  ```rust Rust
  let max_list_cost = BetaMonetaryAmount::builder()
      .amount("125")
      .currency(BetaCurrency::Usd)
      .build();
  let params = SessionCreateParams::builder()
      .agent(&agent.id)
      .environment_id(&environment.id)
      .budget(BetaManagedAgentsBudget::limit(max_list_cost))
      .build();
  let session = client.beta().sessions().create(params).await?;
  if let Some(BetaManagedAgentsBudget::Limit(budget)) = &session.budget {
      println!("{} {}", session.id, budget.max_list_cost.amount); // sesn_01... 125
  }
  ```
</CodeGroup>

The `budget` (csharp, go: `Budget`) object has two fields:

* `type` (csharp, go: `Type`) is always `"limit"`.
* `max_list_cost` (java, php: `maxListCost`; csharp, go: `MaxListCost`) is the cap itself: `amount` (csharp, go: `Amount`) is a whole number of US cents written as a string with no leading zeros (`"125"` is $1.25 USD and `"50"` is 50 cents) and must be greater than zero. Decimal forms such as `"25.00"` are rejected. The amount is a string rather than a number so no float rounding is ever applied to it. `currency` (csharp, go: `Currency`) is an uppercase ISO-4217 currency code; `USD` is the only supported currency.

A budget can only be attached when the session is created. Adding a budget to an existing session that doesn’t have one is rejected with a 400 error. A budgeted session’s cap can be [changed](https://platform.claude.com/docs/en/managed-agents/budgets#change-the-budget) or [removed](https://platform.claude.com/docs/en/managed-agents/budgets#remove-the-budget) at any time.

## How list cost is measured

The platform prices what the session consumes, continuously, at public list rates:

* **Model tokens**, at each served model’s list price
* **Web searches**, at $10 USD per 1,000 searches
* **Session running time**, at $0.08 USD per hour

This running dollar total is the session’s **list cost**, and it is what the budget compares against. List cost is not your contracted price: if your organization has negotiated discounts, the session reaches its cap when the list-price total does, and your billed spend might be lower than the cap.

Enforcement uses the exact, unrounded list cost. The `list_cost` (java, php: `listCost`; csharp, go: `ListCost`) figures reported on the session and its events are whole cents, rounded to the nearest cent, so a reported figure can read up to half a cent either side of the exact amount enforcement uses.

## When a session reaches its budget

The cap is enforced between model requests, not mid-request. Before each model request, the platform checks the session’s consumed list cost, and once that total reaches the cap every thread pauses before its next request. The request that carried the total past the cap was admitted while the session was still under it and runs to completion. As a result, a paused session’s recorded `list_cost` (java, php: `listCost`; csharp, go: `ListCost`) reads at or a fraction past `max_list_cost` (java, php: `maxListCost`; csharp, go: `MaxListCost`). For example, a session capped at `"50"` (50 cents) can pause with a `list_cost` (java, php: `listCost`; csharp, go: `ListCost`) of `"53"`. This is expected, not a billing error. Model spend past the cap is at most the cost of one model request for each thread. The tool calls in that request’s response still run, and their web searches and running time also count toward list cost. Treat the budget as a bound on new work rather than an exact stopping point, and size the cap with that margin in mind.

A session that reaches its budget goes idle with a `stop_reason` (java, php: `stopReason`; csharp, go: `StopReason`) of `budget_reached`; it is not terminated, and its history and sandbox are preserved like any other idle session’s. On the [event stream](https://platform.claude.com/docs/en/managed-agents/events-and-streaming) you’ll see, in order:

1. A `session.thread_status_idle` event with a `stop_reason` (java, php: `stopReason`; csharp, go: `StopReason`) of `budget_reached` as each thread pauses.
2. A [`session.usage`](https://platform.claude.com/docs/en/managed-agents/budgets#monitor-spend) event with the session’s cumulative usage and list cost.
3. A `session.status_idle` event with a `stop_reason` (java, php: `stopReason`; csharp, go: `StopReason`) of `budget_reached`. The usage event always immediately precedes this idle event.

If [workflow runs](https://platform.claude.com/docs/en/managed-agents/workflow-runs#budgets-and-limits) are open, each one that isn’t already idle also gets a `workflow_run.status_idle` event.

A thread whose final request both crosses the cap and completes its turn reports `end_turn` on its own `session.thread_status_idle` event while the session still reports `budget_reached`; treat the session-level `stop_reason` (java, php: `stopReason`; csharp, go: `StopReason`) as the signal that the session paused at its budget.

In a session with [async tools](https://platform.claude.com/docs/en/managed-agents/async-tools), the platform also checks the cap before each tool call. New calls don’t run once the session reaches the cap. Open work, including a call that you allow at the cap, can add to list cost until it ends. An idle event with `requires_action` can come before `budget_reached`. After your confirmation or tool result, the session can go `running` again with no model request before it goes idle with `budget_reached`. See the [budget rules for async tools](https://platform.claude.com/docs/en/managed-agents/async-tools-features#session-budgets).

### Events accepted at the cap

While the session is at or over its budget, it accepts only events that settle work already in progress:

* `user.tool_confirmation`
* `user.tool_result`
* `user.custom_tool_result`
* `user.interrupt`

Any event that would start new work, such as `user.message`, is rejected with a 400 error naming this list. Settled results are recorded without triggering a new model request; the session stays paused at its budget.

A `user.interrupt` sent while the session is paused at its budget (all threads paused at the cap) is accepted, and it does not appear in the event list. It stops no thread, because every thread is already paused. Change or remove the budget to continue.

If the session has open workflow runs, the interrupt can pause them, as an interrupt at any other time can. A run that an interrupt paused doesn’t resume when you change or remove the budget. To continue it, change or remove the budget, then send a `user.message` asking the agent to continue its runs. See [Interrupt a session with runs open](https://platform.claude.com/docs/en/managed-agents/workflow-runs#interrupt-a-session-with-runs-open).

## Resume a session at its budget

Change or remove the budget with a session update. An accepted update automatically resumes the work that the budget paused; no further client action is needed.

Each [workflow run](https://platform.claude.com/docs/en/managed-agents/workflow-runs#budgets-and-limits) that the budget paused also gets a `workflow_run.status_running` event. A run that an interrupt paused, even an interrupt sent while the session was at its budget, stays paused and gets no `workflow_run.status_running` event from the update. To continue it, send a `user.message` asking the agent to continue its runs. See [Interrupt a session with runs open](https://platform.claude.com/docs/en/managed-agents/workflow-runs#interrupt-a-session-with-runs-open).

### Change the budget

Update the session with a new `max_list_cost` (java, php: `maxListCost`; csharp, go: `MaxListCost`). The new value can be higher or lower than the current cap, but it must be strictly greater than the session’s consumed list cost; otherwise the update is rejected with a 400 error: `budget.max_list_cost must be greater than the session's consumed list cost`. Because the consumed cost usually sits [a fraction past the old cap](https://platform.claude.com/docs/en/managed-agents/budgets#when-a-session-reaches-its-budget) when the session pauses, base the new value on the session’s reported `usage.list_cost` (java, php: `usage.listCost`; csharp, go: `Usage.ListCost`), not on the old `max_list_cost` (java, php: `maxListCost`; csharp, go: `MaxListCost`). Set it a cent or more above that figure: the reported value is rounded and can sit a fraction below the exact consumed cost the check uses.

<CodeGroup>
  ```bash cURL
  curl -sS --fail-with-body "https://api.anthropic.com/v1/sessions/$SESSION_ID" \
    -H "x-api-key: $ANTHROPIC_API_KEY" \
    -H "anthropic-version: 2026-10-21" \
    -H "anthropic-beta: managed-agents-2026-04-01" \
    -H "content-type: application/json" \
    -d '{
      "budget": {
        "type": "limit",
        "max_list_cost": {"amount": "500", "currency": "USD"}
      }
    }'
  ```

  ```bash CLI
  ant beta:sessions update \
    --session-id "$SESSION_ID" \
    --budget '{type: limit, max_list_cost: {amount: "500", currency: USD}}'
  ```

  ```python Python
  updated_session = client.beta.sessions.update(
      session.id,
      budget={
          "type": "limit",
          "max_list_cost": {"amount": "500", "currency": "USD"},
      },
  )
  print(updated_session.budget.max_list_cost.amount)  # 500
  ```

  ```typescript TypeScript
  const updatedSession = await client.beta.sessions.update(session.id, {
    budget: {
      type: "limit",
      max_list_cost: { amount: "500", currency: "USD" }
    }
  });
  console.log(updatedSession.budget?.max_list_cost.amount); // 500
  ```

  ```csharp C#
  var updatedSession = await client.Beta.Sessions.Update(session.ID, new()
  {
      Budget = new()
      {
          MaxListCost = new() { Amount = "500", Currency = BetaCurrency.Usd },
      },
  });
  Console.WriteLine(updatedSession.Budget?.MaxListCost.Amount);  // 500
  ```

  ```go Go
  updatedSession, err := client.Beta.Sessions.Update(ctx, session.ID, anthropic.BetaSessionUpdateParams{
  	Budget: anthropic.BetaManagedAgentsBudgetLimitParam{
  		MaxListCost: anthropic.BetaMonetaryAmountParam{
  			Amount:   "500",
  			Currency: anthropic.BetaCurrencyUsd,
  		},
  	},
  })
  if err != nil {
  	panic(err)
  }
  fmt.Println(updatedSession.Budget.MaxListCost.Amount) // 500
  ```

  ```java Java
  var updatedSession = client.beta().sessions().update(session.id(), SessionUpdateParams.builder()
      .budget(BetaManagedAgentsBudgetLimit.builder()
          .maxListCost(BetaMonetaryAmount.builder()
              .amount("500")
              .currency(BetaCurrency.USD)
              .build())
          .build())
      .build());
  IO.println(updatedSession.budget().orElseThrow().maxListCost().amount());  // 500
  ```

  ```php PHP
  $updatedSession = $client->beta->sessions->update(
      $session->id,
      budget: [
          'type' => 'limit',
          'max_list_cost' => ['amount' => '500', 'currency' => 'USD'],
      ],
  );
  echo "{$updatedSession->budget->maxListCost->amount}\n"; // 500
  ```

  ```ruby Ruby
  updated_session = client.beta.sessions.update(
    session.id,
    budget: {
      type: "limit",
      max_list_cost: {amount: "500", currency: "USD"}
    }
  )
  puts updated_session.budget.max_list_cost.amount # 500
  ```

  ```rust Rust
  let max_list_cost = BetaMonetaryAmount::builder()
      .amount("500")
      .currency(BetaCurrency::Usd)
      .build();
  let params = SessionUpdateParams::new(&session.id)
      .budget(BetaManagedAgentsBudget::limit(max_list_cost));
  let updated_session = client.beta().sessions().update(params).await?;
  if let Some(BetaManagedAgentsBudget::Limit(budget)) = &updated_session.budget {
      println!("{}", budget.max_list_cost.amount); // 500
  }
  ```
</CodeGroup>

### Remove the budget

Pass `"budget": null` (python: `budget=None`; typescript: `budget: null`; ruby: `budget: nil`; go: `Budget: param.NullStruct[anthropic.BetaManagedAgentsBudgetLimitParam]()`; java: `.budget(Optional.empty())`; csharp: `Budget = null`; php: `requestOptions: ['extraBodyParams' => ['budget' => null]]`; cli: `--budget null`; rust: `.budget(Nullable::Null)`) to remove the cap entirely. The work that the budget paused resumes, and the resulting `session.updated` event carries `budget` (csharp, go: `Budget`) set to `null`.

<CodeGroup>
  ```bash cURL
  curl -sS --fail-with-body "https://api.anthropic.com/v1/sessions/$SESSION_ID" \
    -H "x-api-key: $ANTHROPIC_API_KEY" \
    -H "anthropic-version: 2026-10-21" \
    -H "anthropic-beta: managed-agents-2026-04-01" \
    -H "content-type: application/json" \
    -d '{"budget": null}'
  ```

  ```bash CLI
  ant beta:sessions update --session-id "$SESSION_ID" --budget null
  ```

  ```python Python
  unbudgeted_session = client.beta.sessions.update(session.id, budget=None)
  print(unbudgeted_session.budget)  # None
  ```

  ```typescript TypeScript
  const unbudgetedSession = await client.beta.sessions.update(session.id, { budget: null });
  console.log(unbudgetedSession.budget); // null
  ```

  ```csharp C#
  // Assigning null sends an explicit null; leaving Budget unset would omit the field.
  var unbudgetedSession = await client.Beta.Sessions.Update(session.ID, new() { Budget = null });
  Console.WriteLine(unbudgetedSession.Budget is null);  // True: the session no longer has a budget
  ```

  ```go Go
  // A zero-value Budget is omitted from the request; param.NullStruct (from
  // github.com/anthropics/anthropic-sdk-go/v2/packages/param) sends an explicit null.
  unbudgetedSession, err := client.Beta.Sessions.Update(ctx, session.ID, anthropic.BetaSessionUpdateParams{
  	Budget: param.NullStruct[anthropic.BetaManagedAgentsBudgetLimitParam](),
  })
  if err != nil {
  	panic(err)
  }
  fmt.Println(unbudgetedSession.JSON.Budget.Valid()) // false: the session no longer has a budget
  ```

  ```java Java
  // An empty Optional sends an explicit null; leaving budget unset would omit the field.
  var unbudgetedSession = client.beta().sessions().update(session.id(), SessionUpdateParams.builder()
      .budget(Optional.empty())
      .build());
  IO.println(unbudgetedSession.budget().isPresent());  // false: the session no longer has a budget
  ```

  ```php PHP
  // update(budget: null) omits the field, so send the explicit null as an extra body parameter.
  $unbudgetedSession = $client->beta->sessions->update(
      $session->id,
      requestOptions: ['extraBodyParams' => ['budget' => null]],
  );
  echo json_encode($unbudgetedSession->budget), "\n"; // null
  ```

  ```ruby Ruby
  unbudgeted_session = client.beta.sessions.update(session.id, budget: nil)
  p unbudgeted_session.budget # nil
  ```

  ```rust Rust
  let params = SessionUpdateParams::new(&session.id).budget(Nullable::Null);
  let unbudgeted_session = client.beta().sessions().update(params).await?;
  println!("{:?}", unbudgeted_session.budget); // None
  ```
</CodeGroup>

<Warning>
  Removing a session’s budget is one-way: a session whose budget has been removed cannot be given a new one. To keep a cap on the session, change the budget instead.
</Warning>

## Monitor spend

The session object carries its `budget` (csharp, go: `Budget`) and a `usage` (csharp, go: `Usage`) object with the tracked spend: `usage.list_cost` (java, php: `usage.listCost`; csharp, go: `Usage.ListCost`) is the session’s consumed list cost, and `usage.active_seconds` (java, php: `usage.activeSeconds`; csharp, go: `Usage.ActiveSeconds`) is the running time its runtime cost is priced on. On a session paused at `budget_reached`, expect `usage.list_cost` (java, php: `usage.listCost`; csharp, go: `Usage.ListCost`) to read at or a fraction past `max_list_cost` (java, php: `maxListCost`; csharp, go: `MaxListCost`): the [request that crossed the cap](https://platform.claude.com/docs/en/managed-agents/budgets#when-a-session-reaches-its-budget) completed before the pause. Session-level `active_seconds` (java, php: `activeSeconds`; csharp, go: `ActiveSeconds`) counts overlapping activity from concurrent threads once. Thread retrieval responses carry the same two fields on the thread’s own `usage` (csharp, go: `Usage`), priced for each thread. Per-thread figures are rounded independently and exclude the session’s running-time cost, so they don’t sum exactly to the session’s `list_cost` (java, php: `listCost`; csharp, go: `ListCost`); the session figure is the one the budget is enforced against.

The `session.usage` event is a snapshot of the session’s cumulative usage and tracked list cost. It carries the session’s token totals, `list_cost` (java, php: `listCost`; csharp, go: `ListCost`), `active_seconds` (java, php: `activeSeconds`; csharp, go: `ActiveSeconds`), `server_tool_use` (java, php: `serverToolUse`; csharp, go: `ServerToolUse`) request counts (`web_search_requests` (java, php: `webSearchRequests`; csharp, go: `WebSearchRequests`), priced into list cost per request, and `web_fetch_requests` (java, php: `webFetchRequests`; csharp, go: `WebFetchRequests`), which reads `0` because web fetch requests carry no per-request charge and aren’t metered), and the session’s `budget` (csharp, go: `Budget`) if the session has one. It appears in the events list and the session stream. The session emits one immediately before it goes idle, whatever the stop reason, so a session that reaches its budget always emits one immediately before the budget-reached idle event.

To read usage from the stream and the session object, see [Track usage](https://platform.claude.com/docs/en/managed-agents/session-observability#track-usage).

## Budgets in multiagent sessions

A [multiagent](https://platform.claude.com/docs/en/managed-agents/multiagent-orchestration) session has a single budget shared across all of its threads; there are no per-thread caps. Each thread’s consumption is priced at its own served model, and threads pause independently as the shared cap is reached. [Advisor](https://platform.claude.com/docs/en/managed-agents/multiagent-orchestration#give-the-session-an-advisor) consultations count against the same budget, priced at the advisor model’s rates. One thread can pause at `budget_reached` while another completes its in-flight request.

A pending ask outranks the cap: a session with one thread waiting on `requires_action` and another paused at `budget_reached` reports `requires_action` at the session level. The pending request still needs an answer, and answering it is a [settle event](https://platform.claude.com/docs/en/managed-agents/budgets#events-accepted-at-the-cap) the budget doesn’t block.

## Budgets on deployments

A [deployment](https://platform.claude.com/docs/en/managed-agents/scheduled-deployments) accepts the same `budget` object when you create or update it:

```json
{
  "budget": {
    "type": "limit",
    "max_list_cost": { "amount": "2000", "currency": "USD" }
  }
}
```

The cap is copied onto each session the deployment starts, so it bounds each run separately rather than the deployment’s cumulative spend. Changing the deployment’s budget applies to sessions the deployment starts afterward, not to sessions already running. Unlike a session, a deployment’s budget can be cleared with `"budget": null` (python: `budget=None`; typescript: `budget: null`; ruby: `budget: nil`; go: `Budget: param.NullStruct[anthropic.BetaManagedAgentsBudgetLimitParam]()`; java: `.budget(Optional.empty())`; csharp: `Budget = null`; php: `requestOptions: ['extraBodyParams' => ['budget' => null]]`; cli: `--budget null`; rust: `.budget(Nullable::Null)`) and set again later. See [Set a budget on each run](https://platform.claude.com/docs/en/managed-agents/scheduled-deployments#set-a-budget-on-each-run).

## Models without a list price

A budget can only track consumption the platform can price. Creating a budgeted session is rejected with a 400 error if any of the following uses a model with no public list price:

* The session’s agent
* Any agent listed in the `predefined_agents` (java, php: `predefinedAgents`; csharp, go: `PredefinedAgents`) list of `subagents` (csharp, go: `Subagents`) or `workflows` (csharp, go: `Workflows`)
* The advisor set in the agent’s [multiagent configuration](https://platform.claude.com/docs/en/managed-agents/multiagent-orchestration)

The error states that no list price is available for the model.

If a budgeted session’s usage comes to include a model with no list price, the budget can no longer measure the session’s spend: the session can pause with a `stop_reason` (java, php: `stopReason`; csharp, go: `StopReason`) of `budget_reached`, and changing the budget is rejected. Remove the budget to resume the session.

## Error reference

Budget-related requests are rejected in the following cases:

| Condition | Status |
| ----- | ----- |
| A work-starting event (for example, `user.message`) is sent while the session is at or over its budget; the error names the [accepted settle events](https://platform.claude.com/docs/en/managed-agents/budgets#events-accepted-at-the-cap) | 400 |
| The budget is set to a value at or below the session’s consumed list cost | 400 |
| A budget is added to a session created without one, or re-added after removal | 400 |
| `amount` (csharp, go: `Amount`) is not a whole number of cents (for example, `"25.00"`), is zero or negative, or `currency` (csharp, go: `Currency`) is not `USD` | 400 |
| A budgeted create references a model with [no public list price](https://platform.claude.com/docs/en/managed-agents/budgets#models-without-a-list-price) | 400 |

<Note>
  Session budgets are hard caps in US dollars (written in cents) on a single session, enforced by the platform. They are distinct from the Messages API’s [task budgets](https://platform.claude.com/docs/en/build-with-claude/task-budgets), which are advisory, token-denominated budgets the model uses to self-regulate within one agentic loop.
</Note>

## Availability

Session budgets are in beta on every model.

### API support

* **[Messages API](https://platform.claude.com/docs/en/build-with-claude/working-with-messages)**: Not available. Use [Task budgets](https://platform.claude.com/docs/en/build-with-claude/task-budgets) instead.

#### Claude API, [Claude Platform on AWS](https://platform.claude.com/docs/en/build-with-claude/claude-platform-on-aws), [Claude Models on Google Cloud (Anthropic managed)](https://platform.claude.com/docs/en/build-with-claude/claude-models-on-google-cloud/anthropic-managed)

| API | Status | Models |
| ----- | ----- | ----- |
| [Managed Agents](https://platform.claude.com/docs/en/managed-agents/overview) | Beta | [All models](https://platform.claude.com/docs/en/models/overview) |

### Required beta headers

[Beta headers overview](https://platform.claude.com/docs/en/api/beta-headers)

Beta headers allow you to access experimental features and new model capabilities before they become part of the standard API.

* `managed-agents-2026-04-01`

### Data handling

[Data handling overview](https://platform.claude.com/docs/en/manage-claude/api-and-data-retention#feature-eligibility)

| Item | Zero data retention | HIPAA |
| ----- | ----- | ----- |
| Status | Not eligible | Not eligible |
| Details | Not eligible for ZDR, except for self-hosted Managed Agents under Legacy ZDR. Sessions are stateful resources; transcripts persist until you delete them. [Learn more](https://platform.claude.com/docs/en/managed-agents/self-hosted-data-and-access#how-long-data-is-kept) | Not eligible for HIPAA. Applies to all Managed Agents sub-features. |

Applicable endpoints:

* `/v1/agents`
* `/v1/sessions`
* `/v1/environments`