---
title: Session event stream
url: https://platform.claude.com/docs/en/managed-agents/events-and-streaming
description: Send events, stream responses, and interrupt or redirect your session while it runs.
featureMetadata:
  topic:
    title: Managed Agents
    url: https://platform.claude.com/docs/en/managed-agents/overview
  status: beta
  betaHeader: managed-agents-2026-04-01
  zdr:
    eligibility: not-eligible
    note: Not eligible for ZDR, except for self-hosted Managed Agents under Legacy ZDR. Sessions are stateful resources; transcripts persist until you delete them.
  supportedModels:
    - claude-fable-5-2
    - claude-mythos-5-2
    - claude-fable-5-1
    - claude-mythos-5-1
    - claude-fable-5
    - claude-mythos-5
    - claude-mythos-preview
    - claude-opus-5-6
    - claude-opus-5-5
    - claude-opus-5
    - claude-sonnet-5-6
    - claude-sonnet-5-5
    - claude-sonnet-5
    - claude-haiku-5-5
    - claude-haiku-4-5-20251001
    - claude-opus-4-8
    - claude-opus-4-7
    - claude-opus-4-6
    - claude-sonnet-4-6
    - claude-opus-4-5-20251101
  supportedPlatforms:
    Claude API: beta
    Amazon Bedrock: beta
    Claude Platform on AWS: beta
    Claude Models on Google Cloud (Anthropic managed): beta
---

Communication with Claude Managed Agents is event-based. You open a stream to follow a session, send events to direct it, and answer it when it pauses for input.

## Event types

Events flow in two directions: you send events to the agent, and the session sends events back to you.

* **Events you send:** `user.*` events start a session and steer it as it progresses. [`system.message`](https://platform.claude.com/docs/en/managed-agents/events-and-streaming#send-system-messages) events append system-level context.
* **Events you receive:** Session events, span events, and agent events report the session’s state and the agent’s progress.

These event type strings follow a `{domain}.{action}` naming convention. See [Event types](https://platform.claude.com/docs/en/managed-agents/reference#event-types) in the reference for the full catalog.

[Webhook event types](https://platform.claude.com/docs/en/managed-agents/webhooks#supported-event-types) are separate, and some of their names differ from the stream’s. For example, webhooks use `session.status_idled` rather than `session.status_idle`.

## Stream events

Stream events from the session to receive real-time updates as the agent works. A stream delivers only the events emitted after it opens, so open the stream before you send events to avoid a race condition.

<CodeGroup>
  ```bash cURL
  # Open the stream before you send the first event: only later events are delivered.
  curl --fail-with-body -sS -N \
    "https://api.anthropic.com/v1/sessions/$SESSION_ID/events/stream?beta=true" \
    -H "x-api-key: $ANTHROPIC_API_KEY" \
    -H "anthropic-version: 2026-10-21" \
    -H "anthropic-beta: managed-agents-2026-04-01" \
    -H "accept: text/event-stream"
  ```

  ```bash CLI
  # Open the stream before you send the first event: only later events are delivered.
  ant beta:sessions:events stream --session-id "$SESSION_ID"
  ```

  ```python Python
  # Open the stream first, then send the user message
  with client.beta.sessions.events.stream(session.id) as stream:
      client.beta.sessions.events.send(
          session.id,
          events=[
              {
                  "type": "user.message",
                  "content": [{"type": "text", "text": "Summarize the repo README"}],
              },
          ],
      )

      for event in stream:
          match event.type:
              case "agent.message":
                  for block in event.content:
                      if block.type == "text":
                          print(block.text, end="")
              case "session.status_idle":
                  break
              case "session.error":
                  error_message = event.error.message if event.error else "unknown"
                  print(f"\n[Error: {error_message}]")
                  break
  ```

  ```typescript TypeScript
  // Open the stream first, then send the user message
  const stream = await client.beta.sessions.events.stream(session.id);
  await client.beta.sessions.events.send(session.id, {
    events: [
      {
        type: "user.message",
        content: [{ type: "text", text: "Summarize the repo README" }]
      }
    ]
  });

  events: for await (const event of stream) {
    switch (event.type) {
      case "agent.message":
        for (const block of event.content) {
          if (block.type === "text") {
            process.stdout.write(block.text);
          }
        }
        break;
      case "session.status_idle":
        break events;
      case "session.error":
        console.log(`\n[Error: ${event.error?.message ?? "unknown"}]`);
        break events;
    }
  }
  ```

  ```csharp C#
  // Open the stream first, then send the user message
  using var stream = await client.Beta.Sessions.Events.WithRawResponse.StreamStreaming(session.ID);
  await client.Beta.Sessions.Events.Send(session.ID, new()
  {
      Events =
      [
          new BetaManagedAgentsUserMessageEventParams
          {
              Content = [new BetaManagedAgentsTextBlock { Text = "Summarize the repo README" }],
          },
      ],
  });

  await foreach (var streamEvent in stream.Enumerate())
  {
      if (streamEvent.Value is BetaManagedAgentsAgentMessageEvent message)
      {
          foreach (var block in message.Content)
          {
              if (block.Value is BetaManagedAgentsTextBlock textBlock)
              {
                  Console.Write(textBlock.Text);
              }
          }
      }
      else if (streamEvent.Value is BetaManagedAgentsSessionStatusIdleEvent)
      {
          break;
      }
      else if (streamEvent.Value is BetaManagedAgentsSessionErrorEvent error)
      {
          Console.WriteLine($"\n[Error: {error.Error?.Message ?? "unknown"}]");
          break;
      }
  }
  ```

  ```go Go
  	// Open the stream first, then send the user message
  	stream := client.Beta.Sessions.Events.StreamEvents(ctx, session.ID, anthropic.BetaSessionEventStreamParams{})
  	defer stream.Close()

  	if _, err := client.Beta.Sessions.Events.Send(ctx, session.ID, anthropic.BetaSessionEventSendParams{
  		Events: []anthropic.BetaManagedAgentsEventParamsUnion{{
  			OfUserMessage: &anthropic.BetaManagedAgentsUserMessageEventParams{
  				Content: []anthropic.BetaManagedAgentsUserMessageEventParamsContentUnion{{
  					OfText: &anthropic.BetaManagedAgentsTextBlockParam{
  						Text: "Summarize the repo README",
  					},
  				}},
  			},
  		}},
  	}); err != nil {
  		panic(err)
  	}

  events:
  	for stream.Next() {
  		switch event := stream.Current().AsAny().(type) {
  		case anthropic.BetaManagedAgentsAgentMessageEvent:
  			// concrete-typed list: BetaManagedAgentsTextBlock
  			for _, block := range event.Content {
  				fmt.Print(block.Text)
  			}
  		case anthropic.BetaManagedAgentsSessionStatusIdleEvent:
  			break events
  		case anthropic.BetaManagedAgentsSessionErrorEvent:
  			fmt.Printf("\n[Error: %s]\n", cmp.Or(event.Error.Message, "unknown"))
  			break events
  		}
  	}
  	if err := stream.Err(); err != nil {
  		panic(err)
  	}
  ```

  ```java Java
  // Open the stream first, then send the user message
  try (var stream = client.beta().sessions().events().streamStreaming(session.id())) {
      client.beta().sessions().events().send(
          session.id(),
          EventSendParams.builder()
              .addEvent(BetaManagedAgentsUserMessageEventParams.builder()
                  .addTextContent("Summarize the repo README")
                  .build())
              .build()
      );

      events:
      for (var event : stream) {
          switch (event.type().value()) {
              case AGENT_MESSAGE -> event.asAgentMessage().content().forEach(block -> block.text().ifPresent(textBlock -> IO.print(textBlock.text())));
              case SESSION_STATUS_IDLE -> {
                  break events;
              }
              case SESSION_ERROR -> {
                  IO.println("\n[Error: " + event.asSessionError().error().message() + "]");
                  break events;
              }
          }
      }
  }
  ```

  ```php PHP
  use Anthropic\Beta\Sessions\Events\ManagedAgentsAgentMessageEvent;
  use Anthropic\Beta\Sessions\Events\ManagedAgentsSessionErrorEvent;
  use Anthropic\Beta\Sessions\Events\ManagedAgentsTextBlock;

  // Open the stream first, then send the user message
  $stream = $client->beta->sessions->events->streamStream($session->id);
  $client->beta->sessions->events->send(
      $session->id,
      events: [
          [
              'type' => 'user.message',
              'content' => [['type' => 'text', 'text' => 'Summarize the repo README']],
          ],
      ],
  );

  foreach ($stream as $event) {
      match (true) {
          $event instanceof ManagedAgentsAgentMessageEvent => array_walk(
              $event->content,
              static fn ($block) => $block instanceof ManagedAgentsTextBlock ? print($block->text) : null,
          ),
          $event instanceof ManagedAgentsSessionErrorEvent => printf("\n[Error: %s]", $event->error?->message ?? 'unknown'),
          default => null,
      };
      if ($event->type === 'session.status_idle' || $event->type === 'session.error') {
          break;
      }
  }
  $stream->close();
  ```

  ```ruby Ruby
  # Open the stream first, then send the user message
  stream = client.beta.sessions.events.stream_events(session.id)

  client.beta.sessions.events.send_(
    session.id,
    events: [{
      type: "user.message",
      content: [{type: "text", text: "Summarize the repo README"}]
    }]
  )

  stream.each do |event|
    case event
    when Anthropic::Beta::Sessions::BetaManagedAgentsAgentMessageEvent
      event.content.each { print it.text }
    when Anthropic::Beta::Sessions::BetaManagedAgentsSessionStatusIdleEvent
      break
    when Anthropic::Beta::Sessions::BetaManagedAgentsSessionErrorEvent
      puts "\n[Error: #{event.error&.message || "unknown"}]"
      break
    else
      # ignore other event types
    end
  end
  ```

  ```rust Rust
  use anthropic::types::beta::sessions::events::{
      BetaManagedAgentsAgentMessageContentBlock as Block,
      BetaManagedAgentsStreamSessionEvents as Event,
  };

  // Open the stream first, then send the user message
  let events = client.beta().sessions().events();
  let mut stream = events.stream(&session.id).await?;

  let message = BetaManagedAgentsEventParams::user_message("Summarize the repo README");
  let params = EventSendParams::builder()
      .session_id(&session.id)
      .events([message])
      .build();
  events.send(params).await?;

  while let Some(event) = stream.try_next().await? {
      match event {
          Event::AgentMessage(event) => {
              for block in event.content {
                  if let Block::Text(block) = block {
                      print!("{}", block.text);
                  }
              }
          }
          Event::SessionStatusIdle(_) => break,
          Event::SessionError(event) => {
              println!("\n[Error: {}]", event.error.message().unwrap_or("unknown"));
              break;
          }
          _ => {}
      }
  }
  ```
</CodeGroup>

The session reports errors through the `session.error` event. See [Event types](https://platform.claude.com/docs/en/managed-agents/reference#event-types) for its fields.

The agent’s response text arrives as buffered `agent.message` events, each emitted only after the model request that produced it completes. To render the text while the model is still generating it, see [Preview responses with event deltas](https://platform.claude.com/docs/en/managed-agents/event-deltas).

### Reconnect without missing events

To reconnect to an existing session without missing events, combine a new stream with the event history:

1. Open a new stream.
2. [List the full event history](https://platform.claude.com/docs/en/managed-agents/events-and-streaming#list-past-events) to seed a set of seen event IDs.
3. Tail the live stream, skipping any events already returned by the history list.

In a session with [async tools](https://platform.claude.com/docs/en/managed-agents/async-tools), also answer the calls in the history that still wait for your answer. See [how to reconnect with async tools](https://platform.claude.com/docs/en/managed-agents/async-tools-manage#reconnect-to-a-session).

<CodeGroup exclude="shell:cURL, shell:CLI">
  <CodeGroupItem language="cURL">
    This workflow needs more logic than a single shell command. Use the [Anthropic SDK](https://platform.claude.com/docs/en/cli-sdks-libraries/overview) to run it.
  </CodeGroupItem>

  <CodeGroupItem language="CLI">
    This workflow needs more logic than a single shell command. Use the [Anthropic SDK](https://platform.claude.com/docs/en/cli-sdks-libraries/overview) to run it.
  </CodeGroupItem>

  ```python Python
  with client.beta.sessions.events.stream(session.id) as stream:
      # Stream is open and buffering. List history before tailing live.
      history = client.beta.sessions.events.list(session.id)
      seen_event_ids = {past_event.id for past_event in history}

      # Tail live events, skipping anything already seen
      for event in stream:
          if event.type == "event_start" or event.type == "event_delta":
              # Delta previews aren't enabled on this connection.
              continue
          if event.id in seen_event_ids:
              continue
          seen_event_ids.add(event.id)
          match event.type:
              case "agent.message":
                  for block in event.content:
                      if block.type == "text":
                          print(block.text, end="")
              case "session.status_idle":
                  break
  ```

  ```typescript TypeScript
  const seenEventIds = new Set<string>();
  const stream = await client.beta.sessions.events.stream(session.id);

  // Stream is open and buffering. List history before tailing live.
  for await (const event of client.beta.sessions.events.list(session.id)) {
    seenEventIds.add(event.id);
  }

  // Tail live events, skipping anything already seen
  tail: for await (const event of stream) {
    // Preview events (event_start/event_delta) carry no top-level `id`
    if (event.type === "event_start" || event.type === "event_delta") {
      continue;
    }
    if (seenEventIds.has(event.id)) {
      continue;
    }
    seenEventIds.add(event.id);
    switch (event.type) {
      case "agent.message":
        for (const block of event.content) {
          if (block.type === "text") {
            process.stdout.write(block.text);
          }
        }
        break;
      case "session.status_idle":
        break tail;
    }
  }
  ```

  ```csharp C#
  using var stream = await client.Beta.Sessions.Events.WithRawResponse.StreamStreaming(session.ID);

  // Stream is open and buffering. List history before tailing live.
  HashSet<string> seenEventIds = [];
  var history = await client.Beta.Sessions.Events.List(session.ID);
  await foreach (var pastEvent in history.Paginate())
  {
      seenEventIds.Add(pastEvent.ID);
  }

  // Tail live events, skipping anything already seen
  await foreach (var streamEvent in stream.Enumerate())
  {
      if (!seenEventIds.Add(streamEvent.ID))
      {
          continue;
      }
      if (streamEvent.Value is BetaManagedAgentsAgentMessageEvent message)
      {
          foreach (var block in message.Content)
          {
              if (block.Value is BetaManagedAgentsTextBlock textBlock)
              {
                  Console.Write(textBlock.Text);
              }
          }
      }
      else if (streamEvent.Value is BetaManagedAgentsSessionStatusIdleEvent)
      {
          break;
      }
  }
  ```

  ```go Go
  	stream := client.Beta.Sessions.Events.StreamEvents(ctx, session.ID, anthropic.BetaSessionEventStreamParams{})
  	defer stream.Close()

  	// Stream is open and buffering. List history before tailing live.
  	seenEventIDs := map[string]struct{}{}
  	history := client.Beta.Sessions.Events.ListAutoPaging(ctx, session.ID, anthropic.BetaSessionEventListParams{})
  	for history.Next() {
  		seenEventIDs[history.Current().ID] = struct{}{}
  	}
  	if err := history.Err(); err != nil {
  		panic(err)
  	}

  	// Tail live events, skipping anything already seen
  tail:
  	for stream.Next() {
  		event := stream.Current()
  		if _, seen := seenEventIDs[event.ID]; seen {
  			continue
  		}
  		seenEventIDs[event.ID] = struct{}{}
  		switch event := event.AsAny().(type) {
  		case anthropic.BetaManagedAgentsAgentMessageEvent:
  			// concrete-typed list: BetaManagedAgentsTextBlock
  			for _, block := range event.Content {
  				fmt.Print(block.Text)
  			}
  		case anthropic.BetaManagedAgentsSessionStatusIdleEvent:
  			break tail
  		}
  	}
  	if err := stream.Err(); err != nil {
  		panic(err)
  	}
  ```

  ```java Java
  try (var stream = client.beta().sessions().events().streamStreaming(session.id())) {
      // Stream is open and buffering. List history before tailing live.
      var seenEventIds = new HashSet<String>();
      for (var pastEvent : client.beta().sessions().events().list(session.id()).autoPager()) {
          seenEventIds.add(pastEvent.id());
      }

      // Tail live events; Set.add returns false for already-seen IDs, skipping the replay.
      stream.stream()
          .filter(event -> event.id().map(seenEventIds::add).orElse(true))
          .takeWhile(event -> !event.isSessionStatusIdle())
          .filter(BetaManagedAgentsStreamSessionEvents::isAgentMessage)
          .forEach(event -> event.asAgentMessage().content()
              .forEach(block -> block.text().ifPresent(textBlock -> IO.print(textBlock.text()))));
  }
  ```

  ```php PHP
  use Anthropic\Beta\Sessions\Events\ManagedAgentsAgentMessageEvent;
  use Anthropic\Beta\Sessions\Events\ManagedAgentsTextBlock;

  $stream = $client->beta->sessions->events->streamStream($session->id);

  // Stream is open and buffering. List history before tailing live.
  $seenEventIds = [];
  foreach ($client->beta->sessions->events->list($session->id)->pagingEachItem() as $event) {
      $seenEventIds[$event->id] = true;
  }

  // Tail live events, skipping anything already seen
  foreach ($stream as $event) {
      if (isset($seenEventIds[$event->id])) {
          continue;
      }
      $seenEventIds[$event->id] = true;
      match (true) {
          $event instanceof ManagedAgentsAgentMessageEvent => array_walk(
              $event->content,
              static fn ($block) => $block instanceof ManagedAgentsTextBlock ? print($block->text) : null,
          ),
          default => null,
      };
      if ($event->type === 'session.status_idle') {
          break;
      }
  }
  $stream->close();
  ```

  ```ruby Ruby
  stream = client.beta.sessions.events.stream_events(session.id)

  # Stream is open and buffering. List history before tailing live.
  seen_event_ids = Set.new
  client.beta.sessions.events.list(session.id).auto_paging_each { seen_event_ids << it.id }

  # Tail live events, skipping anything already seen (Set#add? returns nil for duplicates)
  stream.each do |event|
    next unless seen_event_ids.add?(event.id)
    case event
    when Anthropic::Beta::Sessions::BetaManagedAgentsAgentMessageEvent
      event.content.each { print it.text }
    when Anthropic::Beta::Sessions::BetaManagedAgentsSessionStatusIdleEvent
      break
    else
      # ignore other event types
    end
  end
  ```

  ```rust Rust
  use anthropic::types::beta::sessions::events::{
      BetaManagedAgentsAgentMessageContentBlock as Block,
      BetaManagedAgentsStreamSessionEvents as Event,
  };

  let events = client.beta().sessions().events();
  let mut stream = events.stream(&session.id).await?;

  // Stream is open and buffering. List history before tailing live.
  let mut seen_event_ids = HashSet::new();
  let mut history = events.list(&session.id).auto_pager();
  while let Some(past_event) = history.try_next().await? {
      seen_event_ids.extend(past_event.id().map(str::to_owned));
  }

  // Tail live events, skipping anything already seen
  while let Some(event) = stream.try_next().await? {
      if let Some(id) = event.id()
          && !seen_event_ids.insert(id.to_owned())
      {
          continue;
      }
      match event {
          Event::AgentMessage(event) => {
              for block in event.content {
                  if let Block::Text(block) = block {
                      print!("{}", block.text);
                  }
              }
          }
          Event::SessionStatusIdle(_) => break,
          _ => {}
      }
  }
  ```
</CodeGroup>

## Send events

Send a `user.message` event to start or continue the agent’s work:

<CodeGroup>
  ```bash cURL
  curl --fail-with-body -sS "https://api.anthropic.com/v1/sessions/$SESSION_ID/events?beta=true" \
    -H "x-api-key: $ANTHROPIC_API_KEY" \
    -H "anthropic-version: 2026-10-21" \
    -H "anthropic-beta: managed-agents-2026-04-01" \
    -H "content-type: application/json" \
    -d '{
      "events": [
        {
          "type": "user.message",
          "content": [
            {"type": "text", "text": "Analyze the performance of the sort function in utils.py"}
          ]
        }
      ]
    }'
  ```

  ```bash CLI
  ant beta:sessions:events send --session-id "$SESSION_ID" <<'YAML'
  events:
    - type: user.message
      content:
        - type: text
          text: Analyze the performance of the sort function in utils.py
  YAML
  ```

  ```python Python
  client.beta.sessions.events.send(
      session.id,
      events=[
          {
              "type": "user.message",
              "content": [
                  {
                      "type": "text",
                      "text": "Analyze the performance of the sort function in utils.py",
                  },
              ],
          },
      ],
  )
  ```

  ```typescript TypeScript
  await client.beta.sessions.events.send(session.id, {
    events: [
      {
        type: "user.message",
        content: [
          {
            type: "text",
            text: "Analyze the performance of the sort function in utils.py"
          }
        ]
      }
    ]
  });
  ```

  ```csharp C#
  await client.Beta.Sessions.Events.Send(session.ID, new()
  {
      Events =
      [
          new BetaManagedAgentsUserMessageEventParams
          {
              Content =
              [
                  new BetaManagedAgentsTextBlock
                  {
                      Text = "Analyze the performance of the sort function in utils.py",
                  },
              ],
          },
      ],
  });
  ```

  ```go Go
  if _, err := client.Beta.Sessions.Events.Send(ctx, session.ID, anthropic.BetaSessionEventSendParams{
  	Events: []anthropic.BetaManagedAgentsEventParamsUnion{{
  		OfUserMessage: &anthropic.BetaManagedAgentsUserMessageEventParams{
  			Content: []anthropic.BetaManagedAgentsUserMessageEventParamsContentUnion{{
  				OfText: &anthropic.BetaManagedAgentsTextBlockParam{
  					Text: "Analyze the performance of the sort function in utils.py",
  				},
  			}},
  		},
  	}},
  }); err != nil {
  	panic(err)
  }
  ```

  ```java Java
  client.beta().sessions().events().send(
      session.id(),
      EventSendParams.builder()
          .addEvent(BetaManagedAgentsUserMessageEventParams.builder()
              .addTextContent("Analyze the performance of the sort function in utils.py")
              .build())
          .build());
  ```

  ```php PHP
  $client->beta->sessions->events->send(
      $session->id,
      events: [
          [
              'type' => 'user.message',
              'content' => [
                  [
                      'type' => 'text',
                      'text' => 'Analyze the performance of the sort function in utils.py',
                  ],
              ],
          ],
      ],
  );
  ```

  ```ruby Ruby
  client.beta.sessions.events.send_(
    session.id,
    events: [
      {
        type: "user.message",
        content: [
          {
            type: "text",
            text: "Analyze the performance of the sort function in utils.py"
          }
        ]
      }
    ]
  )
  ```

  ```rust Rust
  let message = BetaManagedAgentsEventParams::user_message(
      "Analyze the performance of the sort function in utils.py",
  );
  let params = EventSendParams::builder()
      .session_id(&session.id)
      .events([message])
      .build();
  client.beta().sessions().events().send(params).await?;
  ```
</CodeGroup>

Every event in the session’s history includes a `processed_at` (java, php: `processedAt`; csharp, go: `ProcessedAt`) timestamp, set when the event finishes processing. On events you send, `processed_at` (java, php: `processedAt`; csharp, go: `ProcessedAt`) is `null` (python, rust: `None`; ruby: `nil`; java: `Optional.empty()`; go: `time.Time{}`) while the event is still queued behind earlier events. The exceptions are `user.define_outcome`, `user.custom_tool_result`, and `user.tool_result`, which are processed on receipt and echoed back with `processed_at` (java, php: `processedAt`; csharp, go: `ProcessedAt`) already populated.

## Respond when the session goes idle

A `session.status_idle` event means the agent has stopped and is waiting for input. Its `stop_reason.type` says why:

| `stop_reason.type` | Why the session stopped | What to do |
| ----- | ----- | ----- |
| `end_turn` | The agent finished its turn, or [you interrupted it](https://platform.claude.com/docs/en/managed-agents/events-and-streaming#interrupt-the-agent). | [Send a `user.message`](https://platform.claude.com/docs/en/managed-agents/events-and-streaming#resume-an-idle-session) when you have more work for the agent. |
| `requires_action` | One or more tool calls need an answer from you, such as a custom tool call or a confirmation request. | [Answer each blocking tool call](https://platform.claude.com/docs/en/managed-agents/events-and-streaming#answer-tool-calls-that-pause-the-session). |
| `budget_reached` | The session’s tracked list cost reached its [budget](https://platform.claude.com/docs/en/managed-agents/budgets). | [Change or remove the budget](https://platform.claude.com/docs/en/managed-agents/budgets#resume-a-session-at-its-budget). |

No event you send resumes a session paused at its budget. The work that the budget paused resumes automatically when you change the budget to a value above the consumed list cost, or remove it. When the work resumes, the session emits a `workflow_run.status_running` event for each [workflow run that the budget paused](https://platform.claude.com/docs/en/managed-agents/workflow-runs#budgets-and-limits). A run that an interrupt paused stays paused; see [Resume a session at its budget](https://platform.claude.com/docs/en/managed-agents/budgets#resume-a-session-at-its-budget). See [When a session reaches its budget](https://platform.claude.com/docs/en/managed-agents/budgets#when-a-session-reaches-its-budget) for the events that mark the pause and the events the session still accepts.

## Answer tool calls that pause the session

A session can pause when the agent calls a [custom tool](https://platform.claude.com/docs/en/managed-agents/tools#custom-tools) or when a tool call needs your confirmation under a [permission policy](https://platform.claude.com/docs/en/managed-agents/permission-policies). Both pauses follow the same sequence:

1. The session emits the tool call as an `agent.custom_tool_use`, `agent.tool_use`, or `agent.mcp_tool_use` event.
2. Check the call’s [`evaluated_permission` (java, php: `evaluatedPermission`; csharp, go: `EvaluatedPermission`) value](https://platform.claude.com/docs/en/managed-agents/permission-policies#see-how-each-call-was-evaluated). If it’s `ask`, send a [`user.tool_confirmation` event](https://platform.claude.com/docs/en/managed-agents/events-and-streaming#confirm-a-tool-call). Once a custom tool call is allowed, run the tool and send a [`user.custom_tool_result` event](https://platform.claude.com/docs/en/managed-agents/events-and-streaming#return-a-custom-tool-result).
3. Once you resolve every blocking call, the session continues.

If a call is still waiting when the session has nothing else to do, the session emits a `session.status_idle` event whose `stop_reason.type` is `requires_action`. Its `stop_reason.event_ids` lists the calls still waiting on you.

In a session with [async tools](https://platform.claude.com/docs/en/managed-agents/async-tools), the agent can continue while a call waits for your answer. The idle event can come much later or never. Answer each call when its event arrives, as step 2 says. Several idle events can list the same call, so run each call only once.

In a multiagent session, the server cross-posts a subagent’s blocking events to the primary thread. See [Tool permissions and custom tools](https://platform.claude.com/docs/en/managed-agents/session-threads#tool-permissions-and-custom-tools).

### Return a custom tool result

The `agent.custom_tool_use` event contains the tool’s name, input, and [`evaluated_permission` (java, php: `evaluatedPermission`; csharp, go: `EvaluatedPermission`) outcome](https://platform.claude.com/docs/en/managed-agents/permission-policies#act-on-the-outcome-of-each-call). If the call is allowed, run the tool in your system. Then, send a `user.custom_tool_result` event, passing the event ID in the `custom_tool_use_id` (java: `customToolUseId`; php: `customToolUseID`; csharp, go: `CustomToolUseID`) parameter along with the result content.

Without waiting for `session.status_idle`, you can send the result for an allowed call as soon as the `agent.custom_tool_use` event arrives. Without async tools, the session still emits `session.status_idle` with a `requires_action` stop reason for the call, and your client can ignore it. The server accepts a second result for the same call, but that result has no effect.

When you [reconnect to a paused session](https://platform.claude.com/docs/en/managed-agents/events-and-streaming#reconnect-without-missing-events), `stop_reason.event_ids` on the latest `session.status_idle` event lists the calls to answer. A call that you already approved still shows `ask`, so check the session’s events for your confirmation before you send another. Skip a call if its [session thread](https://platform.claude.com/docs/en/managed-agents/session-threads#session-thread-events) has terminated or already shows an `agent.tool_result` or `user.custom_tool_result` for it that you didn’t send.

In a session with async tools, the idle event’s list can be incomplete. See [how to reconnect with async tools](https://platform.claude.com/docs/en/managed-agents/async-tools-manage#reconnect-to-a-session).

The following example handles each custom tool call by its `evaluated_permission` (java, php: `evaluatedPermission`; csharp, go: `EvaluatedPermission`):

<CodeGroup exclude="shell:cURL, shell:CLI">
  <CodeGroupItem language="cURL">
    This workflow needs more logic than a single shell command. Use the [Anthropic SDK](https://platform.claude.com/docs/en/cli-sdks-libraries/overview) to run it.
  </CodeGroupItem>

  <CodeGroupItem language="CLI">
    This workflow needs more logic than a single shell command. Use the [Anthropic SDK](https://platform.claude.com/docs/en/cli-sdks-libraries/overview) to run it.
  </CodeGroupItem>

  ```python Python
  with client.beta.sessions.events.stream(session.id) as stream:
      for event in stream:
          match event.type:
              case "agent.custom_tool_use":
                  match event.evaluated_permission:
                      case "allow":
                          client.beta.sessions.events.send(
                              session.id,
                              events=[
                                  {
                                      "type": "user.custom_tool_result",
                                      "custom_tool_use_id": event.id,
                                      "content": [
                                          {
                                              "type": "text",
                                              "text": call_tool(event.name, event.input),
                                          }
                                      ],
                                  },
                              ],
                          )
                      case "ask":
                          approved = approved_by_user(event.name, event.input)
                          client.beta.sessions.events.send(
                              session.id,
                              events=[
                                  {
                                      "type": "user.tool_confirmation",
                                      "tool_use_id": event.id,
                                      "result": "allow" if approved else "deny",
                                  },
                              ],
                          )
                          if approved:
                              client.beta.sessions.events.send(
                                  session.id,
                                  events=[
                                      {
                                          "type": "user.custom_tool_result",
                                          "custom_tool_use_id": event.id,
                                          "content": [
                                              {
                                                  "type": "text",
                                                  "text": call_tool(
                                                      event.name, event.input
                                                  ),
                                              }
                                          ],
                                      },
                                  ],
                              )
                  # On deny, do nothing: the server answers the call itself.
              case "session.status_idle" if event.stop_reason.type != "requires_action":
                  break
  ```

  ```typescript TypeScript
  const stream = await client.beta.sessions.events.stream(session.id);

  loop: for await (const event of stream) {
    switch (event.type) {
      case "agent.custom_tool_use":
        switch (event.evaluated_permission) {
          case "allow": {
            await client.beta.sessions.events.send(session.id, {
              events: [
                {
                  type: "user.custom_tool_result",
                  custom_tool_use_id: event.id,
                  content: [{ type: "text", text: await callTool(event.name, event.input) }]
                }
              ]
            });
            break;
          }
          case "ask": {
            const approved = await approvedByUser(event.name, event.input);
            await client.beta.sessions.events.send(session.id, {
              events: [
                {
                  type: "user.tool_confirmation",
                  tool_use_id: event.id,
                  result: approved ? "allow" : "deny"
                }
              ]
            });
            if (approved) {
              await client.beta.sessions.events.send(session.id, {
                events: [
                  {
                    type: "user.custom_tool_result",
                    custom_tool_use_id: event.id,
                    content: [{ type: "text", text: await callTool(event.name, event.input) }]
                  }
                ]
              });
            }
            break;
          }
        }
        // On deny, do nothing: the server answers the call itself.
        break;
      case "session.status_idle":
        if (event.stop_reason.type !== "requires_action") {
          break loop;
        }
        break;
    }
  }
  ```

  ```csharp C#
  await foreach (var streamEvent in client.Beta.Sessions.Events.StreamStreaming(session.ID))
  {
      if (streamEvent.Value is BetaManagedAgentsAgentCustomToolUseEvent toolUse)
      {
          var permission = toolUse.EvaluatedPermission?.Value();
          if (permission == BetaManagedAgentsAgentEvaluatedPermission.Allow)
          {
              await client.Beta.Sessions.Events.Send(session.ID, new()
              {
                  Events =
                  [
                      new BetaManagedAgentsUserCustomToolResultEventParams
                      {
                          CustomToolUseID = toolUse.ID,
                          Content = [new BetaManagedAgentsTextBlock { Text = await CallTool(toolUse.Name, toolUse.Input) }],
                      },
                  ],
              });
          }
          else if (permission == BetaManagedAgentsAgentEvaluatedPermission.Ask)
          {
              var approved = await ApprovedByUser(toolUse.Name, toolUse.Input);
              await client.Beta.Sessions.Events.Send(session.ID, new()
              {
                  Events =
                  [
                      new BetaManagedAgentsUserToolConfirmationEventParams
                      {
                          ToolUseID = toolUse.ID,
                          Result = approved
                              ? BetaManagedAgentsUserToolConfirmationEventParamsResult.Allow
                              : BetaManagedAgentsUserToolConfirmationEventParamsResult.Deny,
                      },
                  ],
              });
              if (approved)
              {
                  await client.Beta.Sessions.Events.Send(session.ID, new()
                  {
                      Events =
                      [
                          new BetaManagedAgentsUserCustomToolResultEventParams
                          {
                              CustomToolUseID = toolUse.ID,
                              Content = [new BetaManagedAgentsTextBlock { Text = await CallTool(toolUse.Name, toolUse.Input) }],
                          },
                      ],
                  });
              }
          }
          // On deny, do nothing: the server answers the call itself.
      }
      else if (streamEvent.Value is BetaManagedAgentsSessionStatusIdleEvent idle)
      {
          if (idle.StopReason.Value is not BetaManagedAgentsSessionRequiresAction)
          {
              break;
          }
      }
  }
  ```

  ```go Go
  	stream := client.Beta.Sessions.Events.StreamEvents(ctx, session.ID, anthropic.BetaSessionEventStreamParams{})
  	defer stream.Close()

  loop:
  	for stream.Next() {
  		switch event := stream.Current().AsAny().(type) {
  		case anthropic.BetaManagedAgentsAgentCustomToolUseEvent:
  			switch event.EvaluatedPermission {
  			case anthropic.BetaManagedAgentsAgentEvaluatedPermissionAllow:
  				if _, err := client.Beta.Sessions.Events.Send(ctx, session.ID, anthropic.BetaSessionEventSendParams{
  					Events: []anthropic.BetaManagedAgentsEventParamsUnion{{
  						OfUserCustomToolResult: &anthropic.BetaManagedAgentsUserCustomToolResultEventParams{
  							CustomToolUseID: event.ID,
  							Content: []anthropic.BetaManagedAgentsUserCustomToolResultEventParamsContentUnion{{
  								OfText: &anthropic.BetaManagedAgentsTextBlockParam{
  									Text: callTool(event.Name, event.Input),
  								},
  							}},
  						},
  					}},
  				}); err != nil {
  					panic(err)
  				}
  			case anthropic.BetaManagedAgentsAgentEvaluatedPermissionAsk:
  				approved := approvedByUser(event.Name, event.Input)
  				result := anthropic.BetaManagedAgentsUserToolConfirmationEventParamsResultDeny
  				if approved {
  					result = anthropic.BetaManagedAgentsUserToolConfirmationEventParamsResultAllow
  				}
  				if _, err := client.Beta.Sessions.Events.Send(ctx, session.ID, anthropic.BetaSessionEventSendParams{
  					Events: []anthropic.BetaManagedAgentsEventParamsUnion{{
  						OfUserToolConfirmation: &anthropic.BetaManagedAgentsUserToolConfirmationEventParams{
  							ToolUseID: event.ID,
  							Result:    result,
  						},
  					}},
  				}); err != nil {
  					panic(err)
  				}
  				if approved {
  					if _, err := client.Beta.Sessions.Events.Send(ctx, session.ID, anthropic.BetaSessionEventSendParams{
  						Events: []anthropic.BetaManagedAgentsEventParamsUnion{{
  							OfUserCustomToolResult: &anthropic.BetaManagedAgentsUserCustomToolResultEventParams{
  								CustomToolUseID: event.ID,
  								Content: []anthropic.BetaManagedAgentsUserCustomToolResultEventParamsContentUnion{{
  									OfText: &anthropic.BetaManagedAgentsTextBlockParam{
  										Text: callTool(event.Name, event.Input),
  									},
  								}},
  							},
  						}},
  					}); err != nil {
  						panic(err)
  					}
  				}
  			case anthropic.BetaManagedAgentsAgentEvaluatedPermissionDeny:
  				// Do nothing: the server answers the call itself.
  			}
  		case anthropic.BetaManagedAgentsSessionStatusIdleEvent:
  			if event.StopReason.Type != "requires_action" {
  				break loop
  			}
  		}
  	}
  	if err := stream.Err(); err != nil {
  		panic(err)
  	}
  ```

  ```java Java
  try (var stream = client.beta().sessions().events().streamStreaming(session.id())) {
      loop:
      for (var event : stream) {
          switch (event.type().value()) {
              case AGENT_CUSTOM_TOOL_USE -> {
                  var toolUse = event.asAgentCustomToolUse();
                  var permission = toolUse.evaluatedPermission().orElse(null);
                  if (permission == null) {
                      continue loop;
                  }
                  switch (permission.value()) {
                      case ALLOW -> client.beta().sessions().events().send(
                          session.id(),
                          EventSendParams.builder()
                              .addEvent(BetaManagedAgentsUserCustomToolResultEventParams.builder()
                                  .customToolUseId(toolUse.id())
                                  .addTextContent(callTool(toolUse.name(), toolUse.input()))
                                  .build())
                              .build());
                      case ASK -> {
                          var approved = approvedByUser(toolUse.name(), toolUse.input());
                          client.beta().sessions().events().send(
                              session.id(),
                              EventSendParams.builder()
                                  .addEvent(BetaManagedAgentsUserToolConfirmationEventParams.builder()
                                      .toolUseId(toolUse.id())
                                      .result(approved
                                          ? BetaManagedAgentsUserToolConfirmationEventParams.Result.ALLOW
                                          : BetaManagedAgentsUserToolConfirmationEventParams.Result.DENY)
                                      .build())
                                  .build());
                          if (approved) {
                              client.beta().sessions().events().send(
                                  session.id(),
                                  EventSendParams.builder()
                                      .addEvent(BetaManagedAgentsUserCustomToolResultEventParams.builder()
                                          .customToolUseId(toolUse.id())
                                          .addTextContent(callTool(toolUse.name(), toolUse.input()))
                                          .build())
                                      .build());
                          }
                      }
                      // On deny, do nothing: the server answers the call itself.
                      default -> {}
                  }
              }
              case SESSION_STATUS_IDLE -> {
                  if (!event.asSessionStatusIdle().stopReason().isRequiresAction()) {
                      break loop;
                  }
              }
              default -> {}
          }
      }
  }
  ```

  ```php PHP
  $stream = $client->beta->sessions->events->streamStream($session->id);

  foreach ($stream as $event) {
      switch (true) {
          case $event instanceof \Anthropic\Beta\Sessions\Events\ManagedAgentsAgentCustomToolUseEvent:
              switch ($event->evaluatedPermission ?? null) {
                  case 'allow':
                      $client->beta->sessions->events->send(
                          $session->id,
                          events: [
                              [
                                  'type' => 'user.custom_tool_result',
                                  'custom_tool_use_id' => $event->id,
                                  'content' => [['type' => 'text', 'text' => callTool($event->name, $event->input)]],
                              ],
                          ],
                      );
                      break;
                  case 'ask':
                      $approved = approvedByUser($event->name, $event->input);
                      $client->beta->sessions->events->send(
                          $session->id,
                          events: [
                              [
                                  'type' => 'user.tool_confirmation',
                                  'tool_use_id' => $event->id,
                                  'result' => $approved ? 'allow' : 'deny',
                              ],
                          ],
                      );
                      if ($approved) {
                          $client->beta->sessions->events->send(
                              $session->id,
                              events: [
                                  [
                                      'type' => 'user.custom_tool_result',
                                      'custom_tool_use_id' => $event->id,
                                      'content' => [['type' => 'text', 'text' => callTool($event->name, $event->input)]],
                                  ],
                              ],
                          );
                      }
                      break;
              }
              // On deny, do nothing: the server answers the call itself.
              break;
          case $event instanceof \Anthropic\Beta\Sessions\Events\ManagedAgentsSessionStatusIdleEvent:
              if (!$event->stopReason instanceof \Anthropic\Beta\Sessions\Events\ManagedAgentsSessionRequiresAction) {
                  break 2; // Break foreach loop
              }
              break;
      }
  }
  ```

  ```ruby Ruby
  client.beta.sessions.events.stream_events(session.id).each do |event|
    case event
    when Anthropic::Beta::Sessions::BetaManagedAgentsAgentCustomToolUseEvent
      case event.evaluated_permission
      when :allow
        client.beta.sessions.events.send_(
          session.id,
          events: [
            {
              type: "user.custom_tool_result",
              custom_tool_use_id: event.id,
              content: [{ type: "text", text: call_tool.call(event.name, event.input) }]
            }
          ]
        )
      when :ask
        approved = approved_by_user.call(event.name, event.input)
        client.beta.sessions.events.send_(
          session.id,
          events: [
            { type: "user.tool_confirmation", tool_use_id: event.id, result: approved ? "allow" : "deny" }
          ]
        )
        if approved
          client.beta.sessions.events.send_(
            session.id,
            events: [
              {
                type: "user.custom_tool_result",
                custom_tool_use_id: event.id,
                content: [{ type: "text", text: call_tool.call(event.name, event.input) }]
              }
            ]
          )
        end
      when :deny
        # Do nothing: the server answers the call itself.
      end
    when Anthropic::Beta::Sessions::BetaManagedAgentsSessionStatusIdleEvent
      break unless event.stop_reason.is_a?(Anthropic::Beta::Sessions::BetaManagedAgentsSessionRequiresAction)
    end
  end
  ```

  ```rust Rust
  use anthropic::types::beta::sessions::events::{
      BetaManagedAgentsAgentEvaluatedPermission as Permission,
      BetaManagedAgentsSessionStatusIdleEventStopReason as StopReason,
      BetaManagedAgentsStreamSessionEvents as Event,
      BetaManagedAgentsUserToolConfirmationResult as Confirmation,
  };

  let events = client.beta().sessions().events();
  let mut stream = events.stream(&session.id).await?;
  while let Some(event) = stream.try_next().await? {
      match event {
          Event::AgentCustomToolUse(call) => {
              let allowed = match call.evaluated_permission {
                  Some(Permission::Allow) => true,
                  Some(Permission::Ask) => {
                      let approved = approved_by_user(&call.name, &call.input);
                      let answer = if approved {
                          Confirmation::Allow
                      } else {
                          Confirmation::Deny
                      };
                      let confirmation =
                          BetaManagedAgentsEventParams::user_tool_confirmation(&call.id, answer);
                      let params = EventSendParams::builder()
                          .session_id(&session.id)
                          .events([confirmation])
                          .build();
                      events.send(params).await?;
                      approved
                  }
                  // On deny, do nothing: the server answers the call itself.
                  _ => false,
              };
              if allowed {
                  let output = call_tool(&call.name, &call.input);
                  let result =
                      BetaManagedAgentsEventParams::user_custom_tool_result(call.id, output);
                  let params = EventSendParams::builder()
                      .session_id(&session.id)
                      .events([result])
                      .build();
                  events.send(params).await?;
              }
          }
          Event::SessionStatusIdle(idle) => match idle.stop_reason {
              StopReason::RequiresAction(_) => {}
              _ => break,
          },
          _ => {}
      }
  }
  ```
</CodeGroup>

This example doesn’t handle dropped streams or restarts. If a call closes while someone is approving it, such as after an interrupt or another client’s denial, the example still runs the tool. It also doesn’t answer confirmations for built-in or MCP tools. For production in Python, TypeScript, or Go, consider the SDK’s [tool runners](https://platform.claude.com/docs/en/managed-agents/self-hosted-sandboxes-reference#session-tool-runner), which reconnect for you. To reconnect in your own code, see [Reconnect without missing events](https://platform.claude.com/docs/en/managed-agents/events-and-streaming#reconnect-without-missing-events).

### Confirm a tool call

Send a `user.tool_confirmation` event, passing the event ID in the `tool_use_id` (java: `toolUseId`; php: `toolUseID`; csharp, go: `ToolUseID`) parameter. Set `result` (csharp, go: `Result`) to `"allow"` or `"deny"`. See [Respond to confirmation requests](https://platform.claude.com/docs/en/managed-agents/permission-policies#respond-to-confirmation-requests) for which calls wait for a confirmation and how to explain a denial.

A custom tool call whose `evaluated_permission` (java, php: `evaluatedPermission`; csharp, go: `EvaluatedPermission`) is `ask` takes the same `user.tool_confirmation`. Once you allow it, run the tool and [return a custom tool result](https://platform.claude.com/docs/en/managed-agents/events-and-streaming#return-a-custom-tool-result).

The following example approves every pending call. Use it only in a session that has no custom tools and doesn’t run in a self-hosted sandbox.

<CodeGroup exclude="shell:cURL, shell:CLI">
  <CodeGroupItem language="cURL">
    This workflow needs more logic than a single shell command. Use the [Anthropic SDK](https://platform.claude.com/docs/en/cli-sdks-libraries/overview) to run it.
  </CodeGroupItem>

  <CodeGroupItem language="CLI">
    This workflow needs more logic than a single shell command. Use the [Anthropic SDK](https://platform.claude.com/docs/en/cli-sdks-libraries/overview) to run it.
  </CodeGroupItem>

  ```python Python
  with client.beta.sessions.events.stream(session.id) as stream:
      for event in stream:
          if event.type == "session.status_idle" and (stop_reason := event.stop_reason):
              match stop_reason.type:
                  case "requires_action":
                      for event_id in stop_reason.event_ids:
                          client.beta.sessions.events.send(
                              session.id,
                              events=[
                                  {
                                      "type": "user.tool_confirmation",
                                      "tool_use_id": event_id,
                                      "result": "allow",
                                  },
                              ],
                          )
                  case "end_turn":
                      break
  ```

  ```typescript TypeScript
  const stream = await client.beta.sessions.events.stream(session.id);

  for await (const event of stream) {
    if (event.type !== "session.status_idle") {
      continue;
    }
    if (event.stop_reason.type === "end_turn") {
      break;
    }
    if (event.stop_reason.type !== "requires_action") {
      continue;
    }

    for (const eventId of event.stop_reason.event_ids) {
      await client.beta.sessions.events.send(session.id, {
        events: [
          {
            type: "user.tool_confirmation",
            tool_use_id: eventId,
            result: "allow"
          }
        ]
      });
    }
  }
  ```

  ```csharp C#
  await foreach (var streamEvent in client.Beta.Sessions.Events.StreamStreaming(session.ID))
  {
      if (streamEvent.Value is not BetaManagedAgentsSessionStatusIdleEvent idle) continue;

      if (idle.StopReason?.Value is BetaManagedAgentsSessionRequiresAction requiresAction)
      {
          foreach (var eventId in requiresAction.EventIds)
          {
              await client.Beta.Sessions.Events.Send(session.ID, new()
              {
                  Events =
                  [
                      new BetaManagedAgentsUserToolConfirmationEventParams
                      {
                          ToolUseID = eventId,
                          Result = BetaManagedAgentsUserToolConfirmationEventParamsResult.Allow,
                      },
                  ],
              });
          }
      }
      else if (idle.StopReason?.Value is BetaManagedAgentsSessionEndTurn)
      {
          break;
      }
  }
  ```

  ```go Go
  	stream := client.Beta.Sessions.Events.StreamEvents(ctx, session.ID, anthropic.BetaSessionEventStreamParams{})
  	defer stream.Close()

  loop:
  	for stream.Next() {
  		event, ok := stream.Current().AsAny().(anthropic.BetaManagedAgentsSessionStatusIdleEvent)
  		if !ok {
  			continue
  		}
  		switch stopReason := event.StopReason.AsAny().(type) {
  		case anthropic.BetaManagedAgentsSessionRequiresAction:
  			for _, eventID := range stopReason.EventIDs {
  				if _, err := client.Beta.Sessions.Events.Send(ctx, session.ID, anthropic.BetaSessionEventSendParams{
  					Events: []anthropic.BetaManagedAgentsEventParamsUnion{{
  						OfUserToolConfirmation: &anthropic.BetaManagedAgentsUserToolConfirmationEventParams{
  							ToolUseID: eventID,
  							Result:    anthropic.BetaManagedAgentsUserToolConfirmationEventParamsResultAllow,
  						},
  					}},
  				}); err != nil {
  					panic(err)
  				}
  			}
  		case anthropic.BetaManagedAgentsSessionEndTurn:
  			break loop
  		}
  	}
  	if err := stream.Err(); err != nil {
  		panic(err)
  	}
  ```

  ```java Java
  try (var stream = client.beta().sessions().events().streamStreaming(session.id())) {
      stream.stream()
          .filter(BetaManagedAgentsStreamSessionEvents::isSessionStatusIdle)
          .map(idleEvent -> idleEvent.asSessionStatusIdle().stopReason())
          .takeWhile(stopReason -> !stopReason.isEndTurn())
          .filter(stopReason -> stopReason.isRequiresAction())
          .flatMap(stopReason -> stopReason.asRequiresAction().eventIds().stream())
          .forEach(toolUseId -> client.beta().sessions().events().send(
              session.id(),
              EventSendParams.builder()
                  .addEvent(BetaManagedAgentsUserToolConfirmationEventParams.builder()
                      .toolUseId(toolUseId)
                      .result(BetaManagedAgentsUserToolConfirmationEventParams.Result.ALLOW)
                      .build())
                  .build()));
  }
  ```

  ```php PHP
  $stream = $client->beta->sessions->events->streamStream($session->id);

  foreach ($stream as $event) {
      if ($event instanceof \Anthropic\Beta\Sessions\Events\ManagedAgentsSessionStatusIdleEvent && $event->stopReason) {
          switch (true) {
              case $event->stopReason instanceof \Anthropic\Beta\Sessions\Events\ManagedAgentsSessionRequiresAction:
                  foreach ($event->stopReason->eventIDs as $eventId) {
                      $client->beta->sessions->events->send(
                          $session->id,
                          events: [
                              [
                                  'type' => 'user.tool_confirmation',
                                  'tool_use_id' => $eventId,
                                  'result' => 'allow',
                              ],
                          ],
                      );
                  }
                  break;
              case $event->stopReason instanceof \Anthropic\Beta\Sessions\Events\ManagedAgentsSessionEndTurn:
                  break 2;
          }
      }
  }
  ```

  ```ruby Ruby
  client.beta.sessions.events.stream_events(session.id).each do |event|
    case event
    when Anthropic::Beta::Sessions::BetaManagedAgentsSessionStatusIdleEvent
      stop_reason = event.stop_reason
      case stop_reason
      when Anthropic::Beta::Sessions::BetaManagedAgentsSessionRequiresAction
        stop_reason.event_ids.each do |event_id|
          client.beta.sessions.events.send_(
            session.id,
            events: [
              {type: "user.tool_confirmation", tool_use_id: event_id, result: "allow"}
            ]
          )
        end
      when Anthropic::Beta::Sessions::BetaManagedAgentsSessionEndTurn
        break
      end
    end
  end
  ```

  ```rust Rust
  use anthropic::types::beta::sessions::events::{
      BetaManagedAgentsSessionStatusIdleEventStopReason as StopReason,
      BetaManagedAgentsStreamSessionEvents as Event,
      BetaManagedAgentsUserToolConfirmationResult as Confirmation,
  };

  let events = client.beta().sessions().events();
  let mut stream = events.stream(&session.id).await?;
  while let Some(event) = stream.try_next().await? {
      let Event::SessionStatusIdle(idle) = event else {
          continue;
      };
      match idle.stop_reason {
          StopReason::RequiresAction(action) => {
              for event_id in action.event_ids {
                  let confirmation = BetaManagedAgentsEventParams::user_tool_confirmation(
                      event_id,
                      Confirmation::Allow,
                  );
                  let params = EventSendParams::builder()
                      .session_id(&session.id)
                      .events([confirmation])
                      .build();
                  events.send(params).await?;
              }
          }
          StopReason::EndTurn(_) => break,
          _ => {}
      }
  }
  ```
</CodeGroup>

The previous example approves each call after the session goes idle. If the agent has [workflow runs](https://platform.claude.com/docs/en/managed-agents/workflow-runs) open or the session has async tools, a tool call can wait for your confirmation while the session stays `running`. Don’t wait for the idle event: when an `agent.tool_use`, `agent.mcp_tool_use`, or `agent.custom_tool_use` event arrives whose [`evaluated_permission` (java, php: `evaluatedPermission`; csharp, go: `EvaluatedPermission`) value](https://platform.claude.com/docs/en/managed-agents/permission-policies#see-how-each-call-was-evaluated) is `ask`, answer it. For custom tool calls, see [Act on the outcome of each call](https://platform.claude.com/docs/en/managed-agents/permission-policies#act-on-the-outcome-of-each-call).

## Resume an idle session

Sessions persist between interactions. To resume a session, send a `user.message` event to it as usual:

<CodeGroup>
  ```bash cURL
  # In production, pass the stored ID of the session you want to resume.
  curl --fail-with-body -sS "https://api.anthropic.com/v1/sessions/$SESSION_ID/events?beta=true" \
    -H "x-api-key: $ANTHROPIC_API_KEY" \
    -H "anthropic-version: 2026-10-21" \
    -H "anthropic-beta: managed-agents-2026-04-01" \
    -H "content-type: application/json" \
    -d '{
      "events": [
        {
          "type": "user.message",
          "content": [
            {"type": "text", "text": "Now run the tests against the changes you made earlier."}
          ]
        }
      ]
    }'
  ```

  ```bash CLI
  # In production, pass the stored ID of the session you want to resume.
  ant beta:sessions:events send --session-id "$SESSION_ID" <<'YAML'
  events:
    - type: user.message
      content:
        - type: text
          text: Now run the tests against the changes you made earlier.
  YAML
  ```

  ```python Python
  # Resume a previously created session by sending it a new user.message event.
  # In production, pass the stored ID of the session you want to resume.
  client.beta.sessions.events.send(
      session.id,
      events=[
          {
              "type": "user.message",
              "content": [
                  {
                      "type": "text",
                      "text": "Now run the tests against the changes you made earlier.",
                  },
              ],
          },
      ],
  )
  ```

  ```typescript TypeScript
  // Resume a previously created session by sending it a new user event.
  // In production, pass the stored ID of the session you want to resume.
  await client.beta.sessions.events.send(session.id, {
    events: [
      {
        type: "user.message",
        content: [
          {
            type: "text",
            text: "Now run the tests against the changes you made earlier."
          }
        ]
      }
    ]
  });
  ```

  ```csharp C#
  // Resume a previously created session by ID. In production, pass the
  // session ID you stored when the session was created.
  await client.Beta.Sessions.Events.Send(session.ID, new()
  {
      Events =
      [
          new BetaManagedAgentsUserMessageEventParams
          {
              Content =
              [
                  new BetaManagedAgentsTextBlock
                  {
                      Text = "Now run the tests against the changes you made earlier.",
                  },
              ],
          },
      ],
  });
  ```

  ```go Go
  // Resume a previously created session by sending it a new user.message
  // event. In production, pass the stored ID of the session to resume.
  if _, err := client.Beta.Sessions.Events.Send(ctx, session.ID, anthropic.BetaSessionEventSendParams{
  	Events: []anthropic.BetaManagedAgentsEventParamsUnion{{
  		OfUserMessage: &anthropic.BetaManagedAgentsUserMessageEventParams{
  			Content: []anthropic.BetaManagedAgentsUserMessageEventParamsContentUnion{{
  				OfText: &anthropic.BetaManagedAgentsTextBlockParam{
  					Text: "Now run the tests against the changes you made earlier.",
  				},
  			}},
  		},
  	}},
  }); err != nil {
  	panic(err)
  }
  ```

  ```java Java
  // Resume a previously created session by ID. In production, pass the
  // session ID you stored when the session was created.
  client.beta().sessions().events().send(
      session.id(),
      EventSendParams.builder()
          .addEvent(BetaManagedAgentsUserMessageEventParams.builder()
              .addTextContent("Now run the tests against the changes you made earlier.")
              .build())
          .build());
  ```

  ```php PHP
  // Resume a previously created session by sending it a new user.message event.
  // In production, pass the session ID you stored when the session was created.
  $client->beta->sessions->events->send(
      $session->id,
      events: [
          [
              'type' => 'user.message',
              'content' => [
                  [
                      'type' => 'text',
                      'text' => 'Now run the tests against the changes you made earlier.',
                  ],
              ],
          ],
      ],
  );
  ```

  ```ruby Ruby
  # To resume a session, send it the next event. In production,
  # pass the session ID you stored when the session was created.
  client.beta.sessions.events.send_(
    session.id,
    events: [
      {
        type: "user.message",
        content: [
          {type: "text", text: "Now run the tests against the changes you made earlier."}
        ]
      }
    ]
  )
  ```

  ```rust Rust
  // Resume a previously created session by sending it a new user.message event.
  // In production, pass the stored ID of the session you want to resume.
  let message = BetaManagedAgentsEventParams::user_message(
      "Now run the tests against the changes you made earlier.",
  );
  let params = EventSendParams::builder()
      .session_id(&session.id)
      .events([message])
      .build();
  client.beta().sessions().events().send(params).await?;
  ```
</CodeGroup>

A session keeps its conversation history until you delete the session. When a session goes idle, Claude Managed Agents checkpoints its sandbox. The checkpoint preserves the full sandbox state, including the filesystem, installed packages, and any files the agent created.

<Note>
  Sandbox state is preserved for only 30 days after the sandbox is created, and activity does not extend this window. After 30 days the sandbox state (files, installed tools, and so on) is unrecoverable, and a resumed session starts from a fresh sandbox. If your workflow depends on sandbox contents, have the agent write important artifacts to [outputs](https://platform.claude.com/docs/en/managed-agents/define-outcomes#retrieving-deliverables) before the window ends.
</Note>

## Interrupt the agent

Send a `user.interrupt` event to stop the agent while it runs, then follow up with a `user.message` event to redirect it:

<CodeGroup>
  ```bash cURL
  # Agent is currently analyzing a file...
  # Interrupt with a new direction:
  curl --fail-with-body -sS "https://api.anthropic.com/v1/sessions/$SESSION_ID/events?beta=true" \
    -H "x-api-key: $ANTHROPIC_API_KEY" \
    -H "anthropic-version: 2026-10-21" \
    -H "anthropic-beta: managed-agents-2026-04-01" \
    -H "content-type: application/json" \
    -d '{
      "events": [
        {"type": "user.interrupt"},
        {
          "type": "user.message",
          "content": [
            {"type": "text", "text": "Instead, focus on fixing the bug in line 42."}
          ]
        }
      ]
    }'
  ```

  ```bash CLI
  # Agent is currently analyzing a file...
  # Interrupt with a new direction:
  ant beta:sessions:events send --session-id "$SESSION_ID" <<'YAML'
  events:
    - type: user.interrupt
    - type: user.message
      content:
        - type: text
          text: Instead, focus on fixing the bug in line 42.
  YAML
  ```

  ```python Python
  # Agent is currently analyzing a file...
  # Interrupt with a new direction:
  client.beta.sessions.events.send(
      session.id,
      events=[
          {"type": "user.interrupt"},
          {
              "type": "user.message",
              "content": [
                  {
                      "type": "text",
                      "text": "Instead, focus on fixing the bug in line 42.",
                  },
              ],
          },
      ],
  )
  ```

  ```typescript TypeScript
  // Agent is currently analyzing a file...
  // Interrupt with a new direction:
  await client.beta.sessions.events.send(session.id, {
    events: [
      { type: "user.interrupt" },
      {
        type: "user.message",
        content: [
          {
            type: "text",
            text: "Instead, focus on fixing the bug in line 42."
          }
        ]
      }
    ]
  });
  ```

  ```csharp C#
  // Agent is currently analyzing a file...
  // Interrupt with a new direction:
  await client.Beta.Sessions.Events.Send(session.ID, new()
  {
      Events =
      [
          new BetaManagedAgentsUserInterruptEventParams(),
          new BetaManagedAgentsUserMessageEventParams
          {
              Content =
              [
                  new BetaManagedAgentsTextBlock
                  {
                      Text = "Instead, focus on fixing the bug in line 42.",
                  },
              ],
          },
      ],
  });
  ```

  ```go Go
  // Agent is currently analyzing a file...
  // Interrupt with a new direction:
  if _, err := client.Beta.Sessions.Events.Send(ctx, session.ID, anthropic.BetaSessionEventSendParams{
  	Events: []anthropic.BetaManagedAgentsEventParamsUnion{
  		{
  			OfUserInterrupt: &anthropic.BetaManagedAgentsUserInterruptEventParams{},
  		},
  		{
  			OfUserMessage: &anthropic.BetaManagedAgentsUserMessageEventParams{
  				Content: []anthropic.BetaManagedAgentsUserMessageEventParamsContentUnion{{
  					OfText: &anthropic.BetaManagedAgentsTextBlockParam{
  						Text: "Instead, focus on fixing the bug in line 42.",
  					},
  				}},
  			},
  		},
  	},
  }); err != nil {
  	panic(err)
  }
  ```

  ```java Java
  // Agent is currently analyzing a file...
  // Interrupt with a new direction:
  client.beta().sessions().events().send(
      session.id(),
      EventSendParams.builder()
          .addEvent(BetaManagedAgentsUserInterruptEventParams.builder().build())
          .addEvent(BetaManagedAgentsUserMessageEventParams.builder()
              .addTextContent("Instead, focus on fixing the bug in line 42.")
              .build())
          .build());
  ```

  ```php PHP
  // Agent is currently analyzing a file...
  // Interrupt with a new direction:
  $client->beta->sessions->events->send(
      $session->id,
      events: [
          ['type' => 'user.interrupt'],
          [
              'type' => 'user.message',
              'content' => [
                  [
                      'type' => 'text',
                      'text' => 'Instead, focus on fixing the bug in line 42.',
                  ],
              ],
          ],
      ],
  );
  ```

  ```ruby Ruby
  # Agent is currently analyzing a file...
  # Interrupt with a new direction:
  client.beta.sessions.events.send_(
    session.id,
    events: [
      {type: "user.interrupt"},
      {
        type: "user.message",
        content: [
          {type: "text", text: "Instead, focus on fixing the bug in line 42."}
        ]
      }
    ]
  )
  ```

  ```rust Rust
  // Agent is currently analyzing a file...
  // Interrupt with a new direction:
  let message = BetaManagedAgentsEventParams::user_message(
      "Instead, focus on fixing the bug in line 42.",
  );
  let params = EventSendParams::builder()
      .session_id(&session.id)
      .events([BetaManagedAgentsEventParams::user_interrupt(), message])
      .build();
  client.beta().sessions().events().send(params).await?;
  ```
</CodeGroup>

The call returns as soon as the events are queued. The interrupt then takes effect in this order:

1. The agent applies the interrupt. Until then, the interrupt’s `processed_at` (java, php: `processedAt`; csharp, go: `ProcessedAt`) stays `null` (python, rust: `None`; ruby: `nil`; java: `Optional.empty()`; go: `time.Time{}`) and the session stays `running`. A model response in progress stops immediately, but the interrupt can take longer to apply while tool calls are running.
2. The `user.interrupt` event appears on the stream, and the interrupted turn ends with a `session.status_idle` event.
3. The agent starts its next turn with the `user.message` you sent after the interrupt.

The idle event’s `stop_reason.type` is `end_turn`, the same value as a turn that completes on its own. If workflow runs are open, the interrupt ends none of them. A run that’s running can keep the session `running`, so the `session.status_idle` event in step 2 might not arrive. See [Interrupt a session with runs open](https://platform.claude.com/docs/en/managed-agents/workflow-runs#interrupt-a-session-with-runs-open).

In a session with async tools, the agent calls its tools from scripts that it writes. The interrupt also ends the unfinished scripts on the threads that it reaches and closes their calls. See [how an interrupt works with async tools](https://platform.claude.com/docs/en/managed-agents/async-tools-manage#interrupt-the-agent).

## List past events

Retrieve the full event history for a session:

<CodeGroup>
  ```bash cURL
  curl --fail-with-body -sS "https://api.anthropic.com/v1/sessions/$SESSION_ID/events?beta=true" \
    -H "x-api-key: $ANTHROPIC_API_KEY" \
    -H "anthropic-version: 2026-10-21" \
    -H "anthropic-beta: managed-agents-2026-04-01" \
    -H "content-type: application/json"
  ```

  ```bash CLI
  ant beta:sessions:events list --session-id "$SESSION_ID" --format jsonl
  ```

  ```python Python
  events = client.beta.sessions.events.list(session.id)
  for event in events.data:
      print(f"[{event.type}] {event.processed_at}")
  ```

  ```typescript TypeScript
  const events = await client.beta.sessions.events.list(session.id);
  for (const event of events.data) {
    console.log(`[${event.type}] ${event.processed_at}`);
  }
  ```

  ```csharp C#
  var events = await client.Beta.Sessions.Events.List(session.ID);
  foreach (var sessionEvent in events.Items)
  {
      Console.WriteLine($"[{sessionEvent.Type.Raw()}] {sessionEvent.ProcessedAt}");
  }
  ```

  ```go Go
  events, err := client.Beta.Sessions.Events.List(ctx, session.ID, anthropic.BetaSessionEventListParams{})
  if err != nil {
  	panic(err)
  }
  for _, event := range events.Data {
  	fmt.Printf("[%s] %s\n", event.Type, event.ProcessedAt)
  }
  ```

  ```java Java
  var events = client.beta().sessions().events().list(session.id());
  for (var event : events.data()) {
      IO.println("[" + event.type().asString() + "] " + event.processedAt().orElse(null));
  }
  ```

  ```php PHP
  $events = $client->beta->sessions->events->list($session->id);
  foreach ($events->data as $event) {
      $processedAt = ($event->processedAt ?? null)?->format(DATE_RFC3339) ?? 'null';
      echo "[{$event->type}] {$processedAt}\n";
  }
  ```

  ```ruby Ruby
  events = client.beta.sessions.events.list(session.id)
  events.data.each { puts "[#{it.type}] #{it.processed_at}" }
  ```

  ```rust Rust
  let page = client.beta().sessions().events().list(&session.id).await?;
  for event in page.data {
      println!("[{}] {:?}", event.kind(), event.processed_at());
  }
  ```
</CodeGroup>

Pass a `types` (curl: `types[]`; cli: `--type`; csharp, go: `Types`) filter to return only specific event types:

<CodeGroup>
  ```bash cURL
  curl --fail-with-body -sS "https://api.anthropic.com/v1/sessions/$SESSION_ID/events?beta=true&types[]=agent.tool_use&types[]=agent.tool_result" \
    -H "x-api-key: $ANTHROPIC_API_KEY" \
    -H "anthropic-version: 2026-10-21" \
    -H "anthropic-beta: managed-agents-2026-04-01"
  ```

  ```bash CLI
  ant beta:sessions:events list --session-id "$SESSION_ID" \
    --type agent.tool_use --type agent.tool_result \
    --format jsonl
  ```

  ```python Python
  events = client.beta.sessions.events.list(
      session.id,
      types=["agent.tool_use", "agent.tool_result"],
  )
  for event in events.data:
      print(f"[{event.type}] {event.processed_at}")
  ```

  ```typescript TypeScript
  const events = await client.beta.sessions.events.list(session.id, {
    types: ["agent.tool_use", "agent.tool_result"]
  });
  for (const event of events.data) {
    console.log(`[${event.type}] ${event.processed_at}`);
  }
  ```

  ```csharp C#
  var events = await client.Beta.Sessions.Events.List(session.ID, new()
  {
      Types = ["agent.tool_use", "agent.tool_result"],
  });
  foreach (var sessionEvent in events.Items)
  {
      Console.WriteLine($"[{sessionEvent.Type.Raw()}] {sessionEvent.ProcessedAt}");
  }
  ```

  ```go Go
  events, err := client.Beta.Sessions.Events.List(ctx, session.ID, anthropic.BetaSessionEventListParams{
  	Types: []anthropic.BetaManagedAgentsSessionEventType{
  		anthropic.BetaManagedAgentsSessionEventTypeAgentToolUse,
  		anthropic.BetaManagedAgentsSessionEventTypeAgentToolResult,
  	},
  })
  if err != nil {
  	panic(err)
  }
  for _, event := range events.Data {
  	fmt.Printf("[%s] %s\n", event.Type, event.ProcessedAt)
  }
  ```

  ```java Java
  var events = client.beta().sessions().events().list(
      session.id(),
      EventListParams.builder()
          .addType(BetaManagedAgentsSessionEventType.AGENT_TOOL_USE)
          .addType(BetaManagedAgentsSessionEventType.AGENT_TOOL_RESULT)
          .build());
  for (var event : events.data()) {
      event.agentToolUse().ifPresent(toolUse ->
          IO.println("[" + toolUse._type() + "] " + toolUse.processedAt()));
      event.agentToolResult().ifPresent(toolResult ->
          IO.println("[" + toolResult._type() + "] " + toolResult.processedAt()));
  }
  ```

  ```php PHP
  $events = $client->beta->sessions->events->list(
      $session->id,
      types: ['agent.tool_use', 'agent.tool_result'],
  );
  foreach ($events->data as $event) {
      $processedAt = ($event->processedAt ?? null)?->format(DATE_RFC3339) ?? 'null';
      echo "[{$event->type}] {$processedAt}\n";
  }
  ```

  ```ruby Ruby
  events = client.beta.sessions.events.list(
    session.id,
    types: ["agent.tool_use", "agent.tool_result"]
  )
  events.data.each { puts "[#{it.type}] #{it.processed_at}" }
  ```

  ```rust Rust
  let params = EventListParams::new(&session.id).types([
      BetaManagedAgentsSessionEventType::AgentToolUse,
      BetaManagedAgentsSessionEventType::AgentToolResult,
  ]);
  let page = client.beta().sessions().events().list(params).await?;
  for event in page.data {
      println!("[{}] {:?}", event.kind(), event.processed_at());
  }
  ```
</CodeGroup>

## Send system messages

On a [supported model](https://platform.claude.com/docs/en/managed-agents/events-and-streaming#supported-models), send a `system.message` event to give the agent privileged system-level context. The context applies to the accompanying turn and all subsequent turns. Use it when the agent needs updated system-level guidance mid-session, for example a different persona, revised constraints, or context fetched at runtime.

The event’s `content` (csharp, go: `Content`) accepts 1–1,000 text items. The server appends the content to the session’s system context as a `role: "system"` turn. It doesn’t replace the top-level system prompt, which the `system` (csharp, go: `System`; ruby: `system_`) field on the agent definition sets.

<CodeGroup>
  ```bash cURL
  curl --fail-with-body -sS "https://api.anthropic.com/v1/sessions/$SESSION_ID/events?beta=true" \
    -H "x-api-key: $ANTHROPIC_API_KEY" \
    -H "anthropic-version: 2026-10-21" \
    -H "anthropic-beta: managed-agents-2026-04-01" \
    -H "content-type: application/json" \
    -d '{
      "events": [
        {
          "type": "system.message",
          "content": [
            {"type": "text", "text": "The current timezone of the user is America/New_York."}
          ]
        }
      ]
    }'
  ```

  ```bash CLI
  ant beta:sessions:events send --session-id "$SESSION_ID" <<'YAML'
  events:
    - type: system.message
      content:
        - type: text
          text: "The user's current timezone is America/New_York."
  YAML
  ```

  ```python Python
  client.beta.sessions.events.send(
      session.id,
      events=[
          {
              "type": "system.message",
              "content": [
                  {
                      "type": "text",
                      "text": "The user's current timezone is America/New_York.",
                  },
              ],
          },
      ],
  )
  ```

  ```typescript TypeScript
  await client.beta.sessions.events.send(session.id, {
    events: [
      {
        type: "system.message",
        content: [
          {
            type: "text",
            text: "The user's current timezone is America/New_York."
          }
        ]
      }
    ]
  });
  ```

  ```csharp C#
  await client.Beta.Sessions.Events.Send(session.ID, new()
  {
      Events =
      [
          new BetaManagedAgentsSystemMessageEventParams
          {
              Content =
              [
                  new BetaManagedAgentsSystemContentBlock
                  {
                      Text = "The user's current timezone is America/New_York.",
                  },
              ],
          },
      ],
  });
  ```

  ```go Go
  if _, err := client.Beta.Sessions.Events.Send(ctx, session.ID, anthropic.BetaSessionEventSendParams{
  	Events: []anthropic.BetaManagedAgentsEventParamsUnion{{
  		OfSystemMessage: &anthropic.BetaManagedAgentsSystemMessageEventParams{
  			Content: []anthropic.BetaManagedAgentsSystemContentBlockParam{{
  				Text: "The user's current timezone is America/New_York.",
  			}},
  		},
  	}},
  }); err != nil {
  	panic(err)
  }
  ```

  ```java Java
  client.beta().sessions().events().send(
      session.id(),
      EventSendParams.builder()
          .addEvent(BetaManagedAgentsSystemMessageEventParams.builder()
              .addTextContent("The user's current timezone is America/New_York.")
              .build())
          .build());
  ```

  ```php PHP
  $client->beta->sessions->events->send(
      $session->id,
      events: [
          [
              'type' => 'system.message',
              'content' => [
                  [
                      'type' => 'text',
                      'text' => "The user's current timezone is America/New_York.",
                  ],
              ],
          ],
      ],
  );
  ```

  ```ruby Ruby
  client.beta.sessions.events.send_(
    session.id,
    events: [
      {
        type: "system.message",
        content: [
          {type: "text", text: "The user's current timezone is America/New_York."}
        ]
      }
    ]
  )
  ```

  ```rust Rust
  let message = BetaManagedAgentsEventParams::system_message(
      "The user's current timezone is America/New_York.",
  );
  let params = EventSendParams::builder()
      .session_id(&session.id)
      .events([message])
      .build();
  client.beta().sessions().events().send(params).await?;
  ```
</CodeGroup>

### Supported models

To check whether your model supports `system.message`, see the Managed Agents row in [Availability of mid-conversation system messages](https://platform.claude.com/docs/en/build-with-claude/mid-conversation-system-messages#feature-availability).

If the agent’s primary model does not support mid-conversation system injection, the API rejects the event with a `model_does_not_support_mid_conversation_system` validation error. The API does not check subagent models, because `system.message` lands on the primary thread only.

### System messages while a tool call is pending

While the session is idle with a `requires_action` stop reason, a `system.message` must trail a tool result event in the same request. If you send it on its own or with a `user.message`, the API rejects it until you resolve the pending tool events. In this state, a session with async tools can accept a `user.message` with a `system.message` after it. See [Send a message while calls are open](https://platform.claude.com/docs/en/managed-agents/async-tools-manage#send-a-message-while-calls-are-open).

## Next steps

<CardGroup cols={2}>
  <Card title="Preview responses with event deltas" icon="text" href="https://platform.claude.com/docs/en/managed-agents/event-deltas">
    Render the agent’s response text while the model is still generating it.
  </Card>

  <Card title="Inspect sessions and track usage" icon="magnifying-glass" href="https://platform.claude.com/docs/en/managed-agents/session-observability">
    Inspect a session in the Claude Console and read its token usage and list cost.
  </Card>

  <Card title="Subscribe to webhooks" icon="link" href="https://platform.claude.com/docs/en/managed-agents/webhooks">
    Get notified when major events occur without polling.
  </Card>

  <Card title="Event types" icon="book" href="https://platform.claude.com/docs/en/managed-agents/reference#event-types">
    Look up every event type a session can send or receive.
  </Card>
</CardGroup>