---
title: Session operations
url: https://platform.claude.com/docs/en/managed-agents/session-operations
description: Retrieve, list, update, archive, and delete Claude Managed Agents sessions.
featureMetadata:
  topic:
    title: Managed Agents
    url: https://platform.claude.com/docs/en/managed-agents/overview
  status: beta
  betaHeader: managed-agents-2026-04-01
  zdr:
    eligibility: not-eligible
    note: Not eligible for ZDR, except for self-hosted Managed Agents under Legacy ZDR. Sessions are stateful resources; transcripts persist until you delete them.
  supportedModels:
    - claude-fable-5-2
    - claude-mythos-5-2
    - claude-fable-5-1
    - claude-mythos-5-1
    - claude-fable-5
    - claude-mythos-5
    - claude-mythos-preview
    - claude-opus-5-6
    - claude-opus-5-5
    - claude-opus-5
    - claude-sonnet-5-6
    - claude-sonnet-5-5
    - claude-sonnet-5
    - claude-haiku-5-5
    - claude-haiku-4-5-20251001
    - claude-opus-4-8
    - claude-opus-4-7
    - claude-opus-4-6
    - claude-sonnet-4-6
    - claude-opus-4-5-20251101
  supportedPlatforms:
    Claude API: beta
    Amazon Bedrock: beta
    Claude Platform on AWS: beta
    Claude Models on Google Cloud (Anthropic managed): beta
---

Once a session exists, use these operations to read, update, archive, or delete it. See [Start a session](https://platform.claude.com/docs/en/managed-agents/sessions) for creating a session and sending it work.

## Session statuses

Sessions progress through these statuses. See [Start a session](https://platform.claude.com/docs/en/managed-agents/sessions) for the session lifecycle.

| Status | Description |
| ----- | ----- |
| `idle` | Agent is waiting for input, including user messages or tool confirmations. Sessions created without `initial_events` (java, php: `initialEvents`; csharp, go: `InitialEvents`) start in `idle`. A session can be `idle` while a [workflow run](https://platform.claude.com/docs/en/managed-agents/workflow-runs#while-a-run-is-open) is still open, so `idle` alone doesn’t mean that the work is done. See [Know when the work is done](https://platform.claude.com/docs/en/managed-agents/workflow-runs#know-when-the-work-is-done). |
| `running` | Agent is actively executing. |
| `rescheduling` | Transient error occurred, retrying automatically. |
| `terminated` | Session has ended, either because of an unrecoverable error or because it was archived. A session that completes its work goes `idle`, not `terminated`. |

## Updating the agent configuration

You can update a session’s `agent.tools` (csharp, go: `Agent.Tools`) and `agent.mcp_servers` (java, php: `agent.mcpServers`; csharp: `Agent.McpServers`; go: `Agent.MCPServers`), including permission policies and per-tool web settings such as [domain filters](https://platform.claude.com/docs/en/managed-agents/tools-web-restrictions#change-the-lists-mid-session), mid-session without creating a new agent version. Updates are session-local and do not apply to the underlying agent. Updated `allowed_domains` (java, php: `allowedDomains`; csharp, go: `AllowedDomains`) and `blocked_domains` (java, php: `blockedDomains`; csharp, go: `BlockedDomains`) apply to the rest of the session.

Only the agent’s `tools` (csharp, go: `Tools`) and `mcp_servers` (java, php: `mcpServers`; csharp: `McpServers`; go: `MCPServers`) can change after a session is created. To run a session with `model` (csharp, go: `Model`), `system` (csharp, go: `System`; ruby: `system_`), or `skills` (csharp, go: `Skills`) values other than the agent’s, use [agent configuration overrides](https://platform.claude.com/docs/en/managed-agents/sessions#override-agent-configuration-for-a-session) when you create the session. The agent’s model configuration, including its [`inference_geo`](https://platform.claude.com/docs/en/manage-claude/data-residency) pin, also can’t change mid-session: set the pin when you save the agent, or set or clear it for a single session with a `model` (csharp, go: `Model`) override when you create it. The agent’s configured `system` (csharp, go: `System`; ruby: `system_`) field is fixed for the session’s lifetime. On models that support it, you can still append system-level guidance mid-session by sending a [`system.message` event](https://platform.claude.com/docs/en/managed-agents/events-and-streaming#send-system-messages).

The semantics of a `tools` (csharp, go: `Tools`) or `mcp_servers` (java, php: `mcpServers`; csharp: `McpServers`; go: `MCPServers`) update are full replacement: the provided array is the new value. To preserve existing entries, `GET` the session, modify the array, and `POST` it back.

A session with async tools can stay `running` while the agent only waits. If you interrupt it to update the agent, you end the work that the agent waits for. See [how an interrupt works with async tools](https://platform.claude.com/docs/en/managed-agents/async-tools-manage#interrupt-the-agent).

The session must be `idle` to update the agent. To update the agent while the session is running, send a [`user.interrupt` event](https://platform.claude.com/docs/en/managed-agents/events-and-streaming#interrupt-the-agent) by itself and wait for the session to become `idle`. If a [workflow run](https://platform.claude.com/docs/en/managed-agents/workflow-runs#while-a-run-is-open) is open, whether it’s running or paused, the update returns a 400 error, even when the session is `idle`. An interrupt doesn’t end a run, so the update still fails after you interrupt the session. Send a `user.message` that [asks the agent to stop its runs](https://platform.claude.com/docs/en/managed-agents/workflow-runs#interrupt-a-session-with-runs-open), or wait until every run has ended.

<CodeGroup>
  ```bash cURL
  curl -sS --fail-with-body "https://api.anthropic.com/v1/sessions/$SESSION_ID" \
    -H "x-api-key: $ANTHROPIC_API_KEY" \
    -H "anthropic-version: 2026-10-21" \
    -H "anthropic-beta: managed-agents-2026-04-01" \
    -H "content-type: application/json" \
    -d '{
      "agent": {
        "tools": [
          {"type": "agent_toolset_20260401"},
          {"type": "mcp_toolset", "mcp_server_name": "linear"}
        ],
        "mcp_servers": [
          {"type": "url", "name": "linear", "url": "https://mcp.linear.app/sse"}
        ]
      }
    }'
  ```

  ```bash CLI
  ant beta:sessions update --session-id "$SESSION_ID" <<'YAML'
  agent:
    tools:
      - type: agent_toolset_20260401
      - type: mcp_toolset
        mcp_server_name: linear
    mcp_servers:
      - type: url
        name: linear
        url: https://mcp.linear.app/sse
  YAML
  ```

  ```python Python
  client.beta.sessions.update(
      session.id,
      agent={
          "tools": [
              {"type": "agent_toolset_20260401"},
              {"type": "mcp_toolset", "mcp_server_name": "linear"},
          ],
          "mcp_servers": [
              {"type": "url", "name": "linear", "url": "https://mcp.linear.app/sse"}
          ],
      },
  )
  ```

  ```typescript TypeScript
  await client.beta.sessions.update(session.id, {
    agent: {
      tools: [
        { type: "agent_toolset_20260401" },
        { type: "mcp_toolset", mcp_server_name: "linear" }
      ],
      mcp_servers: [{ type: "url", name: "linear", url: "https://mcp.linear.app/sse" }]
    }
  });
  ```

  ```csharp C#
  await client.Beta.Sessions.Update(session.ID, new()
  {
      Agent = new()
      {
          Tools =
          [
              new BetaManagedAgentsAgentToolset20260401Params(),
              new BetaManagedAgentsMcpToolsetParams { McpServerName = "linear" },
          ],
          McpServers =
          [
              new()
              {
                  Name = "linear",
                  Url = "https://mcp.linear.app/sse",
              },
          ],
      },
  });
  ```

  ```go Go
  _, err = client.Beta.Sessions.Update(ctx, session.ID, anthropic.BetaSessionUpdateParams{
  	Agent: anthropic.BetaManagedAgentsSessionAgentUpdateParam{
  		Tools: []anthropic.BetaManagedAgentsSessionAgentUpdateToolUnionParam{
  			{
  				OfAgentToolset20260401: &anthropic.BetaManagedAgentsAgentToolset20260401Params{},
  			},
  			{
  				OfMCPToolset: &anthropic.BetaManagedAgentsMCPToolsetParams{
  					MCPServerName: "linear",
  				},
  			},
  		},
  		MCPServers: []anthropic.BetaManagedAgentsURLMCPServerParams{
  			{
  				Name: "linear",
  				URL:  "https://mcp.linear.app/sse",
  			},
  		},
  	},
  })
  if err != nil {
  	panic(err)
  }
  ```

  ```java Java
  client.beta().sessions().update(
      session.id(),
      SessionUpdateParams.builder()
          .agent(BetaManagedAgentsSessionAgentUpdate.builder()
              .addTool(BetaManagedAgentsAgentToolset20260401Params.builder().build())
              .addTool(BetaManagedAgentsMcpToolsetParams.builder()
                  .mcpServerName("linear")
                  .build())
              .addMcpServer(BetaManagedAgentsUrlMcpServerParams.builder()
                  .name("linear")
                  .url("https://mcp.linear.app/sse")
                  .build())
              .build())
          .build()
  );
  ```

  ```php PHP
  $client->beta->sessions->update(
      $session->id,
      agent: BetaManagedAgentsSessionAgentUpdate::with(
          tools: [
              BetaManagedAgentsAgentToolset20260401Params::with(),
              BetaManagedAgentsMCPToolsetParams::with(mcpServerName: 'linear'),
          ],
          mcpServers: [
              BetaManagedAgentsURLMCPServerParams::with(
                  name: 'linear',
                  url: 'https://mcp.linear.app/sse',
              ),
          ],
      ),
  );
  ```

  ```ruby Ruby
  client.beta.sessions.update(
    session.id,
    agent: {
      tools: [
        {type: :agent_toolset_20260401},
        {type: :mcp_toolset, mcp_server_name: "linear"}
      ],
      mcp_servers: [
        {type: :url, name: "linear", url: "https://mcp.linear.app/sse"}
      ]
    }
  )
  ```

  ```rust Rust
  let linear = BetaManagedAgentsUrlMcpServerParams::builder()
      .name("linear")
      .url("https://mcp.linear.app/sse")
      .build();
  let update = BetaManagedAgentsSessionAgentUpdate::new()
      .add_tool(BetaManagedAgentsAgentToolParams::agent_toolset_20260401())
      .add_tool(BetaManagedAgentsAgentToolParams::mcp_toolset("linear"))
      .add_mcp_server(linear);
  let params = SessionUpdateParams::new(&session.id).agent(update);
  client.beta().sessions().update(params).await?;
  ```
</CodeGroup>

## Updating the session budget

A session [created with a budget](https://platform.claude.com/docs/en/managed-agents/sessions#set-a-session-budget) accepts two kinds of budget update: replacing the cap with a new `max_list_cost` (java, php: `maxListCost`; csharp, go: `MaxListCost`), and removing it by passing `"budget": null` (python: `budget=None`; typescript: `budget: null`; ruby: `budget: nil`; go: `Budget: param.NullStruct[anthropic.BetaManagedAgentsBudgetLimitParam]()`; java: `.budget(Optional.empty())`; csharp: `Budget = null`; php: `requestOptions: ['extraBodyParams' => ['budget' => null]]`; cli: `--budget null`; rust: `.budget(Nullable::Null)`). Both automatically resume work that paused when the session reached its cap. A replacement cap can be higher or lower than the current one, but it must be strictly greater than the session’s consumed list cost. Removal is one-way: a non-null `budget` (csharp, go: `Budget`) is accepted only on a session that currently has one. You therefore can’t re-add a removed budget or add one to a session created without it. See [Session budgets](https://platform.claude.com/docs/en/managed-agents/budgets#resume-a-session-at-its-budget) for request examples, the error behaviors, and what counts toward list cost.

## Retrieving a session

<CodeGroup>
  ```bash cURL
  curl -fsSL "https://api.anthropic.com/v1/sessions/$SESSION_ID" \
    -H "x-api-key: $ANTHROPIC_API_KEY" \
    -H "anthropic-version: 2026-10-21" \
    -H "anthropic-beta: managed-agents-2026-04-01"
  ```

  ```bash CLI
  ant beta:sessions retrieve --session-id "$SESSION_ID"
  ```

  ```python Python
  retrieved = client.beta.sessions.retrieve(session.id)
  print(f"Status: {retrieved.status}")
  ```

  ```typescript TypeScript
  const retrieved = await client.beta.sessions.retrieve(session.id);
  console.log(`Status: ${retrieved.status}`);
  ```

  ```csharp C#
  var retrieved = await client.Beta.Sessions.Retrieve(session.ID);
  Console.WriteLine($"Status: {retrieved.Status.Raw()}");
  ```

  ```go Go
  retrieved, err := client.Beta.Sessions.Get(ctx, session.ID, anthropic.BetaSessionGetParams{})
  if err != nil {
  	panic(err)
  }
  fmt.Printf("Status: %s\n", retrieved.Status)
  ```

  ```java Java
  var retrieved = client.beta().sessions().retrieve(session.id());
  IO.println("Status: " + retrieved.status());
  ```

  ```php PHP
  $retrieved = $client->beta->sessions->retrieve($session->id);
  echo "Status: {$retrieved->status}\n";
  ```

  ```ruby Ruby
  retrieved = client.beta.sessions.retrieve(session.id)
  puts "Status: #{retrieved.status}"
  ```

  ```rust Rust
  let retrieved = client.beta().sessions().retrieve(&session.id).await?;
  println!("Status: {}", retrieved.status);
  ```
</CodeGroup>

## Listing sessions

Results from `GET /v1/sessions` are paginated. Use the `limit` query parameter to control the page size. Each response includes a `next_page` cursor; pass it as the `page` parameter on the next request to fetch the following page. `next_page` is `null` when there are no more results.

To go back a page, pass `prev_page` as the `page` parameter. `prev_page` is `null` when you’re on the first page.

A `page` cursor is opaque and encodes the `order` of the request that produced it. The `order` query parameter sets the sort direction of the results, `asc` or `desc` by creation time; the default is `desc` (newest first). Reusing a cursor with a different `order` returns a 400 error, as does changing a `created_at` filter so that it excludes the cursor’s position. Other query parameters, including the remaining filters and `limit`, can change between paginated requests. For the pagination fields shared across list endpoints, see [Pagination](https://platform.claude.com/docs/en/api/overview#pagination).

<CodeGroup>
  ```bash cURL
  curl -sS --fail-with-body \
    "https://api.anthropic.com/v1/sessions?agent_id=$AGENT_ID&limit=1" \
    -H "x-api-key: $ANTHROPIC_API_KEY" \
    -H "anthropic-version: 2026-10-21" \
    -H "anthropic-beta: managed-agents-2026-04-01"
  # Pass next_page back as the page query parameter to fetch the next page,
  # or prev_page to go back.
  ```

  ```bash CLI
  # --format raw returns one page envelope with its prev_page and next_page
  # cursors. The default output auto-paginates and emits only the sessions.
  ant beta:sessions list --agent-id "$AGENT_ID" --limit 1 --format raw
  # Pass next_page back as --page to fetch the next page, or prev_page to go back.
  ```

  ```python Python
  # Set `limit` low so the results span more than one page.
  first_page = client.beta.sessions.list(limit=1, agent_id=agent.id)
  # `prev_page` is None on the first page; `next_page` is None on the last.
  print(f"prev_page: {first_page.prev_page}")
  print(f"next_page: {first_page.next_page}")

  # Pass `next_page` back as `page` to fetch the next page.
  second_page = client.beta.sessions.list(
      limit=1, agent_id=agent.id, page=first_page.next_page
  )
  for listed_session in second_page.data:
      print(f"{listed_session.id}: {listed_session.status}")

  # Pass `prev_page` back as `page` to return to the previous page.
  previous_page = client.beta.sessions.list(
      limit=1, agent_id=agent.id, page=second_page.prev_page
  )
  for listed_session in previous_page.data:
      print(f"{listed_session.id}: {listed_session.status}")
  # For forward-only iteration, the page object is also directly iterable.
  ```

  ```typescript TypeScript
  const firstPage = await client.beta.sessions.list({ limit: 1, agent_id: agent.id });
  // prev_page is null on the first page; next_page is set when more sessions exist.
  console.log(`prev_page: ${firstPage.prev_page}`);
  console.log(`next_page: ${firstPage.next_page}`);

  // Pass next_page as the `page` cursor to fetch the second page.
  const secondPage = await client.beta.sessions.list({
    limit: 1,
    agent_id: agent.id,
    page: firstPage.next_page
  });
  for (const listedSession of secondPage.data) {
    console.log(`Page 2 has ${listedSession.id}: ${listedSession.status}`);
  }

  // Pass the second page's prev_page cursor to step back to the first page.
  const previousPage = await client.beta.sessions.list({
    limit: 1,
    agent_id: agent.id,
    page: secondPage.prev_page
  });
  for (const listedSession of previousPage.data) {
    console.log(`Back on page 1: ${listedSession.id} is ${listedSession.status}`);
  }
  // For forward-only iteration, the page object is also directly iterable.
  ```

  ```csharp C#
  // The SessionListPage that `List` returns exposes the items but not the
  // pagination cursors. To read `prev_page` / `next_page`, deserialize the raw
  // response into SessionListPageResponse instead.
  using var page1Response = await client.Beta.Sessions.WithRawResponse.List(
      new SessionListParams { Limit = 1, AgentID = agent.ID }
  );
  var page1 = await page1Response.Deserialize<SessionListPageResponse>();
  Console.WriteLine($"prev_page: {page1.PrevPage ?? "null"}");
  Console.WriteLine($"next_page: {page1.NextPage ?? "null"}");

  // Advance: pass `next_page` from page 1 as the `page` cursor.
  using var page2Response = await client.Beta.Sessions.WithRawResponse.List(
      new SessionListParams { Limit = 1, AgentID = agent.ID, Page = page1.NextPage }
  );
  var page2 = await page2Response.Deserialize<SessionListPageResponse>();
  foreach (var listedSession in page2.Data ?? [])
  {
      Console.WriteLine($"Page 2: {listedSession.ID}: {listedSession.Status.Raw()}");
  }

  // Go back: pass `prev_page` from page 2 as the same `page` cursor.
  using var previousPageResponse = await client.Beta.Sessions.WithRawResponse.List(
      new SessionListParams { Limit = 1, AgentID = agent.ID, Page = page2.PrevPage }
  );
  var previousPage = await previousPageResponse.Deserialize<SessionListPageResponse>();
  foreach (var listedSession in previousPage.Data ?? [])
  {
      Console.WriteLine($"Back to page 1: {listedSession.ID}: {listedSession.Status.Raw()}");
  }
  // For forward-only iteration, (await client.Beta.Sessions.List(...)).Paginate() returns an IAsyncEnumerable that auto-follows next_page.
  ```

  ```go Go
  // Page 1: prev_page is empty because nothing precedes the first page.
  firstPage, err := client.Beta.Sessions.List(ctx, anthropic.BetaSessionListParams{
  	AgentID: anthropic.String(agent.ID),
  	Limit:   anthropic.Int(1),
  })
  if err != nil {
  	panic(err)
  }
  fmt.Printf("Page 1 prev_page: %q\n", firstPage.PrevPage)
  fmt.Printf("Page 1 next_page: %q\n", firstPage.NextPage)

  // Advance: pass next_page as the Page cursor to fetch page 2.
  secondPage, err := client.Beta.Sessions.List(ctx, anthropic.BetaSessionListParams{
  	AgentID: anthropic.String(agent.ID),
  	Limit:   anthropic.Int(1),
  	Page:    anthropic.String(firstPage.NextPage),
  })
  if err != nil {
  	panic(err)
  }
  for _, listedSession := range secondPage.Data {
  	fmt.Printf("Page 2: %s: %s\n", listedSession.ID, listedSession.Status)
  }

  // Go back: page 2's prev_page is the cursor for the page before it.
  previousPage, err := client.Beta.Sessions.List(ctx, anthropic.BetaSessionListParams{
  	AgentID: anthropic.String(agent.ID),
  	Limit:   anthropic.Int(1),
  	Page:    anthropic.String(secondPage.PrevPage),
  })
  if err != nil {
  	panic(err)
  }
  for _, listedSession := range previousPage.Data {
  	fmt.Printf("Back to page 1: %s: %s\n", listedSession.ID, listedSession.Status)
  }
  // For forward-only iteration, use ListAutoPaging to auto-follow next_page.
  ```

  ```java Java
  var params = SessionListParams.builder()
      .agentId(agent.id())
      .limit(1)
      .build();
  var firstPage = client.beta().sessions().list(params);
  for (var listedSession : firstPage.data()) {
      IO.println(listedSession.id() + ": " + listedSession.status());
  }
  // prev_page is an empty Optional on the first page; next_page points to page 2.
  IO.println("prev_page: " + firstPage.response().prevPage());
  IO.println("next_page: " + firstPage.response().nextPage());

  // Advance by passing next_page as the page cursor.
  var nextCursor = firstPage.response().nextPage().orElseThrow();
  var secondPage = client.beta().sessions().list(params.toBuilder()
      .page(nextCursor)
      .build());

  // Go back by passing prev_page as the same page cursor.
  var prevCursor = secondPage.response().prevPage().orElseThrow();
  var previousPage = client.beta().sessions().list(params.toBuilder()
      .page(prevCursor)
      .build());
  // Back on the first page, so prev_page is empty again.
  IO.println("prev_page: " + previousPage.response().prevPage());
  // For forward-only iteration, page.autoPager() returns an Iterable that auto-follows next_page.
  ```

  ```php PHP
  // Page 1: prevPage is null because nothing precedes the first page.
  $firstPage = $client->beta->sessions->list(agentID: $agent->id, limit: 1);
  echo 'Page 1 prev_page: ' . ($firstPage->prevPage ?? 'null') . "\n";
  echo 'Page 1 next_page: ' . ($firstPage->nextPage ?? 'null') . "\n";

  // Advance: pass nextPage back as the `page` cursor to fetch page 2.
  $secondPage = $client->beta->sessions->list(
      agentID: $agent->id,
      limit: 1,
      page: $firstPage->nextPage,
  );
  foreach ($secondPage->getItems() as $listedSession) {
      echo "Page 2: {$listedSession->id}: {$listedSession->status}\n";
  }

  // Go back: page 2's prevPage is the cursor for the page before it.
  $previousPage = $client->beta->sessions->list(
      agentID: $agent->id,
      limit: 1,
      page: $secondPage->prevPage,
  );
  foreach ($previousPage->getItems() as $listedSession) {
      echo "Back to page 1: {$listedSession->id}: {$listedSession->status}\n";
  }
  // For forward-only iteration, $page->pagingEachItem() yields every session across pages.
  ```

  ```ruby Ruby
  first_page = client.beta.sessions.list(agent_id: agent.id, limit: 1)
  first_page.data.each do |listed_session|
    puts "#{listed_session.id}: #{listed_session.status}"
  end

  # `prev_page` is nil on the first page. The next-page cursor is exposed as
  # `next_page_` (trailing underscore) because plain `next_page` is the helper
  # method that fetches the next page object for you.
  puts "prev_page: #{first_page.prev_page.inspect}"
  puts "next_page: #{first_page.next_page_.inspect}"

  # Pass either cursor back as `page` to move through the list in both directions.
  second_page = client.beta.sessions.list(
    agent_id: agent.id,
    limit: 1,
    page: first_page.next_page_
  )
  back_to_first = client.beta.sessions.list(
    agent_id: agent.id,
    limit: 1,
    page: second_page.prev_page
  )
  back_to_first.data.each do |listed_session|
    puts "#{listed_session.id}: #{listed_session.status}"
  end
  # For forward-only iteration, page.auto_paging_each auto-follows next_page.
  ```

  ```rust Rust
  let sessions = client.beta().sessions();

  // Set `limit` low so the results span more than one page.
  let params = SessionListParams::new().limit(1).agent_id(&agent.id);
  let first_page = sessions.list(&params).await?;
  // `prev_cursor()` is None on the first page; `next_cursor()` is None on the last.
  println!("prev_page: {:?}", first_page.prev_cursor());
  println!("next_page: {:?}", first_page.next_cursor());

  // Pass `next_cursor()` back as `page` to fetch the next page.
  if let Some(cursor) = first_page.next_cursor() {
      let second_page = sessions.list(params.clone().page(cursor)).await?;
      for listed_session in &second_page.data {
          println!("{}: {}", listed_session.id, listed_session.status);
      }

      // Pass `prev_cursor()` back as `page` to return to the previous page.
      if let Some(cursor) = second_page.prev_cursor() {
          let previous_page = sessions.list(params.page(cursor)).await?;
          for listed_session in &previous_page.data {
              println!("{}: {}", listed_session.id, listed_session.status);
          }
      }
  }
  ```
</CodeGroup>

## Archiving a session

Archive a session to prevent new events from being sent while preserving its history. A `running` session cannot be archived; to archive one, send a [`user.interrupt` event](https://platform.claude.com/docs/en/managed-agents/events-and-streaming#interrupt-the-agent) by itself and wait for the session to become `idle`. If a [workflow run](https://platform.claude.com/docs/en/managed-agents/workflow-runs#while-a-run-is-open) is open, archiving might return a 400 error, even when the session is `idle`, or it might succeed and end the run. Before you archive, send a `user.message` that [asks the agent to stop its runs](https://platform.claude.com/docs/en/managed-agents/workflow-runs#interrupt-a-session-with-runs-open), or wait until each run has ended. Then archive the session once it’s `idle`.

<CodeGroup>
  ```bash cURL
  curl -fsSL -X POST "https://api.anthropic.com/v1/sessions/$SESSION_ID/archive" \
    -H "x-api-key: $ANTHROPIC_API_KEY" \
    -H "anthropic-version: 2026-10-21" \
    -H "anthropic-beta: managed-agents-2026-04-01"
  ```

  ```bash CLI
  ant beta:sessions archive --session-id "$SESSION_ID"
  ```

  ```python Python
  client.beta.sessions.archive(session.id)
  ```

  ```typescript TypeScript
  await client.beta.sessions.archive(session.id);
  ```

  ```csharp C#
  await client.Beta.Sessions.Archive(session.ID);
  ```

  ```go Go
  _, err = client.Beta.Sessions.Archive(ctx, session.ID, anthropic.BetaSessionArchiveParams{})
  if err != nil {
  	panic(err)
  }
  ```

  ```java Java
  client.beta().sessions().archive(session.id());
  ```

  ```php PHP
  $client->beta->sessions->archive($session->id);
  ```

  ```ruby Ruby
  client.beta.sessions.archive(session.id)
  ```

  ```rust Rust
  client.beta().sessions().archive(&session.id).await?;
  ```
</CodeGroup>

## Deleting a session

Deleting a session is permanent. It deletes the session’s record, events, and associated sandbox. A `running` session cannot be deleted; to delete one, send a [`user.interrupt` event](https://platform.claude.com/docs/en/managed-agents/events-and-streaming#interrupt-the-agent) by itself and wait for the session to become `idle`. If a [workflow run](https://platform.claude.com/docs/en/managed-agents/workflow-runs#while-a-run-is-open) is open, deleting might return a 400 error, even when the session is `idle`, or it might succeed. After a delete that succeeds, no `workflow_run` event reports the end of the session’s runs. Before you delete, send a `user.message` that [asks the agent to stop its runs](https://platform.claude.com/docs/en/managed-agents/workflow-runs#interrupt-a-session-with-runs-open), or wait until each run has ended. Then delete the session once it’s `idle`.

Memory stores, vaults, skills, environments, and agents are independent resources and are not affected by session deletion. Files you uploaded through the Files API are also unaffected, but files the session itself produced are scoped to it and are permanently deleted along with its filesystem. Download anything you need to keep before deleting the session. An output file written at the end of the last turn can take a few seconds after the session goes idle to appear in the [session’s file list](https://platform.claude.com/docs/en/managed-agents/files#listing-and-downloading-session-files), so check that the files you expect are listed first.

<CodeGroup>
  ```bash cURL
  curl -fsSL -X DELETE "https://api.anthropic.com/v1/sessions/$SESSION_ID" \
    -H "x-api-key: $ANTHROPIC_API_KEY" \
    -H "anthropic-version: 2026-10-21" \
    -H "anthropic-beta: managed-agents-2026-04-01"
  ```

  ```bash CLI
  ant beta:sessions delete --session-id "$SESSION_ID"
  ```

  ```python Python
  client.beta.sessions.delete(session.id)
  ```

  ```typescript TypeScript
  await client.beta.sessions.delete(session.id);
  ```

  ```csharp C#
  await client.Beta.Sessions.Delete(session.ID);
  ```

  ```go Go
  _, err = client.Beta.Sessions.Delete(ctx, session.ID, anthropic.BetaSessionDeleteParams{})
  if err != nil {
  	panic(err)
  }
  ```

  ```java Java
  client.beta().sessions().delete(session.id());
  ```

  ```php PHP
  $client->beta->sessions->delete($session->id);
  ```

  ```ruby Ruby
  client.beta.sessions.delete(session.id)
  ```

  ```rust Rust
  client.beta().sessions().delete(&session.id).await?;
  ```
</CodeGroup>