---
title: Start a session
url: https://platform.claude.com/docs/en/managed-agents/sessions
description: Create a session to run your agent and start running tasks.
featureMetadata:
  topic:
    title: Managed Agents
    url: https://platform.claude.com/docs/en/managed-agents/overview
  status: beta
  betaHeader: managed-agents-2026-04-01
  zdr:
    eligibility: not-eligible
    note: Not eligible for ZDR, except for self-hosted Managed Agents under Legacy ZDR. Sessions are stateful resources; transcripts persist until you delete them.
  supportedModels:
    - claude-fable-5-2
    - claude-mythos-5-2
    - claude-fable-5-1
    - claude-mythos-5-1
    - claude-fable-5
    - claude-mythos-5
    - claude-mythos-preview
    - claude-opus-5-6
    - claude-opus-5-5
    - claude-opus-5
    - claude-sonnet-5-6
    - claude-sonnet-5-5
    - claude-sonnet-5
    - claude-haiku-5-5
    - claude-haiku-4-5-20251001
    - claude-opus-4-8
    - claude-opus-4-7
    - claude-opus-4-6
    - claude-sonnet-4-6
    - claude-opus-4-5-20251101
  supportedPlatforms:
    Claude API: beta
    Amazon Bedrock: beta
    Claude Platform on AWS: beta
    Claude Models on Google Cloud (Anthropic managed): beta
---

A session is an agent instance within an environment. Each session references an [agent](https://platform.claude.com/docs/en/managed-agents/agent-setup) and an [environment](https://platform.claude.com/docs/en/managed-agents/environments) (both created separately), and maintains conversation history across multiple interactions. Sessions follow a two-step lifecycle: first [create the session](https://platform.claude.com/docs/en/managed-agents/sessions#creating-a-session), then [send a user event](https://platform.claude.com/docs/en/managed-agents/sessions#starting-the-session) to start work. You can also collapse both steps into one call with [`initial_events` (java, php: `initialEvents`; csharp, go: `InitialEvents`)](https://platform.claude.com/docs/en/managed-agents/sessions#seed-the-session-with-initial-events).

On Amazon Bedrock, most of this page’s samples need changes and some sections don’t apply, so read [Claude Managed Agents for Amazon Bedrock](https://platform.claude.com/docs/en/managed-agents/amazon-bedrock#what-differs-from-the-other-guides) first.

## Creating a session

A session requires an `agent` ID and an `environment` ID. Agents are versioned resources; passing in the `agent` (csharp, go: `Agent`) ID as a string creates the session with the latest agent version.

<CodeGroup>
  ```bash cURL
  curl -fsSL https://api.anthropic.com/v1/sessions \
    -H "x-api-key: $ANTHROPIC_API_KEY" \
    -H "anthropic-version: 2026-10-21" \
    -H "anthropic-beta: managed-agents-2026-04-01" \
    -H "content-type: application/json" \
    -d '{
      "agent": "'"$AGENT_ID"'",
      "environment_id": "'"$ENVIRONMENT_ID"'"
    }'
  ```

  ```bash CLI
  ant beta:sessions create --agent "$AGENT_ID" --environment-id "$ENVIRONMENT_ID"
  ```

  ```python Python
  session = client.beta.sessions.create(
      agent=agent.id,
      environment_id=environment.id,
  )
  ```

  ```typescript TypeScript
  const session = await client.beta.sessions.create({
    agent: agent.id,
    environment_id: environment.id
  });
  ```

  ```csharp C#
  var session = await client.Beta.Sessions.Create(new()
  {
      Agent = agent.ID,
      EnvironmentID = environment.ID,
  });
  ```

  ```go Go
  session, err := client.Beta.Sessions.New(ctx, anthropic.BetaSessionNewParams{
  	Agent: anthropic.BetaSessionNewParamsAgentUnion{
  		OfString: anthropic.String(agent.ID),
  	},
  	EnvironmentID: environment.ID,
  })
  if err != nil {
  	panic(err)
  }
  ```

  ```java Java
  var session = client.beta().sessions().create(SessionCreateParams.builder()
      .agent(agent.id())
      .environmentId(environment.id())
      .build());
  ```

  ```php PHP
  $session = $client->beta->sessions->create(
      agent: $agent->id,
      environmentID: $environment->id,
  );
  ```

  ```ruby Ruby
  session = client.beta.sessions.create(
    agent: agent.id,
    environment_id: environment.id
  )
  ```

  ```rust Rust
  let params = SessionCreateParams::builder()
      .agent(&agent.id)
      .environment_id(&environment.id)
      .build();
  let session = client.beta().sessions().create(params).await?;
  ```
</CodeGroup>

To pin a session to a specific agent version, pass an object. This lets you control exactly which version runs and stage rollouts of new versions independently.

<CodeGroup>
  ```bash cURL
  curl -fsSL https://api.anthropic.com/v1/sessions \
    -H "x-api-key: $ANTHROPIC_API_KEY" \
    -H "anthropic-version: 2026-10-21" \
    -H "anthropic-beta: managed-agents-2026-04-01" \
    -H "content-type: application/json" \
    -d '{
      "agent": {"type": "agent", "id": "'"$AGENT_ID"'", "version": 1},
      "environment_id": "'"$ENVIRONMENT_ID"'"
    }'
  ```

  ```bash CLI
  ant beta:sessions create <<YAML
  agent:
    type: agent
    id: $AGENT_ID
    version: 1
  environment_id: $ENVIRONMENT_ID
  YAML
  ```

  ```python Python
  pinned_session = client.beta.sessions.create(
      agent={"type": "agent", "id": agent.id, "version": 1},
      environment_id=environment.id,
  )
  ```

  ```typescript TypeScript
  const pinnedSession = await client.beta.sessions.create({
    agent: { type: "agent", id: agent.id, version: 1 },
    environment_id: environment.id
  });
  ```

  ```csharp C#
  var pinnedSession = await client.Beta.Sessions.Create(new()
  {
      Agent = new BetaManagedAgentsAgentParams
      {
          ID = agent.ID,
          Version = 1,
      },
      EnvironmentID = environment.ID,
  });
  ```

  ```go Go
  pinnedSession, err := client.Beta.Sessions.New(ctx, anthropic.BetaSessionNewParams{
  	Agent: anthropic.BetaSessionNewParamsAgentUnion{
  		OfBetaManagedAgentsAgent: &anthropic.BetaManagedAgentsAgentParams{
  			ID:      agent.ID,
  			Version: anthropic.Int(1),
  		},
  	},
  	EnvironmentID: environment.ID,
  })
  if err != nil {
  	panic(err)
  }
  ```

  ```java Java
  var pinnedSession = client.beta().sessions().create(SessionCreateParams.builder()
      .agent(BetaManagedAgentsAgentParams.builder()
          .id(agent.id())
          .version(1)
          .build())
      .environmentId(environment.id())
      .build());
  ```

  ```php PHP
  $pinnedSession = $client->beta->sessions->create(
      agent: ['type' => 'agent', 'id' => $agent->id, 'version' => 1],
      environmentID: $environment->id,
  );
  ```

  ```ruby Ruby
  pinned_session = client.beta.sessions.create(
    agent: {type: :agent, id: agent.id, version: 1},
    environment_id: environment.id
  )
  ```

  ```rust Rust
  let params = SessionCreateParams::builder()
      .agent(BetaManagedAgentsAgentParams::new(&agent.id).version(1))
      .environment_id(&environment.id)
      .build();
  let pinned_session = client.beta().sessions().create(params).await?;
  ```
</CodeGroup>

### Seed the session with initial events

You can create a session and start its work in one call. `initial_events` (java, php: `initialEvents`; csharp, go: `InitialEvents`) is an optional array of initial [events](https://platform.claude.com/docs/en/managed-agents/reference#event-types) to send to the session at creation, processed in order. It supports `user.message` and [`user.define_outcome`](https://platform.claude.com/docs/en/managed-agents/define-outcomes) events, and accepts a maximum of 50 events. A non-empty list starts the agent loop in the same call: the session is created directly in the `running` status, with no further request.

The following example creates a session with a single `user.message` in `initial_events` (java, php: `initialEvents`; csharp, go: `InitialEvents`):

<CodeGroup>
  ```bash cURL
  curl -fsSL https://api.anthropic.com/v1/sessions \
    -H "x-api-key: $ANTHROPIC_API_KEY" \
    -H "anthropic-version: 2026-10-21" \
    -H "anthropic-beta: managed-agents-2026-04-01" \
    -H "content-type: application/json" \
    -d '{
      "agent": "'"$AGENT_ID"'",
      "environment_id": "'"$ENVIRONMENT_ID"'",
      "initial_events": [
        {
          "type": "user.message",
          "content": [{"type": "text", "text": "List the files in the working directory."}]
        }
      ]
    }'
  ```

  ```bash CLI
  ant beta:sessions create <<YAML
  agent: $AGENT_ID
  environment_id: $ENVIRONMENT_ID
  initial_events:
    - type: user.message
      content:
        - type: text
          text: List the files in the working directory.
  YAML
  ```

  ```python Python
  seeded_session = client.beta.sessions.create(
      agent=agent.id,
      environment_id=environment.id,
      initial_events=[
          {
              "type": "user.message",
              "content": [
                  {"type": "text", "text": "List the files in the working directory."}
              ],
          },
      ],
  )
  # initial_events are not echoed on the create response; read them back
  # from the session's event list.
  for event in client.beta.sessions.events.list(seeded_session.id):
      if event.type == "user.message":
          for block in event.content:
              if block.type == "text":
                  print(f"Seeded event: {block.text}")
  ```

  ```typescript TypeScript
  const seededSession = await client.beta.sessions.create({
    agent: agent.id,
    environment_id: environment.id,
    initial_events: [
      {
        type: "user.message",
        content: [{ type: "text", text: "List the files in the working directory." }]
      }
    ]
  });

  // initial_events are not echoed on the create response; list the session's
  // events to read the seeded message back.
  for await (const event of client.beta.sessions.events.list(seededSession.id)) {
    if (event.type === "user.message") {
      for (const block of event.content) {
        if (block.type === "text") {
          console.log(`Seeded event: ${block.text}`);
        }
      }
    }
  }
  ```

  ```csharp C#
  var seededSession = await client.Beta.Sessions.Create(new()
  {
      Agent = agent.ID,
      EnvironmentID = environment.ID,
      InitialEvents =
      [
          new BetaManagedAgentsUserMessageEventParams
          {
              Content =
              [
                  new BetaManagedAgentsTextBlock
                  {
                      Text = "List the files in the working directory.",
                  },
              ],
          },
      ],
  });
  // initial_events are not echoed on the create response; read them back
  // from the session's event list.
  var seededEvents = await client.Beta.Sessions.Events.List(seededSession.ID);
  await foreach (var sessionEvent in seededEvents.Paginate())
  {
      if (sessionEvent.TryPickUserMessage(out var userMessage))
      {
          foreach (var contentBlock in userMessage.Content)
          {
              if (contentBlock.TryPickBetaManagedAgentsTextBlock(out var textBlock))
              {
                  Console.WriteLine($"Seeded event: {textBlock.Text}");
              }
          }
      }
  }
  ```

  ```go Go
  seededSession, err := client.Beta.Sessions.New(ctx, anthropic.BetaSessionNewParams{
  	Agent: anthropic.BetaSessionNewParamsAgentUnion{
  		OfString: anthropic.String(agent.ID),
  	},
  	EnvironmentID: environment.ID,
  	InitialEvents: []anthropic.BetaSessionNewParamsInitialEventUnion{{
  		OfUserMessage: &anthropic.BetaManagedAgentsUserMessageEventParams{
  			Content: []anthropic.BetaManagedAgentsUserMessageEventParamsContentUnion{{
  				OfText: &anthropic.BetaManagedAgentsTextBlockParam{
  					Text: "List the files in the working directory.",
  				},
  			}},
  		},
  	}},
  })
  if err != nil {
  	panic(err)
  }
  // initial_events are not echoed on the create response, so list the
  // session's events to read the seeded user.message back.
  seededEvents, err := client.Beta.Sessions.Events.List(ctx, seededSession.ID, anthropic.BetaSessionEventListParams{})
  if err != nil {
  	panic(err)
  }
  for _, event := range seededEvents.Data {
  	if event.Type != "user.message" {
  		continue
  	}
  	for _, contentBlock := range event.AsUserMessage().Content {
  		if contentBlock.Type == "text" {
  			fmt.Printf("Seeded event: %s\n", contentBlock.AsText().Text)
  		}
  	}
  }
  ```

  ```java Java
  var seededSession = client.beta().sessions().create(SessionCreateParams.builder()
      .agent(agent.id())
      .environmentId(environment.id())
      .addInitialEvent(BetaManagedAgentsUserMessageEventParams.builder()
          .addTextContent("List the files in the working directory.")
          .build())
      .build());
  // initial_events are not echoed on the create response; list the
  // session's events to read the seeded user.message back.
  for (var event : client.beta().sessions().events().list(seededSession.id()).autoPager()) {
      if (event.isUserMessage()) {
          for (var contentBlock : event.asUserMessage().content()) {
              if (contentBlock.isText()) {
                  IO.println("Seeded event: " + contentBlock.asText().text());
              }
          }
      }
  }
  ```

  ```php PHP
  $seededSession = $client->beta->sessions->create(
      agent: $agent->id,
      environmentID: $environment->id,
      initialEvents: [
          [
              'type' => 'user.message',
              'content' => [['type' => 'text', 'text' => 'List the files in the working directory.']],
          ],
      ],
  );

  // initial_events are not echoed on the create response; read them back
  // from the session's event list.
  $seededEvents = $client->beta->sessions->events->list($seededSession->id);
  foreach ($seededEvents->getItems() as $event) {
      if ($event->type === 'user.message') {
          echo "Seeded event: {$event->content[0]->text}\n";
      }
  }
  ```

  ```ruby Ruby
  seeded_session = client.beta.sessions.create(
    agent: agent.id,
    environment_id: environment.id,
    initial_events: [
      {
        type: :"user.message",
        content: [{type: :text, text: "List the files in the working directory."}]
      }
    ]
  )

  # initial_events are not echoed on the create response; read them back from
  # the session's event list.
  client.beta.sessions.events.list(seeded_session.id).auto_paging_each do |event|
    next unless event.type == :"user.message"
    event.content.each do |block|
      puts "Seeded event: #{block.text}" if block.type == :text
    end
  end
  ```

  ```rust Rust
  use anthropic::types::beta::sessions::events::{
      BetaManagedAgentsSessionEvent as Event, BetaManagedAgentsUserContentBlock as Block,
  };

  let task = "List the files in the working directory.";
  let params = SessionCreateParams::builder()
      .agent(&agent.id)
      .environment_id(&environment.id)
      .add_initial_event(BetaManagedAgentsUserMessageEventParams::new(task))
      .build();
  let seeded_session = client.beta().sessions().create(params).await?;

  // initial_events are not echoed on the create response; read them back
  // from the session's event list.
  let events = client.beta().sessions().events();
  let mut history = events.list(&seeded_session.id).auto_pager();
  while let Some(event) = history.try_next().await? {
      if let Event::UserMessage(event) = event {
          for block in event.content {
              if let Block::Text(block) = block {
                  println!("Seeded event: {}", block.text);
              }
          }
      }
  }
  ```
</CodeGroup>

`initial_events` (java, php: `initialEvents`; csharp, go: `InitialEvents`) are not echoed on the create response. To see the seeded message, list the session’s events.

No other event type is accepted. Events that respond to an agent turn (`user.tool_confirmation`, `user.tool_result`, and `user.custom_tool_result`) aren’t accepted because no agent turn exists yet, and `user.interrupt` isn’t accepted because there is no turn to stop. Unlike `initial_events` (java, php: `initialEvents`; csharp, go: `InitialEvents`) on a scheduled deployment, a session’s `initial_events` (java, php: `initialEvents`; csharp, go: `InitialEvents`) don’t accept `system.message`.

Each event in `initial_events` (java, php: `initialEvents`; csharp, go: `InitialEvents`) is validated and persisted before the create response returns, in list order, with a server-assigned ID, exactly as if you had posted it to the [send events](https://platform.claude.com/docs/en/managed-agents/events-and-streaming#send-events) endpoint immediately after creation. Per-event content rules are also the same as on that endpoint. An empty list is equivalent to omitting the field. Validation is all-or-nothing: if any event fails validation, the whole request is rejected and no session is created.

The create request is rejected in the following cases:

| Condition | Status |
| ----- | ----- |
| More than one `user.define_outcome` event | 400 |
| A `user.define_outcome` event without a `rubric` | 400 |
| More than 100 file-sourced [`document` content blocks](https://platform.claude.com/docs/en/build-with-claude/files#document-blocks) across the whole list | 400 |
| A request body over 32 MB | 413 |

A `user.define_outcome` event in `initial_events` (java, php: `initialEvents`; csharp, go: `InitialEvents`) is accepted under the same conditions as sending one to an existing session; see [Define outcomes](https://platform.claude.com/docs/en/managed-agents/define-outcomes).

### Override agent configuration for a session

You can pass `agent` (csharp, go: `Agent`) in three forms: an agent ID string, a pinned-version object (`type: "agent"`), or an overrides object (`type: "agent_with_overrides"`). The overrides form changes parts of the agent’s configuration for a single session. Use it to try a different model or grant an extra tool in one session without versioning the agent. For the overrides form, pass the agent’s `id` (csharp, go: `ID`) and optionally a `version` (csharp, go: `Version`) (omit `version` (csharp, go: `Version`) to use the agent’s latest version). Then include any of `model` (csharp, go: `Model`), `system` (csharp, go: `System`; ruby: `system_`), `tools` (csharp, go: `Tools`), `mcp_servers` (java, php: `mcpServers`; csharp: `McpServers`; go: `MCPServers`), or `skills` (csharp, go: `Skills`) with the values the session should use.

Each overridable field follows the same three rules:

* **Omit the field:** The session inherits the value from the agent version it references.

* **Set the field to `null`, or to an empty array for list fields:** The session runs with that field cleared. This rule applies in full to `system` (csharp, go: `System`; ruby: `system_`) and `skills` (csharp, go: `Skills`). There are three exceptions:

  * `model` (csharp, go: `Model`) is never clearable. A session always needs a model, so setting `model` (csharp, go: `Model`) to `null` returns a 400 `agent_model_required` error.
  * Clearing `tools` (csharp, go: `Tools`) returns a 400 error when the session’s effective `skills` (csharp, go: `Skills`) is non-empty, because skills require the `read` tool. Otherwise, setting `tools` (csharp, go: `Tools`) to `null` or to an empty array clears the field.
  * Clearing `mcp_servers` (java, php: `mcpServers`; csharp: `McpServers`; go: `MCPServers`) returns a 400 error when the session’s effective `tools` (csharp, go: `Tools`) still contains an `mcp_toolset` that references one of the agent’s servers. Override `tools` (csharp, go: `Tools`) in the same request to remove those `mcp_toolset` entries, then clear `mcp_servers` (java, php: `mcpServers`; csharp: `McpServers`; go: `MCPServers`).

* **Set the field to a value:** The value replaces the agent’s value in full. Overrides never merge with the agent’s configuration, so a `tools` (csharp, go: `Tools`) override must list every tool the session should have. Likewise, a `model` (csharp, go: `Model`) override replaces the agent’s `model` (csharp, go: `Model`) object in full, so the agent’s own `effort` (csharp, go: `Effort`) isn’t carried over. To run the session at a specific effort level, set `effort` (csharp, go: `Effort`) inside the override’s `model` (csharp, go: `Model`) object. A level the model doesn’t support returns a 400 error, and a `model` (csharp, go: `Model`) override without `effort` (csharp, go: `Effort`) runs at that model’s default effort level.

Overrides apply only to the session you create. They do not modify the agent resource or create a new agent version, so other sessions that reference the same agent are unaffected.

In the response, the `agent` (csharp, go: `Agent`) object reflects the configuration the session runs with after the overrides are applied. Its `id` (csharp, go: `ID`) and `version` (csharp, go: `Version`) still identify the agent and version the overrides are applied to. This lets you trace a session back to its base agent.

The following example starts a session that overrides the model and clears the system prompt:

<CodeGroup>
  ```bash cURL
  curl -fsSL https://api.anthropic.com/v1/sessions \
    -H "x-api-key: $ANTHROPIC_API_KEY" \
    -H "anthropic-version: 2026-10-21" \
    -H "anthropic-beta: managed-agents-2026-04-01" \
    -H "content-type: application/json" \
    -d '{
      "agent": {
        "type": "agent_with_overrides",
        "id": "'"$AGENT_ID"'",
        "model": {"id": "claude-sonnet-5-6"},
        "system": null
      },
      "environment_id": "'"$ENVIRONMENT_ID"'"
    }'
  ```

  ```bash CLI
  ant beta:sessions create <<YAML
  agent:
    type: agent_with_overrides
    id: $AGENT_ID
    model:
      id: claude-sonnet-5-6
    system: null
  environment_id: $ENVIRONMENT_ID
  YAML
  ```

  ```python Python
  override_session = client.beta.sessions.create(
      agent={
          "type": "agent_with_overrides",
          "id": agent.id,
          "model": {"id": "claude-sonnet-5-6"},
          "system": None,  # clear the agent's system prompt for this session
      },
      environment_id=environment.id,
  )
  # The response's agent is the resolved snapshot with the overrides applied.
  print(f"Model: {override_session.agent.model.id}")
  print(f"System: {override_session.agent.system}")
  ```

  ```typescript TypeScript
  const overrideSession = await client.beta.sessions.create({
    agent: {
      type: "agent_with_overrides",
      id: agent.id,
      model: { id: "claude-sonnet-5-6" },
      system: null // clear the agent's system prompt for this session
    },
    environment_id: environment.id
  });
  // The response's agent is the resolved snapshot with the overrides applied.
  console.log(`Model: ${overrideSession.agent.model.id}`);
  console.log(`System: ${overrideSession.agent.system}`);
  ```

  ```csharp C#
  var overrideSession = await client.Beta.Sessions.Create(new()
  {
      Agent = new BetaManagedAgentsAgentWithOverridesParams
      {
          ID = agent.ID,
          Model = new BetaManagedAgentsModelConfigParams
          {
              ID = BetaManagedAgentsModel.ClaudeSonnet5_6,
          },
          System = null, // clear the agent's system prompt for this session
      },
      EnvironmentID = environment.ID,
  });
  // The response's agent is the resolved snapshot with the overrides applied.
  Console.WriteLine($"Model: {overrideSession.Agent.Model.ID.Raw()}");
  Console.WriteLine($"System: {overrideSession.Agent.System ?? "null"}");
  ```

  ```go Go
  overrideSession, err := client.Beta.Sessions.New(ctx, anthropic.BetaSessionNewParams{
  	Agent: anthropic.BetaSessionNewParamsAgentUnion{
  		OfBetaManagedAgentsAgentWithOverrides: &anthropic.BetaManagedAgentsAgentWithOverridesParams{
  			ID: agent.ID,
  			Model: anthropic.BetaManagedAgentsModelConfigParams{
  				ID: anthropic.BetaManagedAgentsModelClaudeSonnet5_6,
  			},
  			// Clear the agent's system prompt for this session.
  			System: param.Null[string](),
  		},
  	},
  	EnvironmentID: environment.ID,
  })
  if err != nil {
  	panic(err)
  }
  // The response's agent is the resolved snapshot with the overrides applied.
  fmt.Printf("Model: %s\n", overrideSession.Agent.Model.ID)
  fmt.Printf("System: %q\n", overrideSession.Agent.System)
  ```

  ```java Java
  var overrideSession = client.beta().sessions().create(SessionCreateParams.builder()
      .agent(BetaManagedAgentsAgentWithOverridesParams.builder()
          .id(agent.id())
          .model(BetaManagedAgentsModelConfigParams.builder()
              .id(BetaManagedAgentsModel.CLAUDE_SONNET_5_6)
              .build())
          .system((String) null) // clear the agent's system prompt for this session
          .build())
      .environmentId(environment.id())
      .build());
  // The response's agent is the resolved snapshot with the overrides applied.
  IO.println("Model: " + overrideSession.agent().model().id());
  IO.println("System: " + overrideSession.agent().system().orElse("null"));
  ```

  ```php PHP
  $overrides = BetaManagedAgentsAgentWithOverridesParams::with(
      id: $agent->id,
      model: ['id' => BetaManagedAgentsModel::CLAUDE_SONNET_5_6],
  );
  // Clear the system prompt for this session. Array access is required here:
  // create() strips nulls from raw arrays and ::with() treats null args as omitted.
  $overrides['system'] = null;

  $overrideSession = $client->beta->sessions->create(
      agent: $overrides,
      environmentID: $environment->id,
  );
  // The response's agent is the resolved snapshot with the overrides applied.
  echo "Model: {$overrideSession->agent->model->id}\n";
  echo 'System: ' . ($overrideSession->agent->system ?? 'null') . "\n";
  ```

  ```ruby Ruby
  # The system prompt override is `system_` (trailing underscore) because plain
  # `system` is Ruby's Kernel#system. Setting it to nil clears the prompt.
  override_session = client.beta.sessions.create(
    agent: Anthropic::Beta::BetaManagedAgentsAgentWithOverridesParams.new(
      type: :agent_with_overrides,
      id: agent.id,
      model: {id: Anthropic::Beta::BetaManagedAgentsModel::CLAUDE_SONNET_5_6},
      system_: nil
    ),
    environment_id: environment.id
  )
  # The response's agent is the resolved snapshot with the overrides applied.
  puts "Model: #{override_session.agent.model.id}"
  puts "System: #{override_session.agent.system_.inspect}"
  ```

  ```rust Rust
  let model =
      BetaManagedAgentsModelConfigParams::new(BetaManagedAgentsModel::ClaudeSonnet5_6);
  let overrides = BetaManagedAgentsAgentWithOverridesParams::new(&agent.id)
      .model(model)
      .system(Nullable::Null); // clear the agent's system prompt for this session
  let params = SessionCreateParams::builder()
      .agent(overrides)
      .environment_id(&environment.id)
      .build();
  let override_session = client.beta().sessions().create(params).await?;

  // The response's agent is the resolved snapshot with the overrides applied.
  println!("Model: {}", override_session.agent.model.id);
  println!("System: {:?}", override_session.agent.system);
  ```
</CodeGroup>

#### Pin the inference geo for a session

Because a `model` (csharp, go: `Model`) override replaces the agent’s `model` (csharp, go: `Model`) object in full, it also sets or clears the model’s [inference geo](https://platform.claude.com/docs/en/manage-claude/data-residency) pin for the session. An override that includes `inference_geo` (java, php: `inferenceGeo`; csharp, go: `InferenceGeo`) pins the geography that serves the session’s model requests. An override that omits it clears the agent’s pin, so the session follows the workspace’s `default_inference_geo`. The overridden value is validated against the workspace’s `allowed_inference_geos` when the session is created.

The following example starts a session from an agent whose model has no geo pin, and pins the session’s model requests to US inference by including `inference_geo` (java, php: `inferenceGeo`; csharp, go: `InferenceGeo`) in the `model` (csharp, go: `Model`) override. The response echoes the value in `agent.model` (csharp, go: `Agent.Model`):

<CodeGroup>
  ```bash cURL
  # Replaces the whole model object of the agent: restate id, add inference_geo to pin.
  curl -fsSL https://api.anthropic.com/v1/sessions \
    -H "x-api-key: $ANTHROPIC_API_KEY" \
    -H "anthropic-version: 2026-10-21" \
    -H "anthropic-beta: managed-agents-2026-04-01" \
    -H "content-type: application/json" \
    -d '{
      "agent": {
        "type": "agent_with_overrides",
        "id": "'"$AGENT_ID"'",
        "model": {"id": "claude-opus-5-6", "inference_geo": "us"}
      },
      "environment_id": "'"$ENVIRONMENT_ID"'"
    }'
  ```

  ```bash CLI
  # Replaces the whole model object of the agent: restate id, add inference_geo to pin.
  ant beta:sessions create <<YAML
  agent:
    type: agent_with_overrides
    id: $AGENT_ID
    model:
      id: claude-opus-5-6
      inference_geo: us
  environment_id: $ENVIRONMENT_ID
  YAML
  ```

  ```python Python
  session = client.beta.sessions.create(
      agent={
          "type": "agent_with_overrides",
          "id": agent.id,
          # Replaces the agent's `model` in full: restate `id`, add `inference_geo` to pin.
          "model": {"id": "claude-opus-5-6", "inference_geo": "us"},
      },
      environment_id=environment.id,
  )
  print(f"Inference geo: {session.agent.model.inference_geo}")
  ```

  ```typescript TypeScript
  const session = await client.beta.sessions.create({
    agent: {
      type: "agent_with_overrides",
      id: agent.id,
      // Replaces the agent's `model` in full: restate `id`, add `inference_geo` to pin.
      model: { id: "claude-opus-5-6", inference_geo: "us" }
    },
    environment_id: environment.id
  });
  console.log(`Inference geo: ${session.agent.model.inference_geo}`);
  ```

  ```csharp C#
  var session = await client.Beta.Sessions.Create(new()
  {
      Agent = new BetaManagedAgentsAgentWithOverridesParams
      {
          ID = agent.ID,
          // Replaces the agent's `model` in full: restate `id`, add `inference_geo` to pin.
          Model = new BetaManagedAgentsModelConfigParams
          {
              ID = BetaManagedAgentsModel.ClaudeOpus5_6,
              InferenceGeo = "us",
          },
      },
      EnvironmentID = environment.ID,
  });
  Console.WriteLine($"Inference geo: {session.Agent.Model.InferenceGeo}");
  ```

  ```go Go
  session, err := client.Beta.Sessions.New(ctx, anthropic.BetaSessionNewParams{
  	Agent: anthropic.BetaSessionNewParamsAgentUnion{
  		OfBetaManagedAgentsAgentWithOverrides: &anthropic.BetaManagedAgentsAgentWithOverridesParams{
  			ID: agent.ID,
  			// Replaces the agent's `model` in full: restate `id`, add `inference_geo` to pin.
  			Model: anthropic.BetaManagedAgentsModelConfigParams{
  				ID:           anthropic.BetaManagedAgentsModelClaudeOpus5_6,
  				InferenceGeo: anthropic.String("us"),
  			},
  		},
  	},
  	EnvironmentID: environment.ID,
  })
  if err != nil {
  	panic(err)
  }
  fmt.Printf("Inference geo: %s\n", session.Agent.Model.InferenceGeo)
  ```

  ```java Java
  var session = client.beta().sessions().create(SessionCreateParams.builder()
      .agent(BetaManagedAgentsAgentWithOverridesParams.builder()
          .id(agent.id())
          // Replaces the agent's `model` in full: restate `id`, add `inference_geo` to pin.
          .model(BetaManagedAgentsModelConfigParams.builder()
              .id(BetaManagedAgentsModel.CLAUDE_OPUS_5_6)
              .inferenceGeo("us")
              .build())
          .build())
      .environmentId(environment.id())
      .build());
  IO.println("Inference geo: " + session.agent().model().inferenceGeo().orElseThrow());
  ```

  ```php PHP
  $session = $client->beta->sessions->create(
      agent: BetaManagedAgentsAgentWithOverridesParams::with(
          id: $agent->id,
          // Replaces the agent's `model` in full: restate `id`, add `inference_geo` to pin.
          model: BetaManagedAgentsModelConfigParams::with(
              id: 'claude-opus-5-6',
              inferenceGeo: 'us',
          ),
      ),
      environmentID: $environment->id,
  );
  echo "Inference geo: {$session->agent->model->inferenceGeo}\n";
  ```

  ```ruby Ruby
  session = client.beta.sessions.create(
    agent: {
      type: :agent_with_overrides,
      id: agent.id,
      # Replaces the agent's `model` in full: restate `id`, add `inference_geo` to pin.
      model: {id: "claude-opus-5-6", inference_geo: "us"}
    },
    environment_id: environment.id
  )
  puts "Inference geo: #{session.agent.model.inference_geo}"
  ```

  ```rust Rust
  // Replaces the agent's `model` in full: restate `id`, add `inference_geo` to pin.
  let model = BetaManagedAgentsModelConfigParams::new(BetaManagedAgentsModel::ClaudeOpus5_6)
      .inference_geo("us");
  let params = SessionCreateParams::builder()
      .agent(BetaManagedAgentsAgentWithOverridesParams::new(&agent.id).model(model))
      .environment_id(&environment.id)
      .build();
  let session = client.beta().sessions().create(params).await?;
  if let Some(geo) = &session.agent.model.inference_geo {
      println!("Inference geo: {geo}");
  }
  ```
</CodeGroup>

<Tip>
  The agent defines how Claude behaves within the session, including the model, system prompt, tools, and MCP servers. See [Define your agent](https://platform.claude.com/docs/en/managed-agents/agent-setup) for details.
</Tip>

### Set a session budget

To cap what a session can spend, pass the optional `budget` (csharp, go: `Budget`) object when you create it. A budget is a hard ceiling on the session’s list cost: the platform prices everything the session consumes at public list rates, and the session stops issuing new model requests once that running total reaches `max_list_cost` (java, php: `maxListCost`; csharp, go: `MaxListCost`). The budget’s `type` (csharp, go: `Type`) is always `limit`. Give `max_list_cost` (java, php: `maxListCost`; csharp, go: `MaxListCost`) an `amount` (csharp, go: `Amount`) and a `currency` (csharp, go: `Currency`). `amount` (csharp, go: `Amount`) is a whole number of US cents written as a string, such as `"125"` for $1.25 USD. The API takes a string rather than a number so no floating-point rounding is ever applied. `USD` is the only currency currently supported. When the session reaches the cap, it pauses and goes idle with the stop reason `budget_reached`. The cap is enforced between model requests, so the request that crosses it completes first and the session’s final list cost can land [a fraction past the cap](https://platform.claude.com/docs/en/managed-agents/budgets#when-a-session-reaches-its-budget). A budget can only be attached at creation: you can [change or remove the budget](https://platform.claude.com/docs/en/managed-agents/session-operations#updating-the-session-budget) later, but you can’t add one to a session created without it.

The following example creates a session with a $1.25 USD budget:

<CodeGroup>
  ```bash cURL
  curl -sS --fail-with-body https://api.anthropic.com/v1/sessions \
    -H "x-api-key: $ANTHROPIC_API_KEY" \
    -H "anthropic-version: 2026-10-21" \
    -H "anthropic-beta: managed-agents-2026-04-01" \
    -H "content-type: application/json" \
    -d '{
      "agent": "'"$AGENT_ID"'",
      "environment_id": "'"$ENVIRONMENT_ID"'",
      "budget": {
        "type": "limit",
        "max_list_cost": {"amount": "125", "currency": "USD"}
      }
    }'
  ```

  ```bash CLI
  # Keep the amount quoted so it is sent as a string, not a number.
  ant beta:sessions create \
    --agent "$AGENT_ID" \
    --environment-id "$ENVIRONMENT_ID" \
    --budget '{type: limit, max_list_cost: {amount: "125", currency: USD}}'
  ```

  ```python Python
  session = client.beta.sessions.create(
      agent=agent.id,
      environment_id=environment.id,
      budget={
          "type": "limit",
          "max_list_cost": {"amount": "125", "currency": "USD"},
      },
  )
  print(session.id, session.budget.max_list_cost.amount)  # sesn_01... 125
  ```

  ```typescript TypeScript
  const session = await client.beta.sessions.create({
    agent: agent.id,
    environment_id: environment.id,
    budget: {
      type: "limit",
      max_list_cost: { amount: "125", currency: "USD" }
    }
  });
  console.log(session.id, session.budget?.max_list_cost.amount); // sesn_01... 125
  ```

  ```csharp C#
  var session = await client.Beta.Sessions.Create(new()
  {
      Agent = agent.ID,
      EnvironmentID = environment.ID,
      Budget = new()
      {
          MaxListCost = new() { Amount = "125", Currency = BetaCurrency.Usd },
      },
  });
  Console.WriteLine($"{session.ID} {session.Budget?.MaxListCost.Amount}");  // sesn_01... 125
  ```

  ```go Go
  session, err := client.Beta.Sessions.New(ctx, anthropic.BetaSessionNewParams{
  	Agent: anthropic.BetaSessionNewParamsAgentUnion{
  		OfString: anthropic.String(agent.ID),
  	},
  	EnvironmentID: environment.ID,
  	Budget: anthropic.BetaManagedAgentsBudgetLimitParam{
  		MaxListCost: anthropic.BetaMonetaryAmountParam{
  			Amount:   "125",
  			Currency: anthropic.BetaCurrencyUsd,
  		},
  	},
  })
  if err != nil {
  	panic(err)
  }
  fmt.Println(session.ID, session.Budget.MaxListCost.Amount) // sesn_01... 125
  ```

  ```java Java
  var session = client.beta().sessions().create(SessionCreateParams.builder()
      .agent(agent.id())
      .environmentId(environment.id())
      .budget(BetaManagedAgentsBudgetLimit.builder()
          .maxListCost(BetaMonetaryAmount.builder()
              .amount("125")
              .currency(BetaCurrency.USD)
              .build())
          .build())
      .build());
  IO.println(session.id() + " " + session.budget().orElseThrow().maxListCost().amount());  // sesn_01... 125
  ```

  ```php PHP
  $session = $client->beta->sessions->create(
      agent: $agent->id,
      environmentID: $environment->id,
      budget: [
          'type' => 'limit',
          'max_list_cost' => ['amount' => '125', 'currency' => 'USD'],
      ],
  );
  echo "{$session->id} {$session->budget->maxListCost->amount}\n"; // sesn_01... 125
  ```

  ```ruby Ruby
  session = client.beta.sessions.create(
    agent: agent.id,
    environment_id: environment.id,
    budget: {
      type: "limit",
      max_list_cost: {amount: "125", currency: "USD"}
    }
  )
  puts "#{session.id} #{session.budget.max_list_cost.amount}" # sesn_01... 125
  ```

  ```rust Rust
  let max_list_cost = BetaMonetaryAmount::builder()
      .amount("125")
      .currency(BetaCurrency::Usd)
      .build();
  let params = SessionCreateParams::builder()
      .agent(&agent.id)
      .environment_id(&environment.id)
      .budget(BetaManagedAgentsBudget::limit(max_list_cost))
      .build();
  let session = client.beta().sessions().create(params).await?;
  if let Some(BetaManagedAgentsBudget::Limit(budget)) = &session.budget {
      println!("{} {}", session.id, budget.max_list_cost.amount); // sesn_01... 125
  }
  ```
</CodeGroup>

See [Session budgets](https://platform.claude.com/docs/en/managed-agents/budgets) for how enforcement works, what counts toward list cost, and how budgets behave in multiagent sessions.

### Turn on async tools

Async tools let the agent keep working and respond to messages while its tool calls run. They change how your client answers tool calls, so read [Async tools in Claude Managed Agents](https://platform.claude.com/docs/en/managed-agents/async-tools) first.

To turn async tools on, set `async_tools` (java, php: `asyncTools`; csharp, go: `AsyncTools`) to `{"type": "enabled"}` when you create the session.

## MCP authentication through vaults

If your agent uses MCP tools that require authentication, pass `vault_ids` (java: `vaultIds`; php: `vaultIDs`; csharp: `VaultIds`; go: `VaultIDs`) at session creation to reference a vault containing stored OAuth credentials. Anthropic manages token refresh on your behalf. See [Authenticate with vaults](https://platform.claude.com/docs/en/managed-agents/vaults) for how to create vaults and register credentials.

<CodeGroup>
  ```bash cURL
  curl -fsSL https://api.anthropic.com/v1/sessions \
    -H "x-api-key: $ANTHROPIC_API_KEY" \
    -H "anthropic-version: 2026-10-21" \
    -H "anthropic-beta: managed-agents-2026-04-01" \
    -H "content-type: application/json" \
    -d '{
      "agent": "'"$AGENT_ID"'",
      "environment_id": "'"$ENVIRONMENT_ID"'",
      "vault_ids": ["'"$VAULT_ID"'"]
    }'
  ```

  ```bash CLI
  ant beta:sessions create <<YAML
  agent: $AGENT_ID
  environment_id: $ENVIRONMENT_ID
  vault_ids:
    - $VAULT_ID
  YAML
  ```

  ```python Python
  vault_session = client.beta.sessions.create(
      agent=agent.id,
      environment_id=environment.id,
      vault_ids=[vault.id],
  )
  ```

  ```typescript TypeScript
  const vaultSession = await client.beta.sessions.create({
    agent: agent.id,
    environment_id: environment.id,
    vault_ids: [vault.id]
  });
  ```

  ```csharp C#
  var vaultSession = await client.Beta.Sessions.Create(new()
  {
      Agent = agent.ID,
      EnvironmentID = environment.ID,
      VaultIds = [vault.ID],
  });
  ```

  ```go Go
  vaultSession, err := client.Beta.Sessions.New(ctx, anthropic.BetaSessionNewParams{
  	Agent: anthropic.BetaSessionNewParamsAgentUnion{
  		OfString: anthropic.String(agent.ID),
  	},
  	EnvironmentID: environment.ID,
  	VaultIDs:      []string{vault.ID},
  })
  if err != nil {
  	panic(err)
  }
  ```

  ```java Java
  var vaultSession = client.beta().sessions().create(SessionCreateParams.builder()
      .agent(agent.id())
      .environmentId(environment.id())
      .addVaultId(vault.id())
      .build());
  ```

  ```php PHP
  $vaultSession = $client->beta->sessions->create(
      agent: $agent->id,
      environmentID: $environment->id,
      vaultIDs: [$vault->id],
  );
  ```

  ```ruby Ruby
  vault_session = client.beta.sessions.create(
    agent: agent.id,
    environment_id: environment.id,
    vault_ids: [vault.id]
  )
  ```

  ```rust Rust
  let params = SessionCreateParams::builder()
      .agent(&agent.id)
      .environment_id(&environment.id)
      .add_vault_id(&vault.id)
      .build();
  let vault_session = client.beta().sessions().create(params).await?;
  ```
</CodeGroup>

## Starting the session

Creating a session without `initial_events` (java, php: `initialEvents`; csharp, go: `InitialEvents`) registers the session but does not start any work; the environment’s sandbox starts provisioning as soon as the session is created, so the first tool call does not wait on it. To delegate a task, send events to the session using a [user event](https://platform.claude.com/docs/en/managed-agents/reference#event-types). To supply the first event in the create request instead, see [Seed the session with initial events](https://platform.claude.com/docs/en/managed-agents/sessions#seed-the-session-with-initial-events). The session acts as a state machine that tracks progress, and events drive the actual execution.

<CodeGroup>
  ```bash cURL
  curl -fsSL "https://api.anthropic.com/v1/sessions/$SESSION_ID/events" \
    -H "x-api-key: $ANTHROPIC_API_KEY" \
    -H "anthropic-version: 2026-10-21" \
    -H "anthropic-beta: managed-agents-2026-04-01" \
    -H "content-type: application/json" \
    -d '{
      "events": [
        {
          "type": "user.message",
          "content": [{"type": "text", "text": "List the files in the working directory."}]
        }
      ]
    }'
  ```

  ```bash CLI
  ant beta:sessions:events send --session-id "$SESSION_ID" <<'YAML'
  events:
    - type: user.message
      content:
        - type: text
          text: List the files in the working directory.
  YAML
  ```

  ```python Python
  client.beta.sessions.events.send(
      session.id,
      events=[
          {
              "type": "user.message",
              "content": [
                  {"type": "text", "text": "List the files in the working directory."}
              ],
          },
      ],
  )
  ```

  ```typescript TypeScript
  await client.beta.sessions.events.send(session.id, {
    events: [
      {
        type: "user.message",
        content: [{ type: "text", text: "List the files in the working directory." }]
      }
    ]
  });
  ```

  ```csharp C#
  await client.Beta.Sessions.Events.Send(session.ID, new()
  {
      Events =
      [
          new BetaManagedAgentsUserMessageEventParams
          {
              Content =
              [
                  new BetaManagedAgentsTextBlock
                  {
                      Text = "List the files in the working directory.",
                  },
              ],
          },
      ],
  });
  ```

  ```go Go
  if _, err := client.Beta.Sessions.Events.Send(ctx, session.ID, anthropic.BetaSessionEventSendParams{
  	Events: []anthropic.BetaManagedAgentsEventParamsUnion{{
  		OfUserMessage: &anthropic.BetaManagedAgentsUserMessageEventParams{
  			Content: []anthropic.BetaManagedAgentsUserMessageEventParamsContentUnion{{
  				OfText: &anthropic.BetaManagedAgentsTextBlockParam{
  					Text: "List the files in the working directory.",
  				},
  			}},
  		},
  	}},
  }); err != nil {
  	panic(err)
  }
  ```

  ```java Java
  client.beta().sessions().events().send(
      session.id(),
      EventSendParams.builder()
          .addEvent(BetaManagedAgentsUserMessageEventParams.builder()
              .addTextContent("List the files in the working directory.")
              .build())
          .build());
  ```

  ```php PHP
  $client->beta->sessions->events->send(
      $session->id,
      events: [
          [
              'type' => 'user.message',
              'content' => [['type' => 'text', 'text' => 'List the files in the working directory.']],
          ],
      ],
  );
  ```

  ```ruby Ruby
  client.beta.sessions.events.send_(
    session.id,
    events: [
      {
        type: :"user.message",
        content: [{type: :text, text: "List the files in the working directory."}]
      }
    ]
  )
  ```

  ```rust Rust
  let message =
      BetaManagedAgentsEventParams::user_message("List the files in the working directory.");
  let params = EventSendParams::builder()
      .session_id(&session.id)
      .events([message])
      .build();
  client.beta().sessions().events().send(params).await?;
  ```
</CodeGroup>

See [Session event stream](https://platform.claude.com/docs/en/managed-agents/events-and-streaming) for how to stream the agent’s responses and handle tool confirmations.

See [Session statuses](https://platform.claude.com/docs/en/managed-agents/session-operations#session-statuses) for the statuses a session moves through.

## Next steps

<CardGroup cols={3}>
  <Card title="Session operations" icon="settings" href="https://platform.claude.com/docs/en/managed-agents/session-operations">
    Retrieve, list, update, archive, and delete Claude Managed Agents sessions.
  </Card>

  <Card title="Session event stream" icon="lightning" href="https://platform.claude.com/docs/en/managed-agents/events-and-streaming">
    Send events, stream responses, and interrupt or redirect your session while it runs.
  </Card>

  <Card title="Scheduled deployments" icon="arrows-clockwise" href="https://platform.claude.com/docs/en/managed-agents/scheduled-deployments">
    Create and manage deployments with the Claude API: run an agent on a recurring cron schedule and inspect its run history.
  </Card>
</CardGroup>