---
title: Subscribe to webhooks
url: https://platform.claude.com/docs/en/managed-agents/webhooks
description: Get notified when major events occur without polling.
featureMetadata:
  topic:
    title: Managed Agents
    url: https://platform.claude.com/docs/en/managed-agents/overview
  status: beta
  betaHeader: managed-agents-2026-04-01
  zdr:
    eligibility: not-eligible
    note: Not eligible for ZDR, except for self-hosted Managed Agents under Legacy ZDR. Sessions are stateful resources; transcripts persist until you delete them.
  supportedModels:
    - claude-fable-5-2
    - claude-mythos-5-2
    - claude-fable-5-1
    - claude-mythos-5-1
    - claude-fable-5
    - claude-mythos-5
    - claude-mythos-preview
    - claude-opus-5-6
    - claude-opus-5-5
    - claude-opus-5
    - claude-sonnet-5-6
    - claude-sonnet-5-5
    - claude-sonnet-5
    - claude-haiku-5-5
    - claude-haiku-4-5-20251001
    - claude-opus-4-8
    - claude-opus-4-7
    - claude-opus-4-6
    - claude-sonnet-4-6
    - claude-opus-4-5-20251101
  supportedPlatforms:
    Claude API: beta
    Claude Platform on AWS: beta
---

Sessions are long-running interactions. Although most real-time interactions occur through the [SSE event stream](https://platform.claude.com/docs/en/managed-agents/events-and-streaming), webhooks notify you of major state changes.

Webhook events return the event `type` and `id`, not the full object. When you receive a webhook event, you need to fetch the object directly with a `GET` call. This avoids delivering stale data on retries and keeps every delivery small.

## Supported event types

<Tabs>
  <Tab title="Session events">
    Some of these events are named differently from the matching events on the session’s [event stream](https://platform.claude.com/docs/en/managed-agents/events-and-streaming). For example, the stream’s `session.status_idle` and `session.status_running` correspond to the `session.status_idled` and `session.status_run_started` webhook events.

    | Event | Trigger |
    | ----- | ----- |
    | `session.status_run_started` | The agent started running. This triggers at every session status transition to `running`. |
    | `session.status_idled` | Agent awaiting input, for example, a tool permission approval or a new user message. |
    | `session.budget_reached` | The session reached its [budget](https://platform.claude.com/docs/en/managed-agents/budgets) and paused. Fires at most once for each budget value you set; changing the budget arms it again. |
    | `session.status_rescheduled` | A transient error occurred and the session is retrying automatically. |
    | `session.status_terminated` | The session terminated, either because of an unrecoverable error or because it was archived. |
    | `session.thread_created` | New [multiagent thread](https://platform.claude.com/docs/en/managed-agents/session-threads) opened: an additional agent called by the agent that the session runs is starting work, or the session’s [advisor](https://platform.claude.com/docs/en/managed-agents/multiagent-orchestration#give-the-session-an-advisor) is being consulted. It also fires for each thread of a [workflow run](https://platform.claude.com/docs/en/managed-agents/workflow-runs#a-runs-threads), and so do the other two thread events in this table. |
    | `session.thread_idled` | An agent in a [multiagent interaction](https://platform.claude.com/docs/en/managed-agents/session-threads) is waiting for input. |
    | `session.thread_terminated` | A [multiagent thread](https://platform.claude.com/docs/en/managed-agents/session-threads) terminated, either because the thread was archived or because it exhausted its retries. A subagent that finishes its work goes `idle`, not `terminated` (an advisor thread terminates once its consultation completes, and a workflow run’s threads terminate when the server archives them, by the end of the run). Fires for child threads only; the primary thread’s end, including archiving the whole session, surfaces only as `session.status_terminated`. |
    | `session.outcome_evaluation_ended` | [Outcome evaluation](https://platform.claude.com/docs/en/managed-agents/define-outcomes) for a single iteration completed. |
    | `session.updated` | Session properties changed (for example, its name or configuration was updated). |
    | `session.deleted` | Session permanently deleted. There is no object left to fetch, so treat the event itself as final. |

    With [async tools](https://platform.claude.com/docs/en/managed-agents/async-tools), a call can wait for your answer while the session stays `running`, and `session.status_idled` might not fire for it. [Answer tool calls as they arrive](https://platform.claude.com/docs/en/managed-agents/async-tools-run#answer-tool-calls-as-they-arrive) on the event stream instead.
  </Tab>

  <Tab title="Vault events">
    | Event | Trigger |
    | ----- | ----- |
    | `vault.created` | Vault created. |
    | `vault.archived` | Vault archived. A `vault_credential.archived` event is also emitted for each underlying credential. |
    | `vault.deleted` | Vault deleted. A `vault_credential.deleted` event is also emitted for each underlying credential. There is no object left to fetch, so treat the event itself as final. |
    | `vault_credential.created` | Credential created. |
    | `vault_credential.archived` | Credential archived, either directly or as a result of vault archival. |
    | `vault_credential.deleted` | Credential deleted, either directly or as a result of vault deletion. There is no object left to fetch, so treat the event itself as final. |
    | `vault_credential.refresh_failed` | An `mcp_oauth` credential cannot be refreshed (invalid refresh token, or irrecoverable error from the OAuth server). |
  </Tab>

  <Tab title="Agent events">
    These events track the lifecycle of the agent resources in your workspace, and are distinct from the agent events delivered on a session’s event stream.

    | Event | Trigger |
    | ----- | ----- |
    | `agent.created` | Agent created. |
    | `agent.updated` | A [new version of the agent](https://platform.claude.com/docs/en/managed-agents/agent-setup#update-an-agent) was published. Updates that do not create a new version do not trigger this event. |
    | `agent.archived` | Agent archived. |
    | `agent.deleted` | Agent permanently deleted. There is no object left to fetch, so treat the event itself as final. |
  </Tab>

  <Tab title="Deployment events">
    | Event | Trigger |
    | ----- | ----- |
    | `deployment.created` | [Scheduled deployment](https://platform.claude.com/docs/en/managed-agents/scheduled-deployments) created. |
    | `deployment.updated` | Deployment properties changed (for example, its schedule was updated). |
    | `deployment.paused` | Deployment paused, either by request or automatically when a scheduled run fails with an unrecoverable error, such as an archived subagent or an archived environment. Recoverable failures, including rate limits, don’t pause the deployment. See [Failure behavior](https://platform.claude.com/docs/en/managed-agents/scheduled-deployments#failure-behavior). |
    | `deployment.unpaused` | Deployment unpaused, resuming its schedule. |
    | `deployment.archived` | Deployment archived, either directly or because its agent was archived. If the agent is deleted instead, a scheduled deployment is archived at its next scheduled run; a deployment without a schedule is not archived automatically. |
    | `deployment.deleted` | Deployment permanently deleted. There is no object left to fetch, so treat the event itself as final. |
  </Tab>

  <Tab title="Deployment run events">
    | Event | Trigger |
    | ----- | ----- |
    | `deployment_run.started` | A scheduled run started. Only scheduled runs emit `deployment_run` events; [manual runs](https://platform.claude.com/docs/en/managed-agents/scheduled-deployments#trigger-a-manual-run) do not. |
    | `deployment_run.succeeded` | A scheduled run created its session. The event carries the same `data.id` (the run ID) as the run’s `deployment_run.started` event. To follow the session’s work, subscribe to its session events (the **Session events** tab), or fetch the [deployment run](https://platform.claude.com/docs/en/managed-agents/scheduled-deployments#deployment-runs) for its `session_id` (java: `sessionId`; php: `sessionID`; csharp, go: `SessionID`). |
    | `deployment_run.failed` | A scheduled run did not create a session. The event carries the same `data.id` as the run’s `deployment_run.started` event. Fetch the [deployment run](https://platform.claude.com/docs/en/managed-agents/scheduled-deployments#deployment-runs) for the error details. |
  </Tab>

  <Tab title="Environment events">
    | Event | Trigger |
    | ----- | ----- |
    | `environment.created` | Environment created. |
    | `environment.updated` | Environment updated with at least one changed field. A no-op update emits nothing. |
    | `environment.archived` | Environment archived. Re-archiving an already-archived environment emits nothing. |
    | `environment.deleted` | Environment deleted, including delete of an already-archived environment. There is no object left to fetch, so treat the event itself as final. |

    An environment’s [work items](https://platform.claude.com/docs/en/managed-agents/self-hosted-sandboxes) emit no webhook events.
  </Tab>

  <Tab title="Memory store events">
    | Event | Trigger |
    | ----- | ----- |
    | `memory_store.created` | Memory store created, either by you or by an Anthropic-operated process that clones one of your existing stores. |
    | `memory_store.archived` | Memory store archived. Re-archiving an already-archived store emits nothing. |
    | `memory_store.deleted` | Memory store deleted, including delete of an already-archived store. Deleting a store cascades to its memories and memory versions without emitting per-memory events; the single `memory_store.deleted` event is the signal. There is no object left to fetch, so treat the event itself as final. |

    Individual [memories](https://platform.claude.com/docs/en/managed-agents/memory) and memory versions emit no webhook events.
  </Tab>
</Tabs>

## Register an endpoint

In the Claude Console, go to the [Webhooks](https://platform.claude.com/settings/webhooks?workspace=default) page (`platform.claude.com/settings/webhooks?workspace=default`). Each endpoint belongs to one workspace. Select the workspace you want in the workspace picker.

A webhook endpoint consists of:

* **URL:** Must be HTTPS on port 443 with a publicly resolvable hostname.
* **Event types:** The list of `data.type` values this endpoint receives. An endpoint only receives events it’s subscribed to.
* **Signing secret:** A 32-byte `whsec_`-prefixed secret generated at creation. It’s shown only once, so store it securely to verify webhook deliveries.

## Verify the signature

Every delivery carries the `webhook-id`, `webhook-timestamp`, and `webhook-signature` headers. In every SDK except C#, use the `unwrap()` (go: `Unwrap()`; rust: `verify()`) helper to verify the signature and parse the event in one step. It reports an error if the signature is invalid or the payload is more than 5 minutes old.

Set `ANTHROPIC_WEBHOOK_SIGNING_KEY` to the `whsec_`-prefixed secret shown at endpoint creation.

<CodeGroup exclude="shell:cURL, shell:CLI, csharp">
  ```python Python
  from flask import Flask, request
  import anthropic
  import standardwebhooks  # pip install "anthropic[webhooks]"

  client = anthropic.Anthropic()  # reads ANTHROPIC_WEBHOOK_SIGNING_KEY from env
  app = Flask(__name__)


  @app.route("/webhook", methods=["POST"])
  def webhook():
      try:
          # unwrap() raises if the signature is invalid or the payload is stale
          event = client.beta.webhooks.unwrap(
              request.get_data(as_text=True),
              headers=dict(request.headers),
          )
      except standardwebhooks.WebhookVerificationError:
          return "invalid signature", 400

      if event.data.type == "session.status_idled":
          print("session idled:", event.data.id)
      # handle other event types

      return "", 200
  ```

  ```typescript TypeScript
  import express from "express";
  import Anthropic from "@anthropic-ai/sdk";

  const client = new Anthropic(); // reads ANTHROPIC_WEBHOOK_SIGNING_KEY from env
  const app = express();

  // IMPORTANT: use express.raw(), not express.json(). The signature is computed over raw bytes.
  app.post("/webhook", express.raw({ type: "application/json" }), (req, res) => {
    let event;
    try {
      // unwrap() throws if the signature is invalid or the payload is stale
      event = client.beta.webhooks.unwrap(req.body.toString("utf8"), {
        headers: req.headers as Record<string, string>
      });
    } catch {
      return res.status(400).send("invalid signature");
    }

    switch (event.data.type) {
      case "session.status_idled":
        console.log("session idled:", event.data.id);
        break;
      // handle other event types
    }

    res.sendStatus(200);
  });
  ```

  <CodeGroupItem language="C#">
    The C# SDK does not have `Unwrap()`. Verify the signature with a [Standard Webhooks](https://www.standardwebhooks.com/) library, then deserialize the body into `UnwrapWebhookEvent`.
  </CodeGroupItem>

  ```go Go
  package main

  import (
  	"fmt"
  	"io"
  	"net/http"

  	"github.com/anthropics/anthropic-sdk-go/v2"
  )

  var client = anthropic.NewClient() // reads ANTHROPIC_WEBHOOK_SIGNING_KEY from env

  func webhook(w http.ResponseWriter, r *http.Request) {
  	body, err := io.ReadAll(r.Body)
  	if err != nil {
  		http.Error(w, "could not read body", http.StatusBadRequest)
  		return
  	}

  	// Unwrap returns an error if the signature is invalid or the payload is stale
  	event, err := client.Beta.Webhooks.Unwrap(body, r.Header)
  	if err != nil {
  		http.Error(w, "invalid signature", http.StatusBadRequest)
  		return
  	}

  	switch event.Data.Type {
  	case "session.status_idled":
  		fmt.Println("session idled:", event.Data.ID)
  		// handle other event types
  	}

  	w.WriteHeader(http.StatusOK)
  }

  func main() {
  	http.HandleFunc("/webhook", webhook)
  }
  ```

  ```java Java
  import com.anthropic.client.AnthropicClient;
  import com.anthropic.client.okhttp.AnthropicOkHttpClient;
  import com.anthropic.core.UnwrapWebhookParams;
  import com.anthropic.core.http.Headers;
  import com.sun.net.httpserver.HttpServer;

  // reads ANTHROPIC_WEBHOOK_SIGNING_KEY from env
  AnthropicClient client = AnthropicOkHttpClient.fromEnv();

  void main() throws Exception {
      var server = HttpServer.create(new InetSocketAddress(8000), 0);
      server.createContext("/webhook", exchange -> {
          var body = new String(exchange.getRequestBody().readAllBytes());
          var headers = Headers.builder();
          exchange.getRequestHeaders().forEach(headers::put);

          try {
              // unwrap() throws if the signature is invalid or the payload is stale
              var event = client.beta().webhooks().unwrap(
                  UnwrapWebhookParams.builder()
                      .body(body)
                      .headers(headers.build())
                      .build());

              event.data().sessionStatusIdled().ifPresent(idled ->
                  IO.println("session idled: " + idled.id()));
              // handle other event types

              exchange.sendResponseHeaders(200, -1);
          } catch (Exception _) {
              exchange.sendResponseHeaders(400, -1);
          }
          exchange.close();
      });
  }
  ```

  ```php PHP
  use Anthropic\Client;
  use Anthropic\Core\Exceptions\WebhookException;

  $client = new Client(); // reads ANTHROPIC_WEBHOOK_SIGNING_KEY from env

  $body = file_get_contents('php://input');
  $headers = getallheaders();

  try {
      // unwrap() throws if the signature is invalid or the payload is stale
      $event = $client->beta->webhooks->unwrap($body, headers: $headers);
  } catch (WebhookException) {
      http_response_code(400);
      exit('invalid signature');
  }

  match ($event->data->type) {
      'session.status_idled' => print "session idled: {$event->data->id}\n",
      // handle other event types
      default => null,
  };

  http_response_code(200);
  ```

  ```ruby Ruby
  require "sinatra"
  require "anthropic"

  client = Anthropic::Client.new # reads ANTHROPIC_WEBHOOK_SIGNING_KEY from env

  post "/webhook" do
    headers = request.env
      .select { |key, _| key.start_with?("HTTP_") }
      .transform_keys { it.delete_prefix("HTTP_").downcase.tr("_", "-") }

    begin
      # unwrap raises if the signature is invalid or the payload is stale
      event = client.beta.webhooks.unwrap(request.body.read, headers: headers)
    rescue StandardError
      halt 400, "invalid signature"
    end

    if event.data.type == :"session.status_idled"
      puts "session idled: #{event.data.id}"
    end
    # handle other event types

    status 200
  end
  ```

  ```rust Rust
  use anthropic::{Client, types::beta::webhooks::BetaWebhookEventData};
  use axum::{
      Router,
      body::Bytes,
      extract::State,
      http::{HeaderMap, StatusCode},
      routing::post,
  };

  async fn webhook(
      State(client): State<Client>,
      headers: HeaderMap,
      body: Bytes,
  ) -> (StatusCode, &'static str) {
      // verify() fails if the signature is invalid or the payload is stale
      let Ok(event) = client.beta().webhooks().verify(body, &headers) else {
          return (StatusCode::BAD_REQUEST, "invalid signature");
      };

      if let BetaWebhookEventData::SessionStatusIdled(data) = event.data
          && let Some(session_id) = data.session_id
      {
          println!("session idled: {session_id}");
      }
      // handle other event types

      (StatusCode::OK, "")
  }

  #[tokio::main]
  async fn main() -> anthropic::Result<()> {
      let client = Client::from_env()?; // reads ANTHROPIC_WEBHOOK_SIGNING_KEY from env
      let app = Router::new()
          .route("/webhook", post(webhook))
          .with_state(client);
      let listener = tokio::net::TcpListener::bind("127.0.0.1:8000").await?;
      axum::serve(listener, app).await?;
      Ok(())
  }
  ```
</CodeGroup>

## Handle an event

Parse the body, switch on `data.type`, and fetch the resource by ID. Return any `2xx` to acknowledge. Any other response counts against the endpoint. A `3xx` disables it immediately (redirects are never followed), whereas other failures are retried. For the retry and auto-disable rules, see [Delivery behavior](https://platform.claude.com/docs/en/managed-agents/webhooks#delivery-behavior).

Every event payload has the same structure, including the event type, the identifier, and the timestamp of when the event occurred.

```json
{
  "type": "event",
  "id": "whe_9d5c1f7e...",
  "created_at": "2026-03-18T14:05:22Z",
  "data": {
    "type": "session.status_idled",
    "id": "sesn_01XYZ...",
    "organization_id": "8a3d2f1e-...",
    "workspace_id": "c7b0e4d9-..."
  }
}
```

<CodeGroup exclude="shell:cURL, shell:CLI">
  ```python Python
  if event.data.type == "session.status_idled":
      session = client.beta.sessions.retrieve(event.data.id)
      notify_user(session)
  return "", 204
  ```

  ```typescript TypeScript
  if (event.data.type === "session.status_idled") {
    const session = await client.beta.sessions.retrieve(event.data.id);
    notifyUser(session);
  }
  res.sendStatus(204);
  ```

  ```csharp C#
  if (webhookEvent.Data.TryPickSessionStatusIdled(out var idled))
  {
      var session = await client.Beta.Sessions.Retrieve(idled.ID);
      NotifyUser(session);
  }
  return Results.StatusCode(204);
  ```

  ```go Go
  if event.Data.Type == "session.status_idled" {
  	session, err := client.Beta.Sessions.Get(r.Context(), event.Data.ID, anthropic.BetaSessionGetParams{})
  	if err != nil {
  		panic(err)
  	}
  	notifyUser(session)
  }
  w.WriteHeader(http.StatusNoContent)
  ```

  ```java Java
  event.data().sessionStatusIdled().ifPresent(idled -> {
      var session = client.beta().sessions().retrieve(idled.id());
      notifyUser(session);
  });
  exchange.sendResponseHeaders(204, -1);
  ```

  ```php PHP
  if ($event->data->type === 'session.status_idled') {
      $session = $client->beta->sessions->retrieve($event->data->id);
      notifyUser($session);
  }
  http_response_code(204);
  ```

  ```ruby Ruby
  if event.data.type == :"session.status_idled"
    session = client.beta.sessions.retrieve(event.data.id)
    notify_user(session)
  end
  status 204
  ```

  ```rust Rust
  if let BetaWebhookEventData::SessionStatusIdled(data) = event.data
      && let Some(session_id) = data.session_id
  {
      let Ok(session) = client.beta().sessions().retrieve(session_id).await else {
          return (StatusCode::INTERNAL_SERVER_ERROR, "session lookup failed");
      };
      notify_user(&session);
  }
  (StatusCode::NO_CONTENT, "")
  ```
</CodeGroup>

The top-level `event.id` is unique for each event, not for each delivery. If you receive the same `event.id` twice, it’s a retry and you can discard it.

## Delivery behavior

* **Duplicates:** An endpoint can receive the same event more than once, and every attempt delivers the same top-level `event.id` (the same value as the `webhook-id` header). Deduplicate on it.

* **Subscription scope:** An event is delivered only to endpoints subscribed to its type at the moment it’s emitted. An event emitted while no endpoint is subscribed to its type is never delivered, and subscribing later doesn’t backfill it, so subscribe to an event type before you need it.

* **Ordering:** Events aren’t guaranteed to be delivered in the order they occurred: `session.status_idled` might arrive before `session.outcome_evaluation_ended` even if the outcome was produced first, and a `.deleted` event can arrive before the `.archived` event for the same resource. Drive your state from the resource you fetch, not from the order events arrive in.

* **Retries:** For each endpoint and event, Anthropic makes up to three delivery attempts (a response that triggers auto-disable, described later in this section, is never retried) with jittered exponential backoff between 5 and 120 seconds. Every attempt delivers the same `event.id`. After the last attempt fails, the event is dropped: it isn’t queued for later delivery and there’s no signal that it was lost. Webhooks aren’t a durable log, so if you need to observe every transition, reconcile by listing or fetching the resource through the API.

* **Timestamps:** The `webhook-timestamp` header is stamped when a delivery attempt is signed and is regenerated on every retry, so retries aren’t rejected by the SDK’s freshness check. It’s the clock for the delivery attempt, not for the event: use the event payload’s `created_at` (java, php: `createdAt`; csharp, go: `CreatedAt`) for when the event occurred.

* **Auto-disable:** An endpoint is automatically set to `disabled` with a machine-readable `disabled_reason` in three cases:

  * The endpoint returns a `3xx` response. Redirects are never followed; this disables the endpoint immediately, on the first attempt, with the reason `auto-disabled: endpoint URL returned a redirect (3xx)`. If your endpoint moves, add a new endpoint with the new URL and the same event types, then delete the old one. The new endpoint has its own signing secret, so update `ANTHROPIC_WEBHOOK_SIGNING_KEY`.
  * The endpoint’s URL resolves to a non-public IP address when Anthropic connects. This disables the endpoint immediately, with the reason `auto-disabled: endpoint URL resolved to an invalid address`.
  * Deliveries to the endpoint fail continuously for a sustained period, with the reason `auto-disabled after sustained delivery failures`. The trigger is how long the endpoint has been failing without interruption, not a delivery count. A single `2xx` resets the window, so one event that fails intermittently can’t disable the endpoint.

  All three are reversible: after you resolve the issue, re-enable the endpoint in Console, unless you replaced it with a new one. Events emitted while the endpoint was disabled aren’t replayed.

## Availability

Webhooks are in beta on every model.

### API support

#### Claude API, [Claude Platform on AWS](https://platform.claude.com/docs/en/build-with-claude/claude-platform-on-aws)

| API | Status | Models |
| ----- | ----- | ----- |
| [Managed Agents](https://platform.claude.com/docs/en/managed-agents/overview) | Beta | [All models](https://platform.claude.com/docs/en/models/overview) |

### Required beta headers

[Beta headers overview](https://platform.claude.com/docs/en/api/beta-headers)

Beta headers allow you to access experimental features and new model capabilities before they become part of the standard API.

* `managed-agents-2026-04-01`

### Data handling

[Data handling overview](https://platform.claude.com/docs/en/manage-claude/api-and-data-retention#feature-eligibility)

| Item | Zero data retention | HIPAA |
| ----- | ----- | ----- |
| Status | Not eligible | Not eligible |
| Details | Not eligible for ZDR, except for self-hosted Managed Agents under Legacy ZDR. Sessions are stateful resources; transcripts persist until you delete them. [Learn more](https://platform.claude.com/docs/en/managed-agents/self-hosted-data-and-access#how-long-data-is-kept) | Not eligible for HIPAA. Applies to all Managed Agents sub-features. |

Applicable endpoints:

* `/v1/agents`
* `/v1/sessions`
* `/v1/environments`
