---
title: Async tools in Claude Managed Agents
url: https://platform.claude.com/docs/en/managed-agents/async-tools
description: Let the agent keep working and respond to your messages while its tool calls run.
featureMetadata:
  topic:
    title: Managed Agents
    url: https://platform.claude.com/docs/en/managed-agents/overview
  status: beta
  betaHeader: managed-agents-2026-04-01
  zdr:
    eligibility: not-eligible
    note: Not eligible for ZDR, except for self-hosted Managed Agents under Legacy ZDR. Sessions are stateful resources; transcripts persist until you delete them.
  supportedModels:
    - claude-fable-5-2
    - claude-mythos-5-2
    - claude-fable-5-1
    - claude-mythos-5-1
    - claude-fable-5
    - claude-mythos-5
    - claude-opus-5-6
    - claude-opus-5-5
    - claude-opus-5
    - claude-sonnet-5-6
    - claude-sonnet-5-5
    - claude-sonnet-5
    - claude-haiku-5-5
    - claude-opus-4-8
  supportedPlatforms:
    Claude API: beta
    Claude Platform on AWS: beta
    Claude Models on Google Cloud (Anthropic managed): beta
---

Suppose your agent starts a deploy that takes several minutes, and you want it to draft the release note in the meantime. By default, the agent can’t answer you or do anything else until the deploy ends.

With async tools, the agent can keep working and respond to your messages while its tool calls run. You turn async tools on for one session when you create it. If your agent’s tool calls are all short, a session without async tools is simpler. If you run your own tool loop, see [async tools on the Messages API](https://platform.claude.com/docs/en/agents-and-tools/tool-use/async-tools) instead.

Your client has to answer each tool call that waits on you when its event arrives. You might need to [update an existing client](https://platform.claude.com/docs/en/managed-agents/async-tools-run#update-an-existing-client). Read [Use async tools safely](https://platform.claude.com/docs/en/managed-agents/async-tools-safety) before you build. That matters most if a tool takes a risky step, such as a deploy or a payment.

## How async tools work

An ordinary tool call holds up the agent until the result arrives. With async tools, a script waits for the result instead, so the conversation goes on while the tool runs.

![The agent starts a script that calls a slow tool, and keeps answering your app until the script gives its output.](https://platform.claude.com/docs/images/async-tools-session.svg)

A sequence diagram. Your app gives the agent a task. The agent starts a script, and the script calls a slow tool that runs for minutes. Meanwhile, the conversation goes on: your app sends another message, and the agent replies. Then the tool returns its result to the script, the script gives its output to the agent, and the agent answers your app.

In a session with async tools, the agent can’t call its built-in, MCP, and custom tools directly. It writes short **scripts** that call them, and Anthropic’s servers run the scripts. A tool’s result goes to the script that made the call, and the agent reads the script’s output. Calls to all three kinds of tool can run while the agent continues.

The agent waits until a script gives output, a script ends, or a message arrives. It can then respond, start more scripts, or wait again. Each call keeps its [time limit](https://platform.claude.com/docs/en/managed-agents/async-tools-rules#how-scripts-run), except for calls that run as [MCP Tasks](https://platform.claude.com/docs/en/managed-agents/async-tools-features#mcp-tasks).

A call that runs emits the same types of events as in any other session, and no event shows a script or its output. The order changes, because events from the agent’s other work can come between a call and its result.

### Terms

The async tools pages use these terms for the state of the work:

* A call **waits on you** while it needs a confirmation or a result from your application or, in a [self-hosted sandbox](https://platform.claude.com/docs/en/managed-agents/self-hosted-sandboxes), from your worker.
* A call is **open** until it has a result.
* A script is **open** until the server ends it or until its code has completed and none of its calls is open.
* A **stop** halts the agent and usually leaves its scripts open. The budget, a refusal, and many errors cause a stop.

## Choose your path

* [Run a session with async tools](https://platform.claude.com/docs/en/managed-agents/async-tools-run): You want to turn async tools on and answer tool calls, in a new client or an existing one.
* [Build a client for async tools](https://platform.claude.com/docs/en/managed-agents/async-tools-tutorial): You want to learn by building one complete program.
* [Use async tools safely](https://platform.claude.com/docs/en/managed-agents/async-tools-safety): Your agent takes a risky step, or you rely on approvals.
* [Manage a session with async tools](https://platform.claude.com/docs/en/managed-agents/async-tools-manage): Your client works, and you want to send a message while calls run, end work early, or reconnect.
* [Async tools with other session features](https://platform.claude.com/docs/en/managed-agents/async-tools-features): You use another feature, such as subagents, outcomes, or scheduled deployments.
* [Script and thread rules for async tools](https://platform.claude.com/docs/en/managed-agents/async-tools-rules): You need an exact rule, such as a call’s time limit, when a thread goes idle, or what happens to scripts when the agent stops.
* [Errors in sessions with async tools](https://platform.claude.com/docs/en/managed-agents/async-tools-errors): A request failed, or the session reported an error.

## Availability

Async tools in Claude Managed Agents are in beta on select models.

### API support

* **[Managed Agents](https://platform.claude.com/docs/en/managed-agents/overview)**: Set `async_tools` to `{"type": "enabled"}` when you create the session.

#### Claude API, [Claude Models on Google Cloud (Anthropic managed)](https://platform.claude.com/docs/en/build-with-claude/claude-models-on-google-cloud/anthropic-managed)

| API | Status | Models |
| ----- | ----- | ----- |
| [Managed Agents](https://platform.claude.com/docs/en/managed-agents/overview) | Beta | [Claude Fable 5.2](https://platform.claude.com/docs/en/models/fable-5-2/overview), [Claude Mythos 5.2](https://platform.claude.com/docs/en/models/mythos-5-2/overview), [Claude Fable 5.1](https://platform.claude.com/docs/en/models/fable-5-1/overview), [Claude Mythos 5.1](https://platform.claude.com/docs/en/models/mythos-5-1/overview), [Claude Fable 5](https://platform.claude.com/docs/en/models/fable-5/overview), [Claude Mythos 5](https://platform.claude.com/docs/en/models/mythos-5/overview), [Claude Opus 5.6](https://platform.claude.com/docs/en/models/opus-5-6/overview), [Claude Opus 5.5](https://platform.claude.com/docs/en/models/opus-5-5/overview), [Claude Opus 5](https://platform.claude.com/docs/en/models/opus-5/overview), [Claude Opus 4.8](https://platform.claude.com/docs/en/models/opus-4-8/overview), [Claude Sonnet 5.6](https://platform.claude.com/docs/en/models/sonnet-5-6/overview), [Claude Sonnet 5.5](https://platform.claude.com/docs/en/models/sonnet-5-5/overview), [Claude Sonnet 5](https://platform.claude.com/docs/en/models/sonnet-5/overview), [Claude Haiku 5.5](https://platform.claude.com/docs/en/models/haiku-5-5/overview) |

#### [Claude Platform on AWS](https://platform.claude.com/docs/en/build-with-claude/claude-platform-on-aws)

| API | Status | Models |
| ----- | ----- | ----- |
| [Managed Agents](https://platform.claude.com/docs/en/managed-agents/overview) | Beta | Claude Fable 5.2, Claude Fable 5.1, Claude Fable 5, Claude Opus 5.6, Claude Opus 5.5, Claude Opus 5, Claude Opus 4.8, Claude Sonnet 5.6, Claude Sonnet 5.5, Claude Sonnet 5, Claude Haiku 5.5 |

### Required beta headers

[Beta headers overview](https://platform.claude.com/docs/en/api/beta-headers)

Beta headers allow you to access experimental features and new model capabilities before they become part of the standard API.

* `managed-agents-2026-04-01`

### Data handling

[Data handling overview](https://platform.claude.com/docs/en/manage-claude/api-and-data-retention#feature-eligibility)

| Item | Zero data retention | HIPAA |
| ----- | ----- | ----- |
| Status | Not eligible | Not eligible |
| Details | Not eligible for ZDR, except for self-hosted Managed Agents under Legacy ZDR. Sessions are stateful resources; transcripts persist until you delete them. [Learn more](https://platform.claude.com/docs/en/managed-agents/self-hosted-data-and-access#how-long-data-is-kept) | Not eligible for HIPAA. Applies to all Managed Agents sub-features. |

Applicable endpoints:

* `/v1/agents`
* `/v1/sessions`
* `/v1/environments`