---
title: Async tools with other session features
url: https://platform.claude.com/docs/en/managed-agents/async-tools-features
description: Check whether a Claude Managed Agents feature works with async tools, and which rules apply when it does.
featureMetadata:
  topic:
    title: Managed Agents
    url: https://platform.claude.com/docs/en/managed-agents/overview
  status: beta
  betaHeader: managed-agents-2026-04-01
---

This page lists how other Claude Managed Agents features work with [async tools](https://platform.claude.com/docs/en/managed-agents/async-tools). For what “open,” “stop,” and “waits on you” mean, see the [async tools terms](https://platform.claude.com/docs/en/managed-agents/async-tools#terms).

## Feature support

This table shows how each feature works in a session with async tools:

| Feature | With async tools |
| ----- | ----- |
| [Permission policies](https://platform.claude.com/docs/en/managed-agents/permission-policies) | Supported. See [what an approval holds back](https://platform.claude.com/docs/en/managed-agents/async-tools-safety#approvals-hold-one-call). |
| [Session budgets](https://platform.claude.com/docs/en/managed-agents/budgets) | Supported. See the [rules at the cap](https://platform.claude.com/docs/en/managed-agents/async-tools-features#session-budgets). |
| [Subagents and advisors](https://platform.claude.com/docs/en/managed-agents/multiagent-orchestration) | Supported. See the [rules for other threads](https://platform.claude.com/docs/en/managed-agents/async-tools-features#subagents-workflow-runs-and-advisors). |
| [Workflow runs](https://platform.claude.com/docs/en/managed-agents/workflow-runs) | Supported. See the [rules for other threads](https://platform.claude.com/docs/en/managed-agents/async-tools-features#subagents-workflow-runs-and-advisors). |
| [Defined outcomes](https://platform.claude.com/docs/en/managed-agents/define-outcomes) | Supported. See [when an evaluation starts](https://platform.claude.com/docs/en/managed-agents/async-tools-features#outcomes). |
| [MCP servers](https://platform.claude.com/docs/en/managed-agents/mcp-connector) | Supported. See the [time limits for calls](https://platform.claude.com/docs/en/managed-agents/async-tools-rules#how-scripts-run). |
| [Self-hosted sandboxes](https://platform.claude.com/docs/en/managed-agents/self-hosted-sandboxes) | Supported. First, [update your worker](https://platform.claude.com/docs/en/managed-agents/async-tools-run#update-an-existing-client). |
| [Session webhooks](https://platform.claude.com/docs/en/managed-agents/webhooks) | Supported, but [a call might get no webhook](https://platform.claude.com/docs/en/managed-agents/async-tools-run#answer-tool-calls-as-they-arrive). |
| [Web fetch](https://platform.claude.com/docs/en/managed-agents/secure-deployment#restrict-web-search-and-web-fetch) | Supported. See the [rule for URLs in results](https://platform.claude.com/docs/en/managed-agents/async-tools-features#web-fetch). |
| [Scheduled deployments](https://platform.claude.com/docs/en/managed-agents/scheduled-deployments) | Supported. See [Run sessions with async tools](https://platform.claude.com/docs/en/managed-agents/scheduled-deployments#run-sessions-with-async-tools). |
| [OpenTelemetry spans](https://platform.claude.com/docs/en/api/opentelemetry/spans) | Supported. See [which spans appear](https://platform.claude.com/docs/en/managed-agents/async-tools-features#open-telemetry). |

## Session budgets

When the session reaches the cap of its [session budget](https://platform.claude.com/docs/en/managed-agents/budgets), these rules apply:

* New calls don’t run. A script gets an error for the first one that it makes.
* Open scripts and their open calls can continue, and they add to the list cost until they end. A call that you allow at the cap still runs.
* If a script makes another call after that error, the server ends the script once its open calls have results.
* If the server has paused scripts because the agent has a lot of unread output, it ends them once none of that thread’s calls runs or waits on you.
* To keep such scripts, raise or remove the budget before any of that thread’s open calls gets a result. For a call that waits on you, that means before you answer it.
* If the only calls that run on a thread are [MCP Tasks](https://platform.claude.com/docs/en/managed-agents/async-tools-features#mcp-tasks), the server cancels them and ends their scripts. It closes those scripts’ open calls, even calls that wait on you.

## Subagents, workflow runs, and advisors

The following rules apply when a session has more than one thread:

* A subagent’s call that waits on you reaches the primary thread’s stream immediately. A result that the server writes for that call appears on the subagent’s stream. If the server closes the call or you deny it, a copy of the error result also appears on the primary thread’s stream. The copy can come before the call’s event, so don’t start a call that already has a result. If the subagent’s thread is archived, its call might get no copy.
* A subagent can read a script’s output and then wait without replying to the primary thread. The server can remind it once to reply, which adds a model request.
* A subagent’s final reply to the primary thread waits until the subagent’s turn ends, but the subagent can send a message sooner.
* A [run’s thread](https://platform.claude.com/docs/en/managed-agents/workflow-runs#a-runs-threads) follows the rules for a subagent’s thread and two rules of its own. A [stop other than the budget](https://platform.claude.com/docs/en/managed-agents/async-tools-rules#if-a-turn-stops-while-scripts-are-open) fails the thread, ends its scripts, and closes its open calls, even calls that wait on you. When the server accepts the thread’s result, it also ends the thread’s scripts and closes their calls. A result that you send for such a call can return 400 once the server has archived the thread. See [While a run is open](https://platform.claude.com/docs/en/managed-agents/workflow-runs#while-a-run-is-open).
* A thread stays `running` while it consults an [advisor model](https://platform.claude.com/docs/en/managed-agents/multiagent-orchestration#give-the-session-an-advisor), and a message can wait for the advice.
* Async tools don’t apply to an advisor’s thread or to the thread of an outcome evaluation.

## Outcomes

An outcome evaluation waits until the [turn ends](https://platform.claude.com/docs/en/managed-agents/async-tools-rules#when-the-session-goes-idle), and so does a `user.define_outcome` that you send while the session is `running`. At `requires_action`, that event gets a 400 error.

## MCP Tasks

An MCP server can run a call as an **MCP Task**, which can last longer than the [usual time limit for an MCP tool](https://platform.claude.com/docs/en/managed-agents/async-tools-rules#how-scripts-run). The agent can do other work in the meantime, and the script gets the result when the MCP Task ends.

The session must have async tools, and the MCP server must support the [MCP Tasks extension](https://modelcontextprotocol.io/extensions/tasks/overview) and protocol version `2026-07-28`. The MCP server determines which calls become MCP Tasks. To connect an MCP server, see [MCP connector](https://platform.claude.com/docs/en/managed-agents/mcp-connector) and [Authenticate with vaults](https://platform.claude.com/docs/en/managed-agents/vaults).

* **Events:** An MCP Task has the same events as any other MCP tool call. Its `agent.mcp_tool_result` event comes when the call ends.
* **Status:** The thread stays `running` while an MCP Task runs, so runtime accrues. For what happens at a session’s budget, see [Session budgets](https://platform.claude.com/docs/en/managed-agents/async-tools-features#session-budgets).
* **Progress:** The agent can’t see the progress of a running MCP Task, even if the MCP server reports it.
* **Time limit:** A call that becomes an MCP Task can stay open for up to 24 hours.
* **Reauthentication:** If the session requires reauthentication before the MCP Task ends, the session goes idle with an error, and the script doesn’t get the result. On [Claude Platform on AWS](https://platform.claude.com/docs/en/build-with-claude/claude-platform-on-aws#claude-managed-agents), that occurs 6 hours after the last user event, so send a `user.message` before then. That message doesn’t reauthenticate a subagent’s thread, so run long MCP Tasks on the primary thread. On first-party Claude Managed Agents, it can occur once a session is several days old, so start long MCP Tasks in a new session.

Anthropic’s server checks an MCP Task’s status until the MCP Task ends. In cases such as these, Anthropic’s server [closes the call with an error result](https://platform.claude.com/docs/en/managed-agents/async-tools-rules#if-the-server-closes-a-call) instead. The work might still complete on the MCP server.

The table shows whether the MCP server gets a request to cancel the MCP Task:

| Case | Cancel request |
| ----- | ----- |
| Anthropic’s server ends the script, such as at an interrupt | Yes |
| The MCP Task asks for input, which a session can’t give | Yes |
| The call reaches its time limit | No |
| The MCP server rejects a status check, or status checks keep failing | No |

## Web fetch

A URL in a custom tool’s result might not count as a [URL that appeared in the session](https://platform.claude.com/docs/en/managed-agents/secure-deployment#restrict-web-search-and-web-fetch). If the agent must fetch the URL, check that it’s a URL that you expect, and then send it in a `user.message`.

## OpenTelemetry

A script has no [OpenTelemetry span](https://platform.claude.com/docs/en/api/opentelemetry/spans), and neither does a call that has no event. The span of a call that the API runs is a child of the turn span in which the call runs, and it can overlap model requests. A turn span covers one period of `running`, so a turn that goes idle at `requires_action` has more than one.