---
title: Build a client for async tools
url: https://platform.claude.com/docs/en/managed-agents/async-tools-tutorial
description: Write a complete program that runs a slow custom tool in the background and messages the agent while the tool runs.
featureMetadata:
  topic:
    title: Managed Agents
    url: https://platform.claude.com/docs/en/managed-agents/overview
  status: beta
  betaHeader: managed-agents-2026-04-01
---

Suppose you ask your release agent to deploy, and then remember that the release note is due. You want the draft now, not after the deploy ends.

In this tutorial, you’ll build a client that gets both from one session with [async tools](https://platform.claude.com/docs/en/managed-agents/async-tools). You’ll learn how to run a custom tool in the background, send a message while it runs, and tell when the turn is over. It takes about 10 minutes.

## Before you begin

You need the following:

* The [latest version of the SDK](https://platform.claude.com/docs/en/cli-sdks-libraries/overview#latest-versions)
* A credential that the SDK can find, such as your [CLI sign-in](https://platform.claude.com/docs/en/manage-claude/authentication#sign-in-with-the-cli)
* An [agent environment](https://platform.claude.com/docs/en/managed-agents/environments)

## Create the agent

Create an agent with one [custom tool](https://platform.claude.com/docs/en/managed-agents/tools#custom-tools), `deploy`. Async tools need no change to a tool’s definition:

<CodeGroup defaultLanguage="CLI">
  <CodeGroupItem>
    This request sends the access token from your [CLI sign-in](https://platform.claude.com/docs/en/manage-claude/authentication#sign-in-with-the-cli). A workload, such as a CI job, uses a token from [Workload Identity Federation](https://platform.claude.com/docs/en/manage-claude/workload-identity-federation#authenticate-from-your-workload) instead. If you have a Developer API key, [send the key in place of the token](https://platform.claude.com/docs/en/manage-claude/api-keys#run-the-docs-samples-with-a-key).

    ```bash cURL
    curl -fsSL https://api.anthropic.com/v1/agents \
      -H "Authorization: Bearer $(ant auth print-credentials --access-token)" \
      -H "anthropic-version: 2026-10-21" \
      -H "anthropic-beta: managed-agents-2026-04-01" \
      -H "content-type: application/json" \
      -d '{
        "name": "Release Agent",
        "model": "claude-opus-5-6",
        "tools": [
          {
            "type": "custom",
            "name": "deploy",
            "description": "Deploy a Git branch to staging",
            "input_schema": {
              "type": "object",
              "properties": {
                "branch": {"type": "string", "description": "Branch name"}
              },
              "required": ["branch"]
            }
          }
        ]
      }'
    ```
  </CodeGroupItem>

  <CodeGroupItem>
    ```bash CLI
    ant apply agent.md
    ```

    <File filename="agent.md">
      ```markdown
      ---
      name: Release Agent
      model: claude-opus-5-6
      tools:
        - type: custom
          name: deploy
          description: Deploy a Git branch to staging
          input_schema:
            type: object
            properties:
              branch:
                type: string
                description: Branch name
            required:
              - branch
      ---
      ```
    </File>

    The agent’s ID is in `claude-lock.json`.
  </CodeGroupItem>

  ```python Python
  from anthropic import Anthropic

  client = Anthropic()

  agent = client.beta.agents.create(
      name="Release Agent",
      model="claude-opus-5-6",
      tools=[
          {
              "type": "custom",
              "name": "deploy",
              "description": "Deploy a Git branch to staging",
              "input_schema": {
                  "type": "object",
                  "properties": {
                      "branch": {"type": "string", "description": "Branch name"},
                  },
                  "required": ["branch"],
              },
          },
      ],
  )
  print(agent.id)
  ```

  ```typescript TypeScript
  import Anthropic from "@anthropic-ai/sdk";

  const client = new Anthropic();

  const agent = await client.beta.agents.create({
    name: "Release Agent",
    model: "claude-opus-5-6",
    tools: [
      {
        type: "custom",
        name: "deploy",
        description: "Deploy a Git branch to staging",
        input_schema: {
          type: "object",
          properties: { branch: { type: "string", description: "Branch name" } },
          required: ["branch"]
        }
      }
    ]
  });
  console.log(agent.id);
  ```

  ```csharp C#
  using System.Text.Json;
  using Anthropic;
  using Anthropic.Models.Beta.Agents;

  var client = new AnthropicClient();

  var agent = await client.Beta.Agents.Create(new()
  {
      Name = "Release Agent",
      Model = BetaManagedAgentsModel.ClaudeOpus5_6,
      Tools =
      [
          new BetaManagedAgentsCustomToolParams
          {
              Name = "deploy",
              Description = "Deploy a Git branch to staging",
              InputSchema = new()
              {
                  Properties = new Dictionary<string, JsonElement>
                  {
                      ["branch"] = JsonSerializer.SerializeToElement(
                          new { type = "string", description = "Branch name" }
                      ),
                  },
                  Required = ["branch"],
              },
          },
      ],
  });
  Console.WriteLine(agent.ID);
  ```

  ```go Go
  package main

  import (
  	"context"
  	"fmt"

  	"github.com/anthropics/anthropic-sdk-go/v2"
  )

  func main() {
  	client := anthropic.NewClient()
  	ctx := context.Background()

  	agent, err := client.Beta.Agents.New(ctx, anthropic.BetaAgentNewParams{
  		Name: "Release Agent",
  		Model: anthropic.BetaManagedAgentsModelConfigParams{
  			ID: anthropic.BetaManagedAgentsModelClaudeOpus5_6,
  		},
  		Tools: []anthropic.BetaAgentNewParamsToolUnion{{
  			OfCustom: &anthropic.BetaManagedAgentsCustomToolParams{
  				Name:        "deploy",
  				Description: "Deploy a Git branch to staging",
  				InputSchema: anthropic.BetaManagedAgentsCustomToolInputSchemaParam{
  					Properties: map[string]any{
  						"branch": map[string]any{
  							"type":        "string",
  							"description": "Branch name",
  						},
  					},
  					Required: []string{"branch"},
  				},
  			},
  		}},
  	})
  	if err != nil {
  		panic(err)
  	}
  	fmt.Println(agent.ID)
  }
  ```

  ```java Java
  import com.anthropic.client.okhttp.AnthropicOkHttpClient;
  import com.anthropic.core.JsonValue;
  import com.anthropic.models.beta.agents.*;
  import java.util.Map;

  void main() {
      var client = AnthropicOkHttpClient.fromEnv();

      var agent = client.beta().agents().create(AgentCreateParams.builder()
          .name("Release Agent")
          .model(BetaManagedAgentsModel.CLAUDE_OPUS_5_6)
          .addTool(BetaManagedAgentsCustomToolParams.builder()
              .name("deploy")
              .description("Deploy a Git branch to staging")
              .inputSchema(BetaManagedAgentsCustomToolInputSchema.builder()
                  .properties(BetaManagedAgentsCustomToolInputSchema.Properties.builder()
                      .putAdditionalProperty("branch", JsonValue.from(Map.of(
                          "type", "string",
                          "description", "Branch name")))
                      .build())
                  .addRequired("branch")
                  .build())
              .build())
          .build());
      IO.println(agent.id());
  }
  ```

  ```php PHP
  use Anthropic\Beta\Agents\BetaManagedAgentsCustomToolInputSchema;
  use Anthropic\Beta\Agents\BetaManagedAgentsCustomToolParams;
  use Anthropic\Beta\Agents\BetaManagedAgentsModel;
  use Anthropic\Client;

  require_once __DIR__ . '/vendor/autoload.php';

  $client = new Client();

  $agent = $client->beta->agents->create(
      name: 'Release Agent',
      model: BetaManagedAgentsModel::CLAUDE_OPUS_5_6,
      tools: [
          BetaManagedAgentsCustomToolParams::with(
              name: 'deploy',
              description: 'Deploy a Git branch to staging',
              inputSchema: BetaManagedAgentsCustomToolInputSchema::with(
                  properties: ['branch' => ['type' => 'string', 'description' => 'Branch name']],
                  required: ['branch'],
              ),
          ),
      ],
  );
  echo $agent->id, PHP_EOL;
  ```

  ```ruby Ruby
  require "anthropic"

  client = Anthropic::Client.new

  agent = client.beta.agents.create(
    name: "Release Agent",
    model: Anthropic::Beta::BetaManagedAgentsModel::CLAUDE_OPUS_5_6,
    tools: [
      {
        type: :custom,
        name: "deploy",
        description: "Deploy a Git branch to staging",
        input_schema: {
          type: :object,
          properties: { branch: { type: "string", description: "Branch name" } },
          required: ["branch"]
        }
      }
    ]
  )
  puts agent.id
  ```

  ```rust Rust
  use anthropic::{
      Client,
      types::beta::agents::{
          AgentCreateParams, BetaManagedAgentsCustomToolInputSchema,
          BetaManagedAgentsCustomToolParams, BetaManagedAgentsModel,
      },
  };
  use serde_json::json;

  #[tokio::main]
  async fn main() -> anthropic::Result<()> {
      let client = Client::from_env()?;

      let schema = BetaManagedAgentsCustomToolInputSchema::try_from(json!({
          "type": "object",
          "properties": {
              "branch": { "type": "string", "description": "Branch name" },
          },
          "required": ["branch"],
      }))?;
      let deploy = BetaManagedAgentsCustomToolParams::builder()
          .name("deploy")
          .description("Deploy a Git branch to staging")
          .input_schema(schema)
          .build();
      let params = AgentCreateParams::builder()
          .name("Release Agent")
          .model(BetaManagedAgentsModel::ClaudeOpus5_6)
          .add_tool(deploy)
          .build();
      let agent = client.beta().agents().create(params).await?;
      println!("{}", agent.id);
      Ok(())
  }
  ```
</CodeGroup>

Keep the agent’s ID, which starts with `agent_`.

## Create the session

Create a session for that agent, as [Turn on async tools](https://platform.claude.com/docs/en/managed-agents/async-tools-run#turn-on-async-tools) shows. Keep the session’s ID, which starts with `sesn_`. If the request returns a 400 error, see the [errors for creating a session](https://platform.claude.com/docs/en/managed-agents/async-tools-errors#while-you-create-a-session).

## Set up the program

This section and the next two each add one part of a single program. Put the parts for your language in order in one new file. The program prints nothing until you add the last part.

The first part creates the client and defines a stand-in for your deployment code, which sleeps for 2 seconds. Replace `sesn_...` with your session’s ID:

<CodeGroup exclude="shell:cURL, shell:CLI">
  <CodeGroupItem language="cURL">
    This workflow needs more logic than a single shell command. Use the [Anthropic SDK](https://platform.claude.com/docs/en/cli-sdks-libraries/overview) to run it.
  </CodeGroupItem>

  <CodeGroupItem language="CLI">
    This workflow needs more logic than a single shell command. Use the [Anthropic SDK](https://platform.claude.com/docs/en/cli-sdks-libraries/overview) to run it.
  </CodeGroupItem>

  ```python Python
  import threading
  import time

  from anthropic import Anthropic

  client = Anthropic()

  session_id = "sesn_..."


  def run_deploy(tool_input: dict[str, object]) -> str:
      time.sleep(2)
      if "branch" not in tool_input:
          raise ValueError("branch is required")
      return "Deployed to staging."
  ```

  ```typescript TypeScript
  import Anthropic from "@anthropic-ai/sdk";

  const client = new Anthropic();

  const sessionId = "sesn_...";

  async function runDeploy(input: Record<string, unknown>): Promise<string> {
    await new Promise((resolve) => setTimeout(resolve, 2000));
    if (!("branch" in input)) {
      throw new Error("branch is required");
    }
    return "Deployed to staging.";
  }
  ```

  ```csharp C#
  using System.Text.Json;
  using Anthropic;
  using Anthropic.Models.Beta.Sessions.Events;

  var client = new AnthropicClient();

  var sessionId = "sesn_...";

  static async Task<string> RunDeploy(IReadOnlyDictionary<string, JsonElement> input)
  {
      await Task.Delay(TimeSpan.FromSeconds(2));
      return input.ContainsKey("branch")
          ? "Deployed to staging."
          : throw new ArgumentException("branch is required");
  }
  ```

  ```go Go
  package main

  import (
  	"context"
  	"errors"
  	"fmt"
  	"log"
  	"sync"
  	"time"

  	"github.com/anthropics/anthropic-sdk-go/v2"
  )

  func runDeploy(input map[string]any) (string, error) {
  	time.Sleep(2 * time.Second)
  	if _, ok := input["branch"]; !ok {
  		return "", errors.New("branch is required")
  	}
  	return "Deployed to staging.", nil
  }

  func main() {
  	ctx := context.Background()
  	client := anthropic.NewClient()

  	sessionID := "sesn_..."
  ```

  ```java Java
  import com.anthropic.client.AnthropicClient;
  import com.anthropic.client.okhttp.AnthropicOkHttpClient;
  import com.anthropic.models.beta.sessions.events.BetaManagedAgentsAgentCustomToolUseEvent;
  import com.anthropic.models.beta.sessions.events.BetaManagedAgentsUserCustomToolResultEventParams;
  import com.anthropic.models.beta.sessions.events.BetaManagedAgentsUserMessageEventParams;
  import com.anthropic.models.beta.sessions.events.EventSendParams;

  final AnthropicClient client = AnthropicOkHttpClient.fromEnv();

  final String sessionId = "sesn_...";

  String runDeploy(BetaManagedAgentsAgentCustomToolUseEvent.Input input) throws InterruptedException {
      Thread.sleep(Duration.ofSeconds(2));
      if (!input._additionalProperties().containsKey("branch")) {
          throw new IllegalArgumentException("branch is required");
      }
      return "Deployed to staging.";
  }
  ```

  ```php PHP
  // Start the file with the opening PHP tag
  use Anthropic\Beta\Sessions\Events\ManagedAgentsTextBlock;
  use Anthropic\Beta\Sessions\Events\ManagedAgentsUserCustomToolResultEventParams;
  use Anthropic\Beta\Sessions\Events\ManagedAgentsUserMessageEventParams;
  use Anthropic\Client;

  require_once __DIR__ . '/vendor/autoload.php';

  $client = new Client();

  $sessionId = 'sesn_...';

  $runDeploy = function (mixed $input): string {
      sleep(2);
      if (!is_array($input) || !array_key_exists('branch', $input)) {
          throw new \InvalidArgumentException('branch is required');
      }
      return 'Deployed to staging.';
  };
  ```

  ```ruby Ruby
  require "anthropic"

  client = Anthropic::Client.new

  session_id = "sesn_..."

  run_deploy = lambda do |input|
    sleep 2
    raise ArgumentError, "branch is required" unless input.key?(:branch)
    "Deployed to staging."
  end
  ```

  ```rust Rust
  use std::time::Duration;

  use anthropic::{
      Client,
      types::beta::sessions::events::{
          BetaManagedAgentsAgentCustomToolUseEvent,
          BetaManagedAgentsAgentMessageContentBlock as Block, BetaManagedAgentsEventParams,
          BetaManagedAgentsSessionStatusIdleEventStopReason as StopReason,
          BetaManagedAgentsStreamSessionEvents as Event,
          BetaManagedAgentsUserCustomToolResultEventParams, EventSendParams,
      },
  };
  use serde_json::Value;

  const SESSION_ID: &str = "sesn_...";

  #[tokio::main]
  async fn main() -> anyhow::Result<()> {
      let client = Client::from_env()?;
      serve(&client).await
  }

  async fn run_deploy(input: &Value) -> anyhow::Result<&'static str> {
      tokio::time::sleep(Duration::from_secs(2)).await;
      anyhow::ensure!(input.get("branch").is_some(), "branch is required");
      Ok("Deployed to staging.")
  }
  ```
</CodeGroup>

## Run the tool and send its result

Next, add the code that sends a message and the code that runs the tool. If the deploy fails, the program sends an error result, because a call stays open until it has a result:

<CodeGroup exclude="shell:cURL, shell:CLI">
  <CodeGroupItem language="cURL">
    This workflow needs more logic than a single shell command. Use the [Anthropic SDK](https://platform.claude.com/docs/en/cli-sdks-libraries/overview) to run it.
  </CodeGroupItem>

  <CodeGroupItem language="CLI">
    This workflow needs more logic than a single shell command. Use the [Anthropic SDK](https://platform.claude.com/docs/en/cli-sdks-libraries/overview) to run it.
  </CodeGroupItem>

  ```python Python
  def send_message(text: str) -> None:
      client.beta.sessions.events.send(
          session_id,
          events=[{"type": "user.message", "content": [{"type": "text", "text": text}]}],
      )


  def deploy(call_id: str, tool_input: dict[str, object]) -> None:
      try:
          text, is_error = run_deploy(tool_input), False  # Your own code
      except Exception as error:
          text, is_error = f"Deploy failed: {error}", True
      client.beta.sessions.events.send(
          session_id,
          events=[
              {
                  "type": "user.custom_tool_result",
                  "custom_tool_use_id": call_id,
                  "content": [{"type": "text", "text": text}],
                  "is_error": is_error,
              },
          ],
      )
  ```

  ```typescript TypeScript
  async function sendMessage(text: string): Promise<void> {
    await client.beta.sessions.events.send(sessionId, {
      events: [{ type: "user.message", content: [{ type: "text", text }] }]
    });
  }

  async function deploy(callId: string, input: Record<string, unknown>): Promise<void> {
    let text: string;
    let isError = false;
    try {
      text = await runDeploy(input); // Your own code
    } catch (error) {
      text = `Deploy failed: ${error instanceof Error ? error.message : error}`;
      isError = true;
    }
    await client.beta.sessions.events.send(sessionId, {
      events: [
        {
          type: "user.custom_tool_result",
          custom_tool_use_id: callId,
          content: [{ type: "text", text }],
          is_error: isError
        }
      ]
    });
  }
  ```

  ```csharp C#
  Task SendMessage(string text) => client.Beta.Sessions.Events.Send(sessionId, new()
  {
      Events =
      [
          new BetaManagedAgentsUserMessageEventParams
          {
              Content = [new BetaManagedAgentsTextBlock { Text = text }],
          },
      ],
  });

  async Task Deploy(string callId, IReadOnlyDictionary<string, JsonElement> input)
  {
      var (text, isError) = ("", false);
      try
      {
          text = await RunDeploy(input);  // Your own code
      }
      catch (Exception error)
      {
          (text, isError) = ($"Deploy failed: {error.Message}", true);
      }
      try
      {
          await client.Beta.Sessions.Events.Send(sessionId, new()
          {
              Events =
              [
                  new BetaManagedAgentsUserCustomToolResultEventParams
                  {
                      CustomToolUseID = callId,
                      Content = [new BetaManagedAgentsTextBlock { Text = text }],
                      IsError = isError,
                  },
              ],
          });
      }
      catch (Exception error)
      {
          Console.Error.WriteLine(error);
      }
  }
  ```

  ```go Go
  send := func(event anthropic.BetaManagedAgentsEventParamsUnion) error {
  	_, err := client.Beta.Sessions.Events.Send(ctx, sessionID, anthropic.BetaSessionEventSendParams{
  		Events: []anthropic.BetaManagedAgentsEventParamsUnion{event},
  	})
  	return err
  }
  sendMessage := func(text string) {
  	if err := send(anthropic.BetaManagedAgentsEventParamsUnion{
  		OfUserMessage: &anthropic.BetaManagedAgentsUserMessageEventParams{
  			Content: []anthropic.BetaManagedAgentsUserMessageEventParamsContentUnion{{
  				OfText: &anthropic.BetaManagedAgentsTextBlockParam{Text: text},
  			}},
  		},
  	}); err != nil {
  		panic(err)
  	}
  }
  deploy := func(callID string, input map[string]any) {
  	text, deployErr := runDeploy(input) // Your own code
  	if deployErr != nil {
  		text = "Deploy failed: " + deployErr.Error()
  	}
  	if err := send(anthropic.BetaManagedAgentsEventParamsUnion{
  		OfUserCustomToolResult: &anthropic.BetaManagedAgentsUserCustomToolResultEventParams{
  			CustomToolUseID: callID,
  			Content: []anthropic.BetaManagedAgentsUserCustomToolResultEventParamsContentUnion{{
  				OfText: &anthropic.BetaManagedAgentsTextBlockParam{Text: text},
  			}},
  			IsError: anthropic.Bool(deployErr != nil),
  		},
  	}); err != nil {
  		log.Print(err)
  	}
  }
  ```

  ```java Java
  void sendMessage(String text) {
      client.beta().sessions().events().send(
          sessionId,
          EventSendParams.builder()
              .addEvent(BetaManagedAgentsUserMessageEventParams.builder()
                  .addTextContent(text)
                  .build())
              .build());
  }

  void deploy(String callId, BetaManagedAgentsAgentCustomToolUseEvent.Input input) {
      var result = BetaManagedAgentsUserCustomToolResultEventParams.builder()
          .customToolUseId(callId);
      try {
          var output = runDeploy(input);  // Your own code
          result.addTextContent(output)
              .isError(false);
      } catch (Exception error) {
          result.addTextContent("Deploy failed: " + error.getMessage())
              .isError(true);
      }
      client.beta().sessions().events().send(
          sessionId,
          EventSendParams.builder()
              .addEvent(result.build())
              .build());
  }
  ```

  ```php PHP
  // PHP has no built-in threads, so each call runs this command-line script again
  // in its own process. Put this block above any code that creates API resources.
  if (isset($argv[3])) {
      [, $sessionId, $callId, $input] = $argv;
      try {
          [$text, $isError] = [$runDeploy(json_decode($input, true)), false]; // Your own code
      } catch (\Throwable $error) {
          [$text, $isError] = ["Deploy failed: {$error->getMessage()}", true];
      }
      $client->beta->sessions->events->send($sessionId, events: [
          ManagedAgentsUserCustomToolResultEventParams::with(
              customToolUseID: $callId,
              content: [ManagedAgentsTextBlock::with(text: $text)],
              isError: $isError,
          ),
      ]);
      exit;
  }

  $sendMessage = fn (string $text) => $client->beta->sessions->events->send($sessionId, events: [
      ManagedAgentsUserMessageEventParams::with(content: [ManagedAgentsTextBlock::with(text: $text)]),
  ]);
  ```

  ```ruby Ruby
  send_message = lambda do |text|
    client.beta.sessions.events.send_(
      session_id,
      events: [{ type: "user.message", content: [{ type: "text", text: text }] }]
    )
  end

  deploy = lambda do |call_id, input|
    text, is_error = begin
      [run_deploy.call(input), false] # Your own code
    rescue => error
      ["Deploy failed: #{error.message}", true]
    end
    client.beta.sessions.events.send_(
      session_id,
      events: [{
        type: "user.custom_tool_result",
        custom_tool_use_id: call_id,
        content: [{ type: "text", text: text }],
        is_error: is_error
      }]
    )
  end
  ```

  ```rust Rust
  async fn send(client: &Client, event: BetaManagedAgentsEventParams) -> anyhow::Result<()> {
      let params = EventSendParams::builder()
          .session_id(SESSION_ID)
          .events([event])
          .build();
      client.beta().sessions().events().send(params).await?;
      Ok(())
  }

  async fn send_message(client: &Client, text: &str) -> anyhow::Result<()> {
      send(client, BetaManagedAgentsEventParams::user_message(text)).await
  }

  async fn deploy(
      client: Client,
      call: BetaManagedAgentsAgentCustomToolUseEvent,
  ) -> anyhow::Result<()> {
      let result = BetaManagedAgentsUserCustomToolResultEventParams::new(call.id);
      // Your own code
      let result = match run_deploy(&call.input).await {
          Ok(text) => result.content(text),
          Err(error) => result
              .content(format!("Deploy failed: {error}"))
              .is_error(true),
      };
      send(&client, result.into()).await
  }
  ```
</CodeGroup>

## Read the event stream

The last part opens the event stream and asks for a deploy. When the call’s event arrives, the program starts `deploy` in the background and asks for the release note. It keeps reading at `requires_action`, because the turn isn’t over while a call [waits on you](https://platform.claude.com/docs/en/managed-agents/async-tools#terms).

The program doesn’t check each call’s [permission outcome](https://platform.claude.com/docs/en/managed-agents/permission-policies#act-on-the-outcome-of-each-call), so use it only with tools on `always_allow`. That’s the default for a custom tool that you create through the API.

<CodeGroup exclude="shell:cURL, shell:CLI">
  <CodeGroupItem language="cURL">
    This workflow needs more logic than a single shell command. Use the [Anthropic SDK](https://platform.claude.com/docs/en/cli-sdks-libraries/overview) to run it.
  </CodeGroupItem>

  <CodeGroupItem language="CLI">
    This workflow needs more logic than a single shell command. Use the [Anthropic SDK](https://platform.claude.com/docs/en/cli-sdks-libraries/overview) to run it.
  </CodeGroupItem>

  ```python Python
  # Open the stream first, then send the user message
  with client.beta.sessions.events.stream(session_id) as stream:
      send_message("Deploy main to staging.")
      for event in stream:
          match event.type:
              case "agent.custom_tool_use" if event.name == "deploy":
                  # Run the tool in the background
                  threading.Thread(target=deploy, args=(event.id, event.input)).start()
                  send_message("While that runs, draft the release note.")
              case "agent.message":
                  for block in event.content:
                      if block.type == "text":
                          print(block.text)
              case "session.status_idle":
                  # At requires_action, a call waits on you, so keep reading
                  if event.stop_reason.type != "requires_action":
                      print(f"Session idle: {event.stop_reason.type}")
                      break
              case "session.status_terminated":
                  break
  ```

  ```typescript TypeScript
  // Open the stream first, then send the user message
  const stream = await client.beta.sessions.events.stream(sessionId);
  await sendMessage("Deploy main to staging.");

  events: for await (const event of stream) {
    switch (event.type) {
      case "agent.custom_tool_use":
        if (event.name === "deploy") {
          // Run the tool in the background
          deploy(event.id, event.input).catch(console.error);
          await sendMessage("While that runs, draft the release note.");
        }
        break;
      case "agent.message":
        for (const block of event.content) {
          if (block.type === "text") {
            console.log(block.text);
          }
        }
        break;
      case "session.status_idle":
        // At requires_action, a call waits on you, so keep reading
        if (event.stop_reason.type !== "requires_action") {
          console.log(`Session idle: ${event.stop_reason.type}`);
          break events;
        }
        break;
      case "session.status_terminated":
        break events;
    }
  }
  ```

  ```csharp C#
  var deploys = new List<Task>();

  // Open the stream first, then send the user message. The raw-response call
  // opens the stream now. The plain call would wait for the first read.
  using var stream = await client.Beta.Sessions.Events.WithRawResponse.StreamStreaming(sessionId);
  await SendMessage("Deploy main to staging.");

  await foreach (var streamEvent in stream.Enumerate())
  {
      if (streamEvent.Value is BetaManagedAgentsAgentCustomToolUseEvent { Name: "deploy" } call)
      {
          // Run the tool in the background
          deploys.Add(Task.Run(() => Deploy(call.ID, call.Input)));
          await SendMessage("While that runs, draft the release note.");
      }
      else if (streamEvent.Value is BetaManagedAgentsAgentMessageEvent message)
      {
          foreach (var block in message.Content)
          {
              if (block.Value is BetaManagedAgentsTextBlock textBlock)
              {
                  Console.WriteLine(textBlock.Text);
              }
          }
      }
      else if (streamEvent.Value is BetaManagedAgentsSessionStatusIdleEvent idle)
      {
          // At requires_action, a call waits on you, so keep reading
          if (idle.StopReason.Value is not BetaManagedAgentsSessionRequiresAction)
          {
              Console.WriteLine($"Session idle: {idle.StopReason.Type.Raw()}");
              break;
          }
      }
      else if (streamEvent.Value is BetaManagedAgentsSessionStatusTerminatedEvent)
      {
          break;
      }
  }
  await Task.WhenAll(deploys);
  ```

  ```go Go
  	var deploys sync.WaitGroup
  	defer deploys.Wait()

  	// Open the stream first, then send the user message
  	stream := client.Beta.Sessions.Events.StreamEvents(ctx, sessionID, anthropic.BetaSessionEventStreamParams{})
  	defer stream.Close()
  	if err := stream.Err(); err != nil {
  		panic(err)
  	}
  	sendMessage("Deploy main to staging.")

  events:
  	for stream.Next() {
  		switch event := stream.Current().AsAny().(type) {
  		case anthropic.BetaManagedAgentsAgentCustomToolUseEvent:
  			if event.Name == "deploy" {
  				// Run the tool in the background
  				deploys.Go(func() { deploy(event.ID, event.Input) })
  				sendMessage("While that runs, draft the release note.")
  			}
  		case anthropic.BetaManagedAgentsAgentMessageEvent:
  			for _, block := range event.Content {
  				if block.Type == "text" {
  					fmt.Println(block.Text)
  				}
  			}
  		case anthropic.BetaManagedAgentsSessionStatusIdleEvent:
  			// At requires_action, a call waits on you, so keep reading
  			if event.StopReason.Type != "requires_action" {
  				fmt.Printf("Session idle: %s\n", event.StopReason.Type)
  				break events
  			}
  		case anthropic.BetaManagedAgentsSessionStatusTerminatedEvent:
  			break events
  		}
  	}
  	if err := stream.Err(); err != nil {
  		panic(err)
  	}
  }
  ```

  ```java Java
  void main() {
      // Open the stream first, then send the user message
      try (var deploys = Executors.newVirtualThreadPerTaskExecutor();
          var stream = client.beta().sessions().events().streamStreaming(sessionId)) {
          sendMessage("Deploy main to staging.");

          events:
          for (var event : stream) {
              switch (event.type().value()) {
                  case AGENT_CUSTOM_TOOL_USE -> {
                      var call = event.asAgentCustomToolUse();
                      if (call.name().equals("deploy")) {
                          // Run the tool in the background
                          deploys.execute(() -> deploy(call.id(), call.input()));
                          sendMessage("While that runs, draft the release note.");
                      }
                  }
                  case AGENT_MESSAGE -> event.asAgentMessage().content().forEach(block ->
                      block.text().ifPresent(textBlock -> IO.println(textBlock.text())));
                  case SESSION_STATUS_IDLE -> {
                      // At requires_action, a call waits on you, so keep reading
                      var stopReason = event.asSessionStatusIdle().stopReason();
                      if (!stopReason.isRequiresAction()) {
                          IO.println("Session idle: " + stopReason.type().asString());
                          break events;
                      }
                  }
                  case SESSION_STATUS_TERMINATED -> {
                      break events;
                  }
                  default -> {}
              }
          }
      }
  }
  ```

  ```php PHP
  $deploys = [];

  // Open the stream first, then send the user message
  $stream = $client->beta->sessions->events->streamStream($sessionId);
  $sendMessage('Deploy main to staging.');

  foreach ($stream as $event) {
      switch (true) {
          case $event instanceof \Anthropic\Beta\Sessions\Events\ManagedAgentsAgentCustomToolUseEvent:
              if ($event->name === 'deploy') {
                  // Run the tool in the background
                  $input = json_encode($event->input, JSON_THROW_ON_ERROR);
                  $command = [PHP_BINARY, __FILE__, $sessionId, $event->id, $input];
                  $deploys[] = proc_open($command, [], $pipes)
                      ?: throw new \RuntimeException('Could not start the deploy process');
                  $sendMessage('While that runs, draft the release note.');
              }
              break;
          case $event instanceof \Anthropic\Beta\Sessions\Events\ManagedAgentsAgentMessageEvent:
              foreach ($event->content as $block) {
                  if ($block instanceof \Anthropic\Beta\Sessions\Events\ManagedAgentsTextBlock) {
                      echo $block->text, PHP_EOL;
                  }
              }
              break;
          case $event instanceof \Anthropic\Beta\Sessions\Events\ManagedAgentsSessionStatusIdleEvent:
              // At requires_action, a call waits on you, so keep reading
              if (!$event->stopReason instanceof \Anthropic\Beta\Sessions\Events\ManagedAgentsSessionRequiresAction) {
                  echo "Session idle: {$event->stopReason->type}", PHP_EOL;
                  break 2; // Break foreach loop
              }
              break;
          case $event instanceof \Anthropic\Beta\Sessions\Events\ManagedAgentsSessionStatusTerminatedEvent:
              break 2; // Break foreach loop
      }
  }
  $stream->close();
  array_map(proc_close(...), $deploys);
  ```

  ```ruby Ruby
  deploys = []

  # Open the stream first, then send the user message
  stream = client.beta.sessions.events.stream_events(session_id)
  send_message.call("Deploy main to staging.")

  stream.each do |event|
    case event
    when Anthropic::Beta::Sessions::BetaManagedAgentsAgentCustomToolUseEvent
      next unless event.name == "deploy"
      # Run the tool in the background
      deploys << Thread.new { deploy.call(event.id, event.input) }
      send_message.call("While that runs, draft the release note.")
    when Anthropic::Beta::Sessions::BetaManagedAgentsAgentMessageEvent
      event.content.each do |block|
        puts block.text if block.is_a?(Anthropic::Beta::Sessions::BetaManagedAgentsTextBlock)
      end
    when Anthropic::Beta::Sessions::BetaManagedAgentsSessionStatusIdleEvent
      # At requires_action, a call waits on you, so keep reading
      stop_reason = event.stop_reason
      next if stop_reason.is_a?(Anthropic::Beta::Sessions::BetaManagedAgentsSessionRequiresAction)
      puts "Session idle: #{stop_reason.type}"
      break
    when Anthropic::Beta::Sessions::BetaManagedAgentsSessionStatusTerminatedEvent
      break
    end
  end
  deploys.each(&:join)
  ```

  ```rust Rust
  async fn serve(client: &Client) -> anyhow::Result<()> {
      // Open the stream first, then send the user message
      let events = client.beta().sessions().events();
      let mut stream = events.stream(SESSION_ID).await?;
      send_message(client, "Deploy main to staging.").await?;

      let mut deploys = tokio::task::JoinSet::new();
      while let Some(event) = stream.try_next().await? {
          match event {
              Event::AgentCustomToolUse(call) if call.name == "deploy" => {
                  // Run the tool in the background
                  let deploy = deploy(client.clone(), call);
                  deploys.spawn(async move {
                      if let Err(error) = deploy.await {
                          eprintln!("{error}");
                      }
                  });
                  send_message(client, "While that runs, draft the release note.").await?;
              }
              Event::AgentMessage(message) => {
                  for block in message.content {
                      if let Block::Text(block) = block {
                          println!("{}", block.text);
                      }
                  }
              }
              // At requires_action, a call waits on you, so keep reading
              Event::SessionStatusIdle(idle) => match idle.stop_reason {
                  StopReason::RequiresAction(_) => {}
                  reason => {
                      println!("Session idle: {}", reason.kind());
                      break;
                  }
              },
              Event::SessionStatusTerminated(_) => break,
              _ => {}
          }
      }
      deploys.join_all().await;
      Ok(())
  }
  ```
</CodeGroup>

## Run the program

Run the program. It prints the agent’s messages, which usually hold the draft and the outcome of the deploy. Their wording and order differ from run to run. The last line shows that the turn is over:

```text Output wrap
Session idle: end_turn
```

The stand-in can finish before the agent writes the draft. To give the draft time to arrive first, make the stand-in sleep for 60 seconds, and run the program again with a new session.

If the last line names another stop reason, see [how a thread goes idle after a stop](https://platform.claude.com/docs/en/managed-agents/async-tools-rules#how-a-thread-goes-idle-after-a-stop).

## What you built

You built a client that starts a tool when its call’s event arrives, messages the agent in the meantime, and sends the result when it’s ready.

The program assumes one `deploy` call, no budget, and no other call that waits on you. To use it in your own application, replace the stand-in with your own code and [handle failures](https://platform.claude.com/docs/en/managed-agents/async-tools-run#handle-failures), such as a stream that ends early.

## Next steps

<CardGroup cols={2}>
  <Card title="Use async tools safely" icon="lock" href="https://platform.claude.com/docs/en/managed-agents/async-tools-safety">
    Keep a risky step from running before its approval.
  </Card>

  <Card title="Manage a session with async tools" icon="settings" href="https://platform.claude.com/docs/en/managed-agents/async-tools-manage">
    Send a message, end work early, or reconnect.
  </Card>
</CardGroup>