---
title: Errors in sessions with async tools
url: https://platform.claude.com/docs/en/managed-agents/async-tools-errors
description: Find the fix and the cause of errors that you can get in a session with async tools.
featureMetadata:
  topic:
    title: Managed Agents
    url: https://platform.claude.com/docs/en/managed-agents/overview
  status: beta
  betaHeader: managed-agents-2026-04-01
---

This page lists the errors that the API returns or reports for a session with [async tools](https://platform.claude.com/docs/en/managed-agents/async-tools). For what “open,” “stop,” and “waits on you” mean, see the [async tools terms](https://platform.claude.com/docs/en/managed-agents/async-tools#terms).

## While you create a session

Each of these errors has the status 400. The first two have the error code `async_tools_unsupported`, and their headings quote part of the message.

### `does not support async tools`

Choose a model that [supports async tools](https://platform.claude.com/docs/en/managed-agents/async-tools#availability-feature-support), or omit `async_tools` (java, php: `asyncTools`; csharp, go: `AsyncTools`).

**Cause:** The model that the message names doesn’t support async tools. The API checks the agent’s model after any [configuration overrides](https://platform.claude.com/docs/en/managed-agents/sessions#override-agent-configuration-for-a-session). It also checks the model of each [predefined agent](https://platform.claude.com/docs/en/managed-agents/multiagent-orchestration#predefined-and-inline-agents) that the agent lists, even one that the session never starts. It doesn’t check the advisor’s model.

### `is not available for this session`

Omit `async_tools` (java, php: `asyncTools`; csharp, go: `AsyncTools`), or contact support.

**Cause:** Anthropic doesn’t offer async tools to the caller or for the session’s configuration, or it has stopped offering them. If Anthropic stops offering async tools for new sessions, existing sessions keep them.

### The request sets the field to `null`

To create the session without async tools, omit the field or set it to `{"type": "disabled"}`. The response then has `{"type": "disabled"}`.

**Cause:** The API doesn’t accept `"async_tools": null`.

## While you send a message

The API can reject a `user.message` event in cases such as these:

| Cause | Status | Fix |
| ----- | ----- | ----- |
| The request also has a `user.interrupt` or `user.define_outcome` event while the session is at `requires_action`. | 400 | Send the interrupt in its own request. Answer the calls before you define an outcome. |
| The session reached its budget. | 400 | [Raise or remove the budget](https://platform.claude.com/docs/en/managed-agents/budgets#resume-a-session-at-its-budget). |
| The request uses a credential that Anthropic issued to the agent’s environment or limited to one session. | 403 or 400 | Send the message from your application instead. |
| The workspace doesn’t allow the session’s [inference geography](https://platform.claude.com/docs/en/manage-claude/data-residency). An answer to a call might get this error too. | 400 | Allow the geography again. You can still interrupt the agent. |

## While the session runs

These errors appear as events on the session’s stream.

### The session stays `running` after a `session.error` event

This is expected while scripts are open. To end them, [interrupt the agent](https://platform.claude.com/docs/en/managed-agents/async-tools-manage#interrupt-the-agent).

**Cause:** Many errors [stop the agent but leave its scripts open](https://platform.claude.com/docs/en/managed-agents/async-tools-rules#if-a-turn-stops-while-scripts-are-open).

### `model_request_failed_error`

Other failed model requests have this type too. With async tools, also check these causes:

* **The Messages API refuses async tools for the thread’s model or for your organization:** Interrupt the agent to end its open scripts. Then, create a new session without async tools or, if the model is the cause, with a supported model.
* **The workspace doesn’t allow the session’s inference geography:** Allow the geography again, and then send a message. The error’s message doesn’t name the geography.

For what these errors do to open scripts, see [If an error ends the scripts](https://platform.claude.com/docs/en/managed-agents/async-tools-rules#if-an-error-ends-the-scripts).

### A call has an error result that you didn’t send

Stop the call’s work in your own code if it must not continue.

**Cause:** The server [closed the call](https://platform.claude.com/docs/en/managed-agents/async-tools-rules#if-the-server-closes-a-call), such as at an interrupt. A denied call also gets an error result, and so does a built-in or MCP call that fails.

## Next steps

<CardGroup cols={2}>
  <Card title="Claude API errors" icon="info" href="https://platform.claude.com/docs/en/api/errors">
    Look up errors that aren’t specific to async tools.
  </Card>
</CardGroup>