---
title: Manage a session with async tools
url: https://platform.claude.com/docs/en/managed-agents/async-tools-manage
description: Send a message, get a report, end work early, or reconnect while a session's tool calls run.
featureMetadata:
  topic:
    title: Managed Agents
    url: https://platform.claude.com/docs/en/managed-agents/overview
  status: beta
  betaHeader: managed-agents-2026-04-01
---

Suppose a deploy has been running for 10 minutes, and your user asks how far it got and then cancels it.

This page covers the tasks that come up in a session with [async tools](https://platform.claude.com/docs/en/managed-agents/async-tools) while the agent’s [scripts and tool calls are open](https://platform.claude.com/docs/en/managed-agents/async-tools#terms).

## Before you begin

You need a session and a client that answers its tool calls, as [Run a session with async tools](https://platform.claude.com/docs/en/managed-agents/async-tools-run) describes.

## Send a message while calls are open

Send a `user.message` event without waiting for the session to go idle. The agent can read it and respond before its scripts end, or it can read the message later. Its reply might not come until a script gives output. If the agent starts a script or a wait in the same response, the reply might never reach you as an `agent.message` event. See [Get a report from the agent](https://platform.claude.com/docs/en/managed-agents/async-tools-manage#get-a-report-from-the-agent).

A message doesn’t allow or deny a call. It doesn’t close a call or end a script, except after some stops. See [what each stop does to scripts](https://platform.claude.com/docs/en/managed-agents/async-tools-rules#if-a-turn-stops-while-scripts-are-open).

The API accepts a `user.message` at `requires_action`. It still [rejects a message in a few cases](https://platform.claude.com/docs/en/managed-agents/async-tools-errors#while-you-send-a-message).

A [`system.message`](https://platform.claude.com/docs/en/managed-agents/events-and-streaming#send-system-messages) that you send with a call’s result can take effect before the agent reads the script’s output.

## Get a report from the agent

Text that the agent writes in the same response as a script or a wait might have no `agent.message` event. To make a report more likely while scripts are open, send a message that asks for one.

A custom tool can’t send progress while it runs because a call has only one result. To give the agent an update, send a message. The primary thread reads it, even if a subagent made the call.

## End a custom tool call early

Set your own [time limit for each call](https://platform.claude.com/docs/en/managed-agents/async-tools-rules#how-scripts-run) that your code answers. The agent might call the tool again after you end a call, so make a repeated call safe. To end a call at that limit or at a user’s request, follow these steps:

1. Stop the work in your own code.
2. Send a [`user.custom_tool_result` event](https://platform.claude.com/docs/en/managed-agents/events-and-streaming#return-a-custom-tool-result) with `is_error` (java, php: `isError`; csharp, go: `IsError`) set to `true`. In its text, say that you stopped the call and whether you know the outcome.

The script that made the call gets the error, and the agent’s other scripts continue. If the call still waits for your confirmation, deny it instead of sending a result.

## Interrupt the agent

A [`user.interrupt` event](https://platform.claude.com/docs/en/managed-agents/events-and-streaming#interrupt-the-agent) ends every open script of the threads that it reaches and closes their open calls. To find which threads an interrupt reaches, see [Interrupt a session thread](https://platform.claude.com/docs/en/managed-agents/session-threads#interrupt-a-session-thread).

## Ask the agent to end one script

To end only part of the primary thread’s work, send a `user.message` that asks the agent to end it. The agent can list the thread’s open scripts and end one of them. The server then [closes that script’s open calls](https://platform.claude.com/docs/en/managed-agents/async-tools-rules#if-the-server-closes-a-call). The agent might not do this, so if a script must end, [interrupt the agent](https://platform.claude.com/docs/en/managed-agents/async-tools-manage#interrupt-the-agent).

## Reconnect to a session

Follow [Reconnect without missing events](https://platform.claude.com/docs/en/managed-agents/events-and-streaming#reconnect-without-missing-events), but don’t skip the calls in the history. A call can wait on you while the thread is `running`, so the latest idle event might not list it.

To find and answer the calls that still wait on you, follow these steps:

1. [List the threads](https://platform.claude.com/docs/en/managed-agents/session-threads#list-threads), and then [list the events of each thread](https://platform.claude.com/docs/en/managed-agents/session-threads#session-thread-events) from the start. An event can become readable later than an event that follows it, so don’t resume from the last event that you read.
2. Collect the custom tool calls and the calls whose `evaluated_permission` (java, php: `evaluatedPermission`; csharp, go: `EvaluatedPermission`) is `ask`. Keep one entry for each call because the primary thread also lists its subagents’ calls.
3. Drop each call that has a result on the thread that made it. Also, drop each built-in or MCP call that has a confirmation there.
4. Drop each call that a `terminated` thread made, because that thread accepts no further input.
5. Drop each call that an idle thread made if that thread’s latest `session.thread_status_idle` event has `retries_exhausted`. Match the event to the thread by `session_thread_id` (java: `sessionThreadId`; php: `sessionThreadID`; csharp, go: `SessionThreadID`). The server [closes those calls when the thread next runs](https://platform.claude.com/docs/en/managed-agents/async-tools-rules#if-an-error-comes-as-a-thread-starts-to-run-again).
6. Check the rest against your own [record of the calls that you started](https://platform.claude.com/docs/en/managed-agents/async-tools-run#handle-failures), and don’t start a recorded call again. Send its result when you have it. If the work was lost, send an error result that says the outcome is unknown.
7. Answer the calls that are left. A custom tool call that you already allowed still shows `ask`, so run it and [return a custom tool result](https://platform.claude.com/docs/en/managed-agents/events-and-streaming#return-a-custom-tool-result) without another confirmation.