---
title: Run a session with async tools
url: https://platform.claude.com/docs/en/managed-agents/async-tools-run
description: Turn on async tools when you create a session, and answer each tool call when its event arrives.
featureMetadata:
  topic:
    title: Managed Agents
    url: https://platform.claude.com/docs/en/managed-agents/overview
  status: beta
  betaHeader: managed-agents-2026-04-01
---

Suppose your agent goes quiet for minutes each time it calls a slow tool. Your users can’t ask it anything until the tool returns.

With [async tools](https://platform.claude.com/docs/en/managed-agents/async-tools), the agent can keep working and respond to your messages while its tool calls run. It makes those calls from short scripts that it writes. Turn async tools on when you create a session, and then answer each tool call when its event arrives.

## Before you begin

To use async tools, you need the following:

* A [configured agent](https://platform.claude.com/docs/en/managed-agents/agent-setup) whose model [supports async tools](https://platform.claude.com/docs/en/managed-agents/async-tools#availability-feature-support)
* A supported model on each [predefined agent](https://platform.claude.com/docs/en/managed-agents/multiagent-orchestration#predefined-and-inline-agents) that the agent lists for subagents or workflows
* An [agent environment](https://platform.claude.com/docs/en/managed-agents/environments)
* The [latest version](https://platform.claude.com/docs/en/cli-sdks-libraries/overview#latest-versions) of the SDK or the CLI

## Turn on async tools

Set `async_tools` (java, php: `asyncTools`; csharp, go: `AsyncTools`) to `{"type": "enabled"}` when you create the session. You can’t change this setting afterward, and it can add [runtime and token costs](https://platform.claude.com/docs/en/managed-agents/async-tools-run#cost-and-budgets). To limit the cost, set a [session budget](https://platform.claude.com/docs/en/managed-agents/budgets) in the same request because you can’t add one later. The following example sets no budget:

<CodeGroup>
  <CodeGroupItem>
    This request sends the access token from your [CLI sign-in](https://platform.claude.com/docs/en/manage-claude/authentication#sign-in-with-the-cli). A workload, such as a CI job, uses a token from [Workload Identity Federation](https://platform.claude.com/docs/en/manage-claude/workload-identity-federation#authenticate-from-your-workload) instead. If you have a Developer API key, [send the key in place of the token](https://platform.claude.com/docs/en/manage-claude/api-keys#run-the-docs-samples-with-a-key).

    ```bash cURL
    curl -sS --fail-with-body https://api.anthropic.com/v1/sessions \
      -H "Authorization: Bearer $(ant auth print-credentials --access-token)" \
      -H "anthropic-version: 2026-10-21" \
      -H "anthropic-beta: managed-agents-2026-04-01" \
      -H "content-type: application/json" \
      -d '{
        "agent": "'"$AGENT_ID"'",
        "environment_id": "'"$ENVIRONMENT_ID"'",
        "async_tools": {"type": "enabled"}
      }'
    ```
  </CodeGroupItem>

  ```bash CLI
  ant beta:sessions create \
    --agent "$AGENT_ID" \
    --environment-id "$ENVIRONMENT_ID" \
    --async-tools '{type: enabled}'
  ```

  ```python Python
  session = client.beta.sessions.create(
      agent=agent.id,
      environment_id=environment.id,
      async_tools={"type": "enabled"},
  )
  print(session.id, session.async_tools.type)  # sesn_01... enabled
  ```

  ```typescript TypeScript
  const session = await client.beta.sessions.create({
    agent: agent.id,
    environment_id: environment.id,
    async_tools: { type: "enabled" }
  });
  console.log(session.id, session.async_tools.type); // sesn_01... enabled
  ```

  ```csharp C#
  var session = await client.Beta.Sessions.Create(new()
  {
      Agent = agent.ID,
      EnvironmentID = environment.ID,
      AsyncTools = new BetaManagedAgentsSessionAsyncToolsEnabledParams(),
  });
  Console.WriteLine($"{session.ID} {session.AsyncTools.Type.Raw()}");  // sesn_01... enabled
  ```

  ```go Go
  session, err := client.Beta.Sessions.New(ctx, anthropic.BetaSessionNewParams{
  	Agent: anthropic.BetaSessionNewParamsAgentUnion{
  		OfString: anthropic.String(agent.ID),
  	},
  	EnvironmentID: environment.ID,
  	AsyncTools: anthropic.BetaManagedAgentsSessionAsyncToolsParamsUnion{
  		OfEnabled: &anthropic.BetaManagedAgentsSessionAsyncToolsEnabledParams{},
  	},
  })
  if err != nil {
  	panic(err)
  }
  fmt.Println(session.ID, session.AsyncTools.Type) // sesn_01... enabled
  ```

  ```java Java
  var session = client.beta().sessions().create(SessionCreateParams.builder()
      .agent(agent.id())
      .environmentId(environment.id())
      .asyncTools(BetaManagedAgentsSessionAsyncToolsEnabledParams.builder().build())
      .build());
  IO.println(session.id() + " " + session.asyncTools().type().asString());  // sesn_01... enabled
  ```

  ```php PHP
  $session = $client->beta->sessions->create(
      agent: $agent->id,
      environmentID: $environment->id,
      asyncTools: ['type' => 'enabled'],
  );
  echo "{$session->id} {$session->asyncTools->type}\n"; // sesn_01... enabled
  ```

  ```ruby Ruby
  session = client.beta.sessions.create(
    agent: agent.id,
    environment_id: environment.id,
    async_tools: { type: :enabled }
  )
  puts "#{session.id} #{session.async_tools.type}" # sesn_01... enabled
  ```

  ```rust Rust
  let params = SessionCreateParams::builder()
      .agent(&agent.id)
      .environment_id(&environment.id)
      .async_tools(BetaManagedAgentsSessionAsyncToolsParams::enabled())
      .build();
  let session = client.beta().sessions().create(params).await?;
  let kind = session.async_tools.as_ref().map(|tools| tools.kind());
  println!("{} {}", session.id, kind.unwrap_or_default()); // sesn_01... enabled
  ```
</CodeGroup>

The setting covers the [primary thread and subagents](https://platform.claude.com/docs/en/managed-agents/session-threads#primary-thread-and-session-threads) and the threads of [workflow runs](https://platform.claude.com/docs/en/managed-agents/workflow-runs).

If the request returns a 400 error, see the [errors for creating a session](https://platform.claude.com/docs/en/managed-agents/async-tools-errors#while-you-create-a-session).

## Answer tool calls as they arrive

Keep an [event stream](https://platform.claude.com/docs/en/managed-agents/events-and-streaming#stream-events) open, and act on each tool call’s own event. Don’t wait for `session.status_idle`. The session stays `running` while other work continues, so an idle event or a webhook for the call might never come. When an idle event does come, it can list a call that you already started, so run each call only once.

| Event | What to do |
| ----- | ----- |
| `agent.custom_tool_use` | If the [call is allowed](https://platform.claude.com/docs/en/managed-agents/permission-policies#act-on-the-outcome-of-each-call), start the tool and keep reading the stream. Send a [`user.custom_tool_result` event](https://platform.claude.com/docs/en/managed-agents/events-and-streaming#return-a-custom-tool-result) when the tool completes. |
| `agent.tool_use`, `agent.mcp_tool_use`, or `agent.custom_tool_use` whose `evaluated_permission` (java, php: `evaluatedPermission`; csharp, go: `EvaluatedPermission`) is `ask` | Review the call and keep reading the stream. Send a [`user.tool_confirmation` event](https://platform.claude.com/docs/en/managed-agents/events-and-streaming#confirm-a-tool-call) with your decision. |

You can send these answers while the session is `running` and in any order. The exception is a custom tool call that needs confirmation: send the confirmation before the result. Otherwise, the request gets a 400 error. The server can hold back a call until you answer others, so answer each call without waiting for more calls.

<Warning>
  A call that [waits on you](https://platform.claude.com/docs/en/managed-agents/async-tools#terms) doesn’t stop the agent’s other work. If you rely on an approval to hold back an action, read [Approvals hold one call](https://platform.claude.com/docs/en/managed-agents/async-tools-safety#approvals-hold-one-call) first.
</Warning>

Handle every custom tool that the agent has, and every call that can need confirmation. For a complete program that answers a custom tool call this way, see [Build a client for async tools](https://platform.claude.com/docs/en/managed-agents/async-tools-tutorial).

## Check the result

Send a message while a call is open. The agent can respond to it before the call’s result arrives. This is one possible order of the main events on the stream after you ask for a deploy. You send the two `user` events, and `E1` is the ID of the call’s event:

```text wrap
agent.custom_tool_use      E1, deploy
session.status_idle        requires_action, event_ids: [E1]
session.status_running
user.message               "While that runs, draft the release note."
agent.message              the draft
session.status_idle        requires_action, event_ids: [E1]
session.status_running
user.custom_tool_result    E1
agent.message              the outcome of the deploy
session.status_idle        end_turn
```

The session goes idle with `requires_action` here because nothing else runs while your tool works. Your client can ignore both of those idle events because it already started `E1`.

Other orders are also correct, so don’t rely on a response coming before a call’s result.

## Handle failures

Your client also has to handle these cases:

* **A result that fails to send:** If the request fails with a network error, a 429, or a 5xx status, send the result again. The call keeps waiting until it has a result, and a second result has no effect on the call.
* **A stream that ends early:** A stream can drop, and the server can end it with no error after several minutes with no event. In storage that outlives your client, record each call’s ID before you start it and its result before you send it. Then, follow [Reconnect to a session](https://platform.claude.com/docs/en/managed-agents/async-tools-manage#reconnect-to-a-session).
* **A model refusal or an error:** The agent can stop while its [scripts stay open](https://platform.claude.com/docs/en/managed-agents/async-tools#terms), and those scripts can keep the session `running`. See [If a turn stops while scripts are open](https://platform.claude.com/docs/en/managed-agents/async-tools-rules#if-a-turn-stops-while-scripts-are-open).
* **A call that the server closes:** The server can [close a call](https://platform.claude.com/docs/en/managed-agents/async-tools-rules#if-the-server-closes-a-call) while your code runs it, such as at an interrupt. It ignores your result, but your code keeps running, so [watch for the server’s error result](https://platform.claude.com/docs/en/managed-agents/async-tools-errors#a-call-has-an-error-result-that-you-didnt-send). A self-hosted worker can also still run the call. For a subagent’s call, see [where its result appears](https://platform.claude.com/docs/en/managed-agents/async-tools-features#subagents-workflow-runs-and-advisors).

## Update an existing client

Check a client that you wrote for sessions without async tools against each row:

| If your client | In a session with async tools |
| ----- | ----- |
| Runs the calls that an idle event lists | Act on each call’s event. Several idle events can list the same call, so run each call only once. |
| Waits for a webhook to find calls | Keep a stream open, or list the events of `running` sessions too. |
| Expects a call’s result event right after the call’s event | Match each result to its call by ID because other events can come between them. |
| Treats each `user.custom_tool_result` on the stream as its own | Don’t assume that you sent it. The server also writes this event when it [closes a call](https://platform.claude.com/docs/en/managed-agents/async-tools-rules#if-the-server-closes-a-call), and a [script can send it](https://platform.claude.com/docs/en/managed-agents/async-tools-safety#put-an-approval-on-the-action-itself). |
| Assumes that nothing runs at `requires_action` until every call has an answer | Expect the thread to go `running` after only some of your answers or with no input from you. See [When the session goes idle](https://platform.claude.com/docs/en/managed-agents/async-tools-rules#when-the-session-goes-idle). |
| Serves calls with `EnvironmentWorker` or the session tool runner | Update to the latest version before you use async tools. For how many calls run at the same time, see their [`max_concurrent_calls` (typescript: `maxConcurrentCalls`; go: `MaxConcurrentCalls`) option](https://platform.claude.com/docs/en/managed-agents/self-hosted-sandboxes-reference#environment-worker). |
| Delays messages at `requires_action` | Send the message. See [Send a message while calls are open](https://platform.claude.com/docs/en/managed-agents/async-tools-manage#send-a-message-while-calls-are-open). |
| Confirms `bash` calls | Expect the shell’s state to change while the call waits. See [Approvals hold one call](https://platform.claude.com/docs/en/managed-agents/async-tools-safety#approvals-hold-one-call). |
| Reads a refusal or a failed turn from `stop_reason` (java, php: `stopReason`; csharp, go: `StopReason`) | Also, read `stop_details` (java, php: `stopDetails`; csharp, go: `StopDetails`) on idle events, and read `session.error` events. See [How a thread goes idle after a stop](https://platform.claude.com/docs/en/managed-agents/async-tools-rules#how-a-thread-goes-idle-after-a-stop). |
| Expects an `agent.message` for all of the agent’s text | Don’t depend on that event. See [Get a report from the agent](https://platform.claude.com/docs/en/managed-agents/async-tools-manage#get-a-report-from-the-agent). |
| Skips earlier events when it reconnects | Answer the calls that the agent made while your client was away. See [Reconnect to a session](https://platform.claude.com/docs/en/managed-agents/async-tools-manage#reconnect-to-a-session). |

A call has at most one result event on the stream of the thread that made the call. If a custom tool call’s result appears before you send yours, it isn’t yours. If it appears afterward, the call ID doesn’t show who wrote it.

## Cost and budgets

[Session runtime](https://platform.claude.com/docs/en/about-claude/pricing#session-runtime) accrues while the session is `running`. That includes time in which the agent only waits for a script or for a call that the server runs. A call that waits on you accrues no runtime once nothing else runs and the session is idle. After a refusal or an error [stops the agent](https://platform.claude.com/docs/en/managed-agents/async-tools-rules#if-a-turn-stops-while-scripts-are-open), runtime accrues for as long as open scripts work. It can also accrue while the [server has paused the scripts](https://platform.claude.com/docs/en/managed-agents/async-tools-rules#how-a-thread-goes-idle-after-a-stop).

The agent uses two tools that the server provides, one to start scripts and one to wait. Their definitions count toward the input tokens of each model request. Each time a script gives output, the agent can read it in a new model request.

If a [session budget](https://platform.claude.com/docs/en/managed-agents/budgets) is set, the server checks it before each model request and when a script makes a call. Open work can continue at the cap, so the session’s [list cost](https://platform.claude.com/docs/en/managed-agents/budgets#how-list-cost-is-measured) can pass the budget. For the rules at the cap, see [Session budgets with async tools](https://platform.claude.com/docs/en/managed-agents/async-tools-features#session-budgets).

## Rules

For how scripts run and when a thread goes idle, see [Script and thread rules for async tools](https://platform.claude.com/docs/en/managed-agents/async-tools-rules).

### For agents

* When your code handles a session that it didn’t create, check `async_tools` (java, php: `asyncTools`; csharp, go: `AsyncTools`) on the session response to select how it answers calls.
* Tolerate a `type` (csharp, go: `Type`) or a field in `async_tools` (java, php: `asyncTools`; csharp, go: `AsyncTools`) that your code doesn’t recognize.

## Next steps

<CardGroup cols={2}>
  <Card title="Inspect sessions and track usage" icon="book" href="https://platform.claude.com/docs/en/managed-agents/session-observability">
    See what a session did and what it used.
  </Card>

  <Card title="Secure your Managed Agents deployment" icon="lock" href="https://platform.claude.com/docs/en/managed-agents/secure-deployment">
    Limit what your agent can reach and do.
  </Card>
</CardGroup>