---
title: Script and thread rules for async tools
url: https://platform.claude.com/docs/en/managed-agents/async-tools-rules
description: Look up how scripts, shell commands, thread status, closed calls, and stops work in a session with async tools.
featureMetadata:
  topic:
    title: Managed Agents
    url: https://platform.claude.com/docs/en/managed-agents/overview
  status: beta
  betaHeader: managed-agents-2026-04-01
---

This page lists the rules for scripts, their calls, and threads in a session with [async tools](https://platform.claude.com/docs/en/managed-agents/async-tools). For what “open,” “stop,” and “waits on you” mean, see the [async tools terms](https://platform.claude.com/docs/en/managed-agents/async-tools#terms).

## How scripts run

The following rules apply to scripts and their calls:

* A script reaches files, the network, and credentials only through calls.
* If the agent calls one of its tools outside a script, the call doesn’t run and has no event, and the agent gets an error. The same holds when the agent or a script calls a tool that the session doesn’t have, such as a tool that you removed. A call to a tool of an [MCP server that the API couldn’t use](https://platform.claude.com/docs/en/managed-agents/mcp-connector#handle-connection-and-authentication-failures) fails too, but it can have events.
* The agent waits after each response that only starts scripts or that uses no tool. The wait ends when a script gives output, a script ends, or a message arrives. It can also end when a call becomes an [MCP Task](https://platform.claude.com/docs/en/managed-agents/async-tools-features#mcp-tasks).
* A message can come from you or from inside the session. A message from inside is a subagent’s reply, a follow-up from the primary thread, or the notice that a workflow run ended.
* The agent continues immediately if a response that starts scripts is cut off or a script fails to start.
* Async tools don’t change the value of any limit, except the time limit for a call that becomes an [MCP Task](https://platform.claude.com/docs/en/managed-agents/async-tools-features#mcp-tasks). The limits on a script’s output and on its calls’ results count over the script’s whole life.
* Calls keep their time limits: about 5 minutes for `bash` and about 4 minutes for an MCP tool (about 5 if the MCP server keeps streaming its response). In the latest version of the SDK, the limit is 325 seconds for other tools that [`EnvironmentWorker`](https://platform.claude.com/docs/en/managed-agents/self-hosted-sandboxes-reference#environment-worker) or the session tool runner runs. A custom tool call that your code answers without either helper has no time limit of its own.
* The server can delay a call while other calls run or wait on you. It can also delay one while the agent responds, lists the thread’s scripts, or ends one of them.
* The server can pause scripts while the agent has a lot of unread output.
* The server limits the memory that a thread’s open scripts use together. Each script, its data, and its open calls count toward the limit. The limit can be lower while other threads or sessions use a lot of memory. Past the limit, the server ends one or more of the scripts and [closes their open calls](https://platform.claude.com/docs/en/managed-agents/async-tools-rules#if-the-server-closes-a-call), and the agent gets an error. A script that ends might not be the one that passed the limit.
* At a rate limit on your organization’s sessions, the server retries a script’s call later. The thread does nothing else until then.

## Shell commands

Calls can run at the same time, even when they change the same files. The API doesn’t guarantee that any two calls overlap.

In a [cloud environment](https://platform.claude.com/docs/en/managed-agents/cloud-sandboxes-reference), all the scripts of a thread share the thread’s shell:

* **Order:** The server can delay a `bash` call until the thread’s running `bash` call ends, even when a different script made that call. A call that waits for your confirmation doesn’t hold the shell, so later calls can run first.
* **Shared state:** The working directory and environment variables can carry over from one call to the next, even across scripts. The shell can restart at any time, so don’t rely on them.
* **Background processes:** A process that a call leaves in the background doesn’t keep the thread `running`, and it can outlive the call’s timeout or an interrupt. It can stop when the sandbox gets no calls for a few minutes, even while a script is open.
* **Scripts that the agent ends:** The server also ends the script’s running command and the background processes that the command started. The command can’t clean up, so it can leave locks or partly written files. The same occurs when the server ends a script at the [memory limit](https://platform.claude.com/docs/en/managed-agents/async-tools-rules#how-scripts-run).

In a [self-hosted sandbox](https://platform.claude.com/docs/en/managed-agents/self-hosted-sandboxes), several `bash` calls can be open at the same time, and the worker determines which shell runs each one.

## When the session goes idle

Async tools add no status, stop reason, or event type. They change the points at which a thread’s status changes. The session goes idle only when no thread is `running`.

| Thread status | When |
| ----- | ----- |
| Stays `running` | The agent responds, a script computes, or the server runs a call. This holds even when another call waits on you. |
| Goes idle with `requires_action` | A call waits on you, and nothing else can continue without an answer. The `stop_reason.event_ids` array names every call that waits on you at that moment. |
| Goes from `requires_action` to `running` | You answer the last call that waits on you. Other input can do this sooner. |
| Goes idle with `end_turn` | The agent waits with no script open and nothing left to read, or you interrupt it. |
| Goes idle after a stop, such as the budget | See [How a thread goes idle after a stop](https://platform.claude.com/docs/en/managed-agents/async-tools-rules#how-a-thread-goes-idle-after-a-stop). |

An answer can move a thread from `requires_action` to `running` even while other calls wait on you. So can an accepted message, a message from inside the session, or an update that [removes a waiting call’s tool](https://platform.claude.com/docs/en/managed-agents/async-tools-rules#if-the-server-closes-a-call). The thread can go idle again with no response from the agent.

A turn can span several messages. Unless a stop ends it, a turn lasts until no script is open. Until the turn ends, a message that the agent reads continues it, so the limits on a turn keep counting across messages.

## If the server closes a call

The server closes a call by writing a result with `is_error` (java, php: `isError`; csharp, go: `IsError`) set to `true`. The type of the result event depends on the call:

| Call | Result event |
| ----- | ----- |
| Call to one of the agent’s custom tools | `user.custom_tool_result` |
| MCP tool call | `agent.mcp_tool_result` |
| Built-in tool call | `agent.tool_result` |

The server closes a script’s open calls when it ends the script, even calls that wait on you. It ends a script in cases such as these:

* You interrupt the agent.
* The agent ends the script.
* The server can’t resume the script.
* The thread’s open scripts pass their [memory limit](https://platform.claude.com/docs/en/managed-agents/async-tools-rules#how-scripts-run).
* The session is at its budget, and one of the [rules at the cap](https://platform.claude.com/docs/en/managed-agents/async-tools-features#session-budgets) ends the script.
* An [error ends the scripts](https://platform.claude.com/docs/en/managed-agents/async-tools-rules#if-an-error-ends-the-scripts), or a stop other than the budget [fails the thread of a workflow run](https://platform.claude.com/docs/en/managed-agents/async-tools-features#subagents-workflow-runs-and-advisors).

On the primary thread, you can [update the agent’s tools](https://platform.claude.com/docs/en/managed-agents/session-operations#updating-the-agent-configuration) and remove the tool of a call that waits on you. The server then closes the call, and its script gets the error and continues, so the session can go `running` with no event from you. The close can wait until the thread next runs, such as after your next `user.message`. A confirmation doesn’t allow the call in the meantime.

An answer for a closed call has no effect on the call. The thread can still go `running` and then idle again.

In a self-hosted sandbox, a worker can still run a call that the server closed, such as when it next claims the session. Don’t rely on a closed call to prevent an action there.

## If a turn stops while scripts are open

After most stops, the agent’s scripts stay open. They continue with no time limit, and the thread stays `running` while they work, so runtime accrues. To end them, [interrupt the agent](https://platform.claude.com/docs/en/managed-agents/async-tools-manage#interrupt-the-agent). At the budget, the server [ends some scripts itself](https://platform.claude.com/docs/en/managed-agents/async-tools-features#session-budgets).

The following table shows what each stop does on the primary thread. An `exhausted` error is a `session.error` event whose `retry_status` (java, php: `retryStatus`; csharp, go: `RetryStatus`) has the type `exhausted`. [Some of these errors end the scripts](https://platform.claude.com/docs/en/managed-agents/async-tools-rules#if-an-error-ends-the-scripts) and aren’t stops.

| Stop | New calls | Your next message |
| ----- | ----- | ----- |
| The budget | Fail | Gets a 400 error |
| A refusal | Fail | Leaves scripts open |
| `billing_error` | Can run | Leaves scripts open |
| The tool use limit or the compaction limit | Can run | Leaves scripts open |
| Another `exhausted` error from a model request | Can run | Leaves scripts open |
| Another `exhausted` error from outside a model request | Can run | Ends scripts |

The following rules also apply after a stop:

* **The tool use limit and the compaction limit:** Their errors are `tool_use_limit_reached_error` and `compaction_limit_reached_error`.
* **New calls that fail:** They have no event. After a refusal, they fail until the agent gives a response that isn’t a refusal.
* **New calls after a `billing_error`:** The `auto` [permission policy](https://platform.claude.com/docs/en/managed-agents/permission-policies) can deny a call because of the error.
* **A message that leaves scripts open:** The agent can read it before the scripts end.
* **A message at the budget:** One that the API accepted just before the cap waits at least until you raise or remove the budget.
* **A message while the workspace doesn’t allow the session’s inference geography:** The API [rejects the message](https://platform.claude.com/docs/en/managed-agents/async-tools-errors#while-you-send-a-message).
* **A message that ends scripts:** It does so only if it comes before the thread goes idle. A script that waits only on you stays open. This rule doesn’t apply to an error that comes [as a thread starts to run again](https://platform.claude.com/docs/en/managed-agents/async-tools-rules#if-an-error-comes-as-a-thread-starts-to-run-again).
* **A subagent’s thread:** After any stop but the budget, the next message to that thread ends scripts. The conditions for a message that ends scripts apply here too.
* **A workflow run’s thread:** See the [rules for a run’s thread](https://platform.claude.com/docs/en/managed-agents/async-tools-features#subagents-workflow-runs-and-advisors).

### How a thread goes idle after a stop

If no message comes, the thread goes idle once each script has ended or needs an answer. An exception is an error that comes [as a thread starts to run again](https://platform.claude.com/docs/en/managed-agents/async-tools-rules#if-an-error-comes-as-a-thread-starts-to-run-again).

If no script is open, the idle event has the stop’s own reason, such as `budget_reached` or `retries_exhausted`. After a refusal, it can have `end_turn`, and `stop_details` (java, php: `stopDetails`; csharp, go: `StopDetails`) then reports the refusal only if the refusal gave a category or an explanation. If a call waits on you, the event has `requires_action` instead:

* **At the budget:** After your answer, the script continues or the [server ends it](https://platform.claude.com/docs/en/managed-agents/async-tools-features#session-budgets). `budget_reached` follows once no script is open.
* **At any other stop:** No later idle event has the stop’s own reason, and a subagent’s thread doesn’t terminate. The agent can continue after your answer or message.

After a stop other than the budget, the server can still pause scripts because the agent has a lot of unread output. Unless a call waits on you, the primary thread then stays `running` until you send a message or an interrupt. If you send neither for a few hours, the server sends a `session.error` event and the thread goes idle with `retries_exhausted`. On a subagent’s thread, the server ends the paused scripts instead. It does the same on the primary thread after the stop at which a [message ends scripts](https://platform.claude.com/docs/en/managed-agents/async-tools-rules#if-a-turn-stops-while-scripts-are-open). For paused scripts at the budget, see [Session budgets with async tools](https://platform.claude.com/docs/en/managed-agents/async-tools-features#session-budgets).

Only an idle event reports a refusal, so nothing reports it while a script works. If the agent reads a message first, no event reports the refusal.

After a refusal, the `requires_action` idle event reports the refusal in `stop_details` (java, php: `stopDetails`; csharp, go: `StopDetails`), even when the refusal gave no category or explanation. Later idle events can repeat it until the next model request, so don’t count each one as a new refusal.

### If an error comes as a thread starts to run again

On the primary thread, a [message ends scripts](https://platform.claude.com/docs/en/managed-agents/async-tools-rules#if-a-turn-stops-while-scripts-are-open) at one kind of stop, the last in the table of stops. That kind of stop can also come while the server starts to run any thread again. That can be right after your answer or message. The thread then goes idle in one of these ways:

* **At `requires_action` with a call that still waits on you:** The idle event has `requires_action` again, and the scripts stay open. The message or answer that you sent stays unread until the thread gets its next input.
* **After you answer the last call that waits on you or after the server resumes its work on a `running` thread:** The idle event has `retries_exhausted`, even though scripts are open. The server ends all of them when the thread next runs, even those that wait on you.

## If an error ends the scripts

Some errors aren’t stops. At errors such as these, the server ends the thread’s scripts and closes their calls:

* A `session.error` event that ends the turn because of a safety check by Anthropic
* An `exhausted` error that occurs because the thread isn’t allowed to run or to use its model
* On a subagent’s thread, an `exhausted` error that occurs because the Messages API can’t accept an image, a document, a URL, or a file

On the primary thread, an error about an image, a document, a URL, or a file is a stop. So are the [two causes of `model_request_failed_error`](https://platform.claude.com/docs/en/managed-agents/async-tools-errors#while-the-session-runs) that the errors page lists, because each is an `exhausted` error from a model request.