---
title: Accept workload authorization grants
url: https://platform.claude.com/docs/en/managed-agents/accept-workload-authorization-grants
description: Set up an OAuth authorization server and an MCP server to give Claude Managed Agents access through workload authorization grants.
featureMetadata:
  status: beta
  betaHeader: managed-agents-2026-04-01
  zdr:
    eligibility: not-eligible
    note: Not eligible for ZDR, except for self-hosted Managed Agents under Legacy ZDR. Sessions are stateful resources; transcripts persist until you delete them.
  supportedModels:
    - claude-fable-5-2
    - claude-mythos-5-2
    - claude-fable-5-1
    - claude-mythos-5-1
    - claude-fable-5
    - claude-mythos-5
    - claude-mythos-preview
    - claude-opus-5-6
    - claude-opus-5-5
    - claude-opus-5
    - claude-sonnet-5-6
    - claude-sonnet-5-5
    - claude-sonnet-5
    - claude-haiku-5-5
    - claude-haiku-4-5-20251001
    - claude-opus-4-8
    - claude-opus-4-7
    - claude-opus-4-6
    - claude-sonnet-4-6
    - claude-opus-4-5-20251101
  supportedPlatforms:
    Claude API: beta
---

<Note>
  Workload authorization grants are in beta and available by request. [Request access](https://claude.com/form/workload-authorization-grants) to test your server.
</Note>

Configure your OAuth authorization server so that agents in [Claude Managed Agents](https://platform.claude.com/docs/en/managed-agents/overview) can obtain an access token for your MCP server with their own identity. Anthropic sends your token endpoint a [workload authorization grant](https://platform.claude.com/docs/en/managed-agents/workload-authorization-grants), a short-lived JSON Web Token (JWT) that identifies an agent and its organization. You verify the grant and return an access token.

This page is for teams that run an MCP server and its authorization server. The grant format is based on the [Workload Authorization Grant draft specification](https://datatracker.ietf.org/doc/draft-carleton-workload-authz-grant/).

This page covers Claude Managed Agents only. Claude Tag’s tokens have a different format and don’t pass the checks on this page. To accept those, see [Connect an authorization server](https://claude.com/docs/claude-tag/admins/federated-access/authorization-server).

This page refers to two issuer URLs. The **customer issuer** is an Anthropic URL that identifies a customer, the organization that runs the agents. **Your server’s issuer** is the URL that identifies your authorization server.

## Before you begin

You need the following:

* **An MCP server:** The server must implement [MCP authorization](https://modelcontextprotocol.io/specification/2025-11-25/basic/authorization), use the streamable HTTP transport, and have a public `https` URL on the default port.
* **An OAuth authorization server:** The server must accept JWT bearer token requests ([RFC 7523](https://www.rfc-editor.org/rfc/rfc7523)) without client authentication and let you inspect the JWT’s header and claims.

## Update your metadata

Anthropic discovers your token endpoint through the metadata that [MCP authorization](https://modelcontextprotocol.io/specification/2025-11-25/basic/authorization) defines. Add the following values to your authorization server metadata:

* **`grant_types_supported`:** Add `urn:ietf:params:oauth:grant-type:jwt-bearer`.
* **`authorization_grant_profiles_supported` (optional):** Add `urn:ietf:params:oauth:grant-profile:wag` to advertise support for workload authorization grants.

If your protected resource metadata lists several authorization servers, Anthropic uses the first one.

## Trust a customer issuer

Complete the following steps once for each customer:

1. Tell the customer which scopes to request. If customers can have several accounts, also give each account an identifier, such as `acme-prod`, to set as `aud_tenant`.
2. Get the issuer URL from the customer through a channel where you can confirm their identity. Check that it starts with `https://identity.anthropic.com/issuers/`.
3. Store the full URL with that customer’s account or accounts.
4. Give the customer a way to decide what their agents are allowed to do. Let them apply one policy to all of their agents or narrow access by workspace or agent ID.

## Verify each grant

Anthropic sends the grant in the `assertion` parameter, without a client ID or secret. The `resource` parameter contains the value from your protected resource metadata, and the `scope` parameter might be absent. The following example includes line breaks for readability:

```http
POST /token HTTP/1.1
Host: auth.example.com
Content-Type: application/x-www-form-urlencoded

grant_type=urn%3Aietf%3Aparams%3Aoauth%3Agrant-type%3Ajwt-bearer
&assertion=eyJhbGciOiJFUzI1NiIs...
&resource=https%3A%2F%2Fmcp.example.com%2Fmcp
&scope=tickets%3Aread
```

Before you issue a token, run all of the following checks on the [grant’s header and claims](https://platform.claude.com/docs/en/managed-agents/accept-workload-authorization-grants#grant-claims):

1. **Issuer:** Check that `iss` exactly matches a customer issuer that you stored. Consider also requiring the `tenant` claim to match that customer. Claude Managed Agents uses a unique issuer URL for each customer, but some other issuers serve many customers and distinguish them by `tenant`.
2. **Signature:** Verify the signature with the [issuer’s key identified by `kid`](https://platform.claude.com/docs/en/managed-agents/accept-workload-authorization-grants#how-to-get-the-signing-keys). The grant’s `alg` must equal that key’s `alg` (currently `ES256`). Never accept `none` or an HMAC algorithm.
3. **Type:** Check that the `typ` header is `oauth-wag+jwt`.
4. **Audience:** Check that `aud` is exactly your server’s issuer, either as a string or as the only item in an array.
5. **Time:** Check that the current time is between `nbf` and `exp`. If your server also checks `iat` (the signing time), allow a few seconds of clock skew.
6. **Resource:** Check that the `resource` parameter identifies an MCP server that this customer is allowed to use.
7. **Your identifier:** If you use `aud_tenant`, reject a grant that doesn’t include it. Check that the account it identifies belongs to the customer that `iss` identifies, and issue the token for that account.
8. **Caller:** Apply the customer’s policy to the agent. If you check only the issuer, every agent in the customer’s organization can get access. You can narrow access by `workspace` or `agent_id`. Identify an agent by the combination of `iss` and `sub`, and don’t use `nickname` for authorization.
9. **Scope:** Check that the caller is allowed the scopes in the `scope` parameter, or your default scope if the parameter is absent.
10. **Replay:** Check that you haven’t already accepted a grant with this `jti`.

## Respond to the token request

If every check passes, return a bearer token with its audience restricted to the `resource` value. Always include `expires_in` so that Anthropic can renew the token before it expires. Don’t issue a refresh token. To renew a token, Anthropic signs a new grant.

```json
{
  "access_token": "eyJhbGciOiJSUzI1NiIs...",
  "token_type": "Bearer",
  "expires_in": 300,
  "scope": "tickets:read"
}
```

If a check fails, return a standard OAuth error such as `invalid_grant` or `invalid_scope`.

At the MCP server, validate the access token as you would any other.

## Technical details and rules

### Grant claims

A grant expires at most 45 seconds after it’s issued. Ignore any claims you don’t recognize. The following example shows a decoded header:

```json
{
  "alg": "ES256",
  "typ": "oauth-wag+jwt",
  "kid": "key-..."
}
```

The following example shows the decoded claims:

```json
{
  "iss": "https://identity.anthropic.com/issuers/iss_abcdefghijklmnopqrstuv",
  "sub": "wimse://identity.anthropic.com/issuers/iss_abcdefghijklmnopqrstuv/agent/agent_011CYm1BLqPXpQRk5khsSXrs",
  "aud": ["https://auth.example.com"],
  "iat": 1796745600,
  "nbf": 1796745585,
  "exp": 1796745645,
  "jti": "K7QZ3M2XVBN4WJ5RT6YHCD2PLE",
  "tenant": "iss_abcdefghijklmnopqrstuv",
  "workspace": "wrkspc_01JwQvzr7rXLA5AGx3HKfFUJ",
  "agent_id": "agent_011CYm1BLqPXpQRk5khsSXrs",
  "nickname": "Ticket triage",
  "platform": "managed_agents",
  "scope": "tickets:read"
}
```

| Claim | Set by | Value |
| ----- | ----- | ----- |
| `iss` | Anthropic | The customer’s issuer URL. The ID at the end is opaque. |
| `sub` | Anthropic | An identifier for the agent, built from `tenant` and `agent_id` |
| `aud` | Your metadata | An array that contains only your server’s issuer URL, exactly as it appears in your metadata |
| `iat`, `nbf`, `exp`, `jti` | Anthropic | Issue time, not-before time, expiry time, and a unique ID |
| `tenant` | Anthropic | The ID at the end of `iss` |
| `workspace` | Anthropic | The ID of the workspace that the session runs in |
| `agent_id` | Anthropic | The ID of the agent that makes the call. For an inline agent or an outcome evaluation, this is the ID of the session’s agent. |
| `platform` | Anthropic | `managed_agents` |
| `nickname` | Customer | The agent’s name, truncated to 64 characters. It might be absent. |
| `scope` | Customer | The scope configured on the customer’s credential, if any |
| `aud_tenant` | Customer | Your identifier for the customer’s account, if the credential includes one |

### How to get the signing keys

Fetch signing keys only after `iss` matches a customer issuer that you stored. Read `/.well-known/openid-configuration` under that URL, check that its `issuer` equals the URL, and fetch the keys at its `jwks_uri`. Anthropic rotates these keys, so refresh the key set regularly and whenever a grant has a `kid` that you don’t recognize.