---
title: Accessing GitHub
url: https://platform.claude.com/docs/en/managed-agents/github
description: Connect your agent to GitHub repositories for cloning, reading, and creating pull requests.
featureMetadata:
  topic:
    title: Managed Agents
    url: https://platform.claude.com/docs/en/managed-agents/overview
  status: beta
  betaHeader: managed-agents-2026-04-01
  zdr:
    eligibility: not-eligible
    note: Not eligible for ZDR, except for self-hosted Managed Agents under Legacy ZDR. Sessions are stateful resources; transcripts persist until you delete them.
  supportedModels:
    - claude-fable-5-2
    - claude-mythos-5-2
    - claude-fable-5-1
    - claude-mythos-5-1
    - claude-fable-5
    - claude-mythos-5
    - claude-mythos-preview
    - claude-opus-5-6
    - claude-opus-5-5
    - claude-opus-5
    - claude-sonnet-5-6
    - claude-sonnet-5-5
    - claude-sonnet-5
    - claude-haiku-5-5
    - claude-haiku-4-5-20251001
    - claude-opus-4-8
    - claude-opus-4-7
    - claude-opus-4-6
    - claude-sonnet-4-6
    - claude-opus-4-5-20251101
  supportedPlatforms:
    Claude API: beta
    Claude Platform on AWS: beta
    Claude Models on Google Cloud (Anthropic managed): beta
---

You can mount a GitHub repository to your session sandbox and connect to the GitHub MCP for making pull requests.

GitHub repositories are cached, so future sessions that use the same repository start faster.

## GitHub MCP and session resources

First, create an agent that declares the GitHub MCP server. The agent definition holds the server URL but no authentication token:

<CodeGroup defaultLanguage="CLI">
  ```bash cURL
  curl -fsS https://api.anthropic.com/v1/agents \
    -H "x-api-key: $ANTHROPIC_API_KEY" \
    -H "anthropic-version: 2026-10-21" \
    -H "anthropic-beta: managed-agents-2026-04-01" \
    -H "content-type: application/json" \
    -d '{
      "name": "Code Reviewer",
      "model": "claude-opus-5-6",
      "system": "You are a code review assistant with access to GitHub.",
      "mcp_servers": [
        {
          "type": "url",
          "name": "github",
          "url": "https://api.githubcopilot.com/mcp/"
        }
      ],
      "tools": [
        {
          "type": "agent_toolset_20260401",
          "configs": [
            {"name": "web_search", "enabled": false},
            {"name": "web_fetch", "enabled": false}
          ]
        },
        {
          "type": "mcp_toolset",
          "mcp_server_name": "github"
        }
      ]
    }'
  ```

  <CodeGroupItem>
    ```bash CLI
    ant apply code-reviewer.md
    ```

    <File filename="code-reviewer.md">
      ```markdown
      ---
      name: Code Reviewer
      model: claude-opus-5-6
      mcp_servers:
        - type: url
          name: github
          url: https://api.githubcopilot.com/mcp/
      tools:
        - type: agent_toolset_20260401
          configs:
            - name: web_search
              enabled: false
            - name: web_fetch
              enabled: false
        - type: mcp_toolset
          mcp_server_name: github
      ---

      You are a code review assistant with access to GitHub.
      ```
    </File>
  </CodeGroupItem>

  ```python Python
  agent = client.beta.agents.create(
      name="Code Reviewer",
      model="claude-opus-5-6",
      system="You are a code review assistant with access to GitHub.",
      mcp_servers=[
          {
              "type": "url",
              "name": "github",
              "url": "https://api.githubcopilot.com/mcp/",
          },
      ],
      tools=[
          {
              "type": "agent_toolset_20260401",
              "configs": [
                  {"name": "web_search", "enabled": False},
                  {"name": "web_fetch", "enabled": False},
              ],
          },
          {
              "type": "mcp_toolset",
              "mcp_server_name": "github",
          },
      ],
  )
  ```

  ```typescript TypeScript
  const agent = await client.beta.agents.create({
    name: "Code Reviewer",
    model: "claude-opus-5-6",
    system: "You are a code review assistant with access to GitHub.",
    mcp_servers: [
      {
        type: "url",
        name: "github",
        url: "https://api.githubcopilot.com/mcp/"
      }
    ],
    tools: [
      {
        type: "agent_toolset_20260401",
        configs: [
          { name: "web_search", enabled: false },
          { name: "web_fetch", enabled: false }
        ]
      },
      {
        type: "mcp_toolset",
        mcp_server_name: "github"
      }
    ]
  });
  ```

  ```csharp C#
  var agent = await client.Beta.Agents.Create(new()
  {
      Name = "Code Reviewer",
      Model = BetaManagedAgentsModel.ClaudeOpus5_6,
      System = "You are a code review assistant with access to GitHub.",
      McpServers =
      [
          new() { Name = "github", Url = "https://api.githubcopilot.com/mcp/" },
      ],
      Tools =
      [
          new BetaManagedAgentsAgentToolset20260401Params
          {
              Configs =
              [
                  new BetaManagedAgentsWebSearchToolConfigParams { Enabled = false },
                  new BetaManagedAgentsWebFetchToolConfigParams { Enabled = false },
              ],
          },
          new BetaManagedAgentsMcpToolsetParams { McpServerName = "github" },
      ],
  });
  ```

  ```go Go
  agent, err := client.Beta.Agents.New(ctx, anthropic.BetaAgentNewParams{
  	Name: "Code Reviewer",
  	Model: anthropic.BetaManagedAgentsModelConfigParams{
  		ID: anthropic.BetaManagedAgentsModelClaudeOpus5_6,
  	},
  	System: anthropic.String("You are a code review assistant with access to GitHub."),
  	MCPServers: []anthropic.BetaManagedAgentsURLMCPServerParams{
  		{
  			Name: "github",
  			URL:  "https://api.githubcopilot.com/mcp/",
  		},
  	},
  	Tools: []anthropic.BetaAgentNewParamsToolUnion{
  		{
  			OfAgentToolset20260401: &anthropic.BetaManagedAgentsAgentToolset20260401Params{
  				Configs: []anthropic.BetaManagedAgentsAgentToolConfigParamsUnion{
  					{OfWebSearch: &anthropic.BetaManagedAgentsWebSearchToolConfigParams{
  						Enabled: anthropic.Bool(false),
  					}},
  					{OfWebFetch: &anthropic.BetaManagedAgentsWebFetchToolConfigParams{
  						Enabled: anthropic.Bool(false),
  					}},
  				},
  			},
  		},
  		{
  			OfMCPToolset: &anthropic.BetaManagedAgentsMCPToolsetParams{
  				MCPServerName: "github",
  			},
  		},
  	},
  })
  if err != nil {
  	panic(err)
  }
  ```

  ```java Java
  var agent = client.beta().agents().create(AgentCreateParams.builder()
      .name("Code Reviewer")
      .model(BetaManagedAgentsModel.CLAUDE_OPUS_5_6)
      .system("You are a code review assistant with access to GitHub.")
      .addMcpServer(BetaManagedAgentsUrlMcpServerParams.builder()
          .name("github")
          .url("https://api.githubcopilot.com/mcp/")
          .build())
      .addTool(BetaManagedAgentsAgentToolset20260401Params.builder()
          .addConfig(BetaManagedAgentsWebSearchToolConfigParams.builder()
              .enabled(false)
              .build())
          .addConfig(BetaManagedAgentsWebFetchToolConfigParams.builder()
              .enabled(false)
              .build())
          .build())
      .addTool(BetaManagedAgentsMcpToolsetParams.builder()
          .mcpServerName("github")
          .build())
      .build());
  ```

  ```php PHP
  use Anthropic\Beta\Agents\BetaManagedAgentsAgentToolset20260401Params;
  use Anthropic\Beta\Agents\BetaManagedAgentsModel;
  use Anthropic\Beta\Agents\BetaManagedAgentsWebFetchToolConfigParams;
  use Anthropic\Beta\Agents\BetaManagedAgentsWebSearchToolConfigParams;

  $agent = $client->beta->agents->create(
      name: 'Code Reviewer',
      model: BetaManagedAgentsModel::CLAUDE_OPUS_5_6,
      system: 'You are a code review assistant with access to GitHub.',
      mcpServers: [
          [
              'type' => 'url',
              'name' => 'github',
              'url' => 'https://api.githubcopilot.com/mcp/',
          ],
      ],
      tools: [
          BetaManagedAgentsAgentToolset20260401Params::with(
              configs: [
                  BetaManagedAgentsWebSearchToolConfigParams::with(enabled: false),
                  BetaManagedAgentsWebFetchToolConfigParams::with(enabled: false),
              ],
          ),
          [
              'type' => 'mcp_toolset',
              'mcpServerName' => 'github',
          ],
      ],
  );
  ```

  ```ruby Ruby
  agent = client.beta.agents.create(
    name: "Code Reviewer",
    model: Anthropic::Beta::BetaManagedAgentsModel::CLAUDE_OPUS_5_6,
    system_: "You are a code review assistant with access to GitHub.",
    mcp_servers: [
      {
        type: "url",
        name: "github",
        url: "https://api.githubcopilot.com/mcp/"
      }
    ],
    tools: [
      {
        type: "agent_toolset_20260401",
        configs: [
          {name: "web_search", enabled: false},
          {name: "web_fetch", enabled: false}
        ]
      },
      {
        type: "mcp_toolset",
        mcp_server_name: "github"
      }
    ]
  )
  ```

  ```rust Rust
  let server = BetaManagedAgentsUrlMcpServerParams::builder()
      .name("github")
      .url("https://api.githubcopilot.com/mcp/")
      .build();
  let toolset = BetaManagedAgentsAgentToolset20260401Params::new()
      .add_config(BetaManagedAgentsWebSearchToolConfigParams::new().enabled(false))
      .add_config(BetaManagedAgentsWebFetchToolConfigParams::new().enabled(false));

  let params = AgentCreateParams::builder()
      .name("Code Reviewer")
      .model(BetaManagedAgentsModel::ClaudeOpus5_6)
      .system("You are a code review assistant with access to GitHub.")
      .add_mcp_server(server)
      .add_tool(toolset)
      .add_tool(BetaManagedAgentsMcpToolsetParams::new("github"))
      .build();
  let agent = client.beta().agents().create(params).await?;
  ```

  ```hcl Terraform
  resource "anthropic_beta_agent" "code_reviewer" {
    name  = "Code Reviewer"
    model = { id = "claude-opus-5-6" }
    mcp_servers = [
      { url = { name = "github", url = "https://api.githubcopilot.com/mcp/" } },
    ]
    tools = [
      {
        agent_toolset_20260401 = {
          configs = [
            { web_search = { enabled = false } },
            { web_fetch = { enabled = false } },
          ]
        }
      },
      {
        mcp_toolset = {
          mcp_server_name = "github"
        }
      },
    ]
    system = "You are a code review assistant with access to GitHub."
  }
  ```
</CodeGroup>

Then create a session that mounts the GitHub repository. With a `limited` [environment](https://platform.claude.com/docs/en/managed-agents/environments#networking), session creation fails with a 400 error when the agent declares an MCP server whose host is not in `allowed_hosts` (java, php: `allowedHosts`; csharp, go: `AllowedHosts`). Setting `allow_mcp_servers` (java: `allowMcpServers`; php: `allowMCPServers`; csharp: `AllowMcpServers`; go: `AllowMCPServers`) to `true` in the environment’s networking turns this check off.

<CodeGroup>
  ```bash cURL
  curl -fsS https://api.anthropic.com/v1/sessions \
    -H "x-api-key: $ANTHROPIC_API_KEY" \
    -H "anthropic-version: 2026-10-21" \
    -H "anthropic-beta: managed-agents-2026-04-01" \
    -H "content-type: application/json" \
    -d @- <<JSON
  {
    "agent": "$agent_id",
    "environment_id": "$environment_id",
    "resources": [
      {
        "type": "github_repository",
        "url": "https://github.com/org/repo",
        "mount_path": "/workspace/repo",
        "authorization_token": "ghp_your_github_token"
      }
    ]
  }
  JSON
  ```

  ```bash CLI
  ant beta:sessions create \
    --agent "$AGENT_ID" \
    --environment-id "$ENVIRONMENT_ID" <<'EOF'
  resources:
    - type: github_repository
      url: https://github.com/org/repo
      mount_path: /workspace/repo
      authorization_token: ghp_your_github_token
  EOF
  ```

  ```python Python
  session = client.beta.sessions.create(
      agent=agent.id,
      environment_id=environment.id,
      resources=[
          {
              "type": "github_repository",
              "url": "https://github.com/org/repo",
              "mount_path": "/workspace/repo",
              "authorization_token": "ghp_your_github_token",
          },
      ],
  )
  ```

  ```typescript TypeScript
  const session = await client.beta.sessions.create({
    agent: agent.id,
    environment_id: environment.id,
    resources: [
      {
        type: "github_repository",
        url: "https://github.com/org/repo",
        mount_path: "/workspace/repo",
        authorization_token: "ghp_your_github_token"
      }
    ]
  });
  ```

  ```csharp C#
  var session = await client.Beta.Sessions.Create(new()
  {
      Agent = agent.ID,
      EnvironmentID = environment.ID,
      Resources =
      [
          new BetaManagedAgentsGitHubRepositoryResourceParams
          {
              Url = "https://github.com/org/repo",
              MountPath = "/workspace/repo",
              AuthorizationToken = "ghp_your_github_token",
          },
      ],
  });
  ```

  ```go Go
  session, err := client.Beta.Sessions.New(ctx, anthropic.BetaSessionNewParams{
  	Agent:         anthropic.BetaSessionNewParamsAgentUnion{OfString: anthropic.String(agent.ID)},
  	EnvironmentID: environment.ID,
  	Resources: []anthropic.BetaSessionNewParamsResourceUnion{
  		{
  			OfGitHubRepository: &anthropic.BetaManagedAgentsGitHubRepositoryResourceParams{
  				URL:                "https://github.com/org/repo",
  				MountPath:          anthropic.String("/workspace/repo"),
  				AuthorizationToken: "ghp_your_github_token",
  			},
  		},
  	},
  })
  if err != nil {
  	panic(err)
  }
  ```

  ```java Java
  var session = client.beta().sessions().create(SessionCreateParams.builder()
      .agent(agent.id())
      .environmentId(environment.id())
      .addResource(BetaManagedAgentsGitHubRepositoryResourceParams.builder()
          .url("https://github.com/org/repo")
          .mountPath("/workspace/repo")
          .authorizationToken("ghp_your_github_token")
          .build())
      .build());
  ```

  ```php PHP
  $session = $client->beta->sessions->create(
      agent: $agent->id,
      environmentID: $environment->id,
      resources: [
          [
              'type' => 'github_repository',
              'url' => 'https://github.com/org/repo',
              'mountPath' => '/workspace/repo',
              'authorizationToken' => 'ghp_your_github_token',
          ],
      ],
  );
  ```

  ```ruby Ruby
  session = client.beta.sessions.create(
    agent: agent.id,
    environment_id: environment.id,
    resources: [
      {
        type: "github_repository",
        url: "https://github.com/org/repo",
        mount_path: "/workspace/repo",
        authorization_token: "ghp_your_github_token"
      }
    ]
  )
  ```

  ```rust Rust
  let repo = BetaManagedAgentsGitHubRepositoryResourceParams::new("https://github.com/org/repo")
      .mount_path("/workspace/repo")
      .authorization_token("ghp_your_github_token");
  let params = SessionCreateParams::builder()
      .agent(&agent.id)
      .environment_id(&environment.id)
      .add_resource(repo)
      .build();
  let session = client.beta().sessions().create(params).await?;
  ```
</CodeGroup>

A `github_repository` resource accepts the following fields:

| Field | Description |
| ----- | ----- |
| `type` (csharp, go: `Type`) | Required. Must be `"github_repository"`. |
| `url` (csharp: `Url`; go: `URL`) | Required. The repository’s HTTPS URL in the form `https://github.com/<owner>/<repo>`, without a `.git` suffix. Other forms, including SSH URLs, are rejected with an `invalid_request_error`. |
| `authorization_token` (java, php: `authorizationToken`; csharp, go: `AuthorizationToken`) | Optional. The GitHub token used to clone the repository and to push to it. Without a token, a private repository fails to clone after the session is created. A public repository clones without a token, and the agent can commit in its clone, but `git push` fails. It is not echoed in API responses. See [Token permissions](https://platform.claude.com/docs/en/managed-agents/github#token-permissions). |
| `mount_path` (java, php: `mountPath`; csharp, go: `MountPath`) | Optional. The directory under `/workspace` to clone the repository into. Defaults to `/workspace/<repo-name>`. |
| `checkout` (csharp, go: `Checkout`) | Optional. A branch (`{"type": "branch", "name": "main"}`) or commit (`{"type": "commit", "sha": "..."}`) to check out. Defaults to the repository’s default branch. |

Mounting a repository also loads any skills stored in its root `.claude/skills` directory. Skills are discovered once for each session, from the repository state checked out at session start. See [Load skills from a GitHub repository](https://platform.claude.com/docs/en/managed-agents/skills#load-skills-from-a-github-repository).

## Token permissions

When providing a GitHub token, use the minimum required permissions:

| Action | Required scopes |
| ----- | ----- |
| Clone private repos | `repo` |
| Create PRs | `repo` |
| Read issues | `repo` (private) or `public_repo` |
| Create issues | `repo` (private) or `public_repo` |

<Warning>
  Use fine-grained personal access tokens with minimum required permissions. Avoid using tokens with broad access to your GitHub account.
</Warning>

## Multiple repositories

Mount multiple repositories by adding entries to the `resources` (csharp, go: `Resources`) array:

<CodeGroup>
  ```bash cURL
  curl -fsS https://api.anthropic.com/v1/sessions \
    -H "x-api-key: $ANTHROPIC_API_KEY" \
    -H "anthropic-version: 2026-10-21" \
    -H "anthropic-beta: managed-agents-2026-04-01" \
    -H "content-type: application/json" \
    -d @- <<JSON
  {
    "agent": "$agent_id",
    "environment_id": "$environment_id",
    "resources": [
      {
        "type": "github_repository",
        "url": "https://github.com/org/frontend",
        "mount_path": "/workspace/frontend",
        "authorization_token": "ghp_your_github_token"
      },
      {
        "type": "github_repository",
        "url": "https://github.com/org/backend",
        "mount_path": "/workspace/backend",
        "authorization_token": "ghp_your_github_token"
      }
    ]
  }
  JSON
  ```

  ```bash CLI
  ant beta:sessions create \
    --agent "$AGENT_ID" \
    --environment-id "$ENVIRONMENT_ID" <<'EOF'
  resources:
    - type: github_repository
      url: https://github.com/org/frontend
      mount_path: /workspace/frontend
      authorization_token: ghp_your_github_token
    - type: github_repository
      url: https://github.com/org/backend
      mount_path: /workspace/backend
      authorization_token: ghp_your_github_token
  EOF
  ```

  ```python Python
  resources = [
      {
          "type": "github_repository",
          "url": "https://github.com/org/frontend",
          "mount_path": "/workspace/frontend",
          "authorization_token": "ghp_your_github_token",
      },
      {
          "type": "github_repository",
          "url": "https://github.com/org/backend",
          "mount_path": "/workspace/backend",
          "authorization_token": "ghp_your_github_token",
      },
  ]
  ```

  ```typescript TypeScript
  const resources = [
    {
      type: "github_repository",
      url: "https://github.com/org/frontend",
      mount_path: "/workspace/frontend",
      authorization_token: "ghp_your_github_token"
    },
    {
      type: "github_repository",
      url: "https://github.com/org/backend",
      mount_path: "/workspace/backend",
      authorization_token: "ghp_your_github_token"
    }
  ];
  ```

  ```csharp C#
  BetaManagedAgentsGitHubRepositoryResourceParams[] resources =
  [
      new()
      {
          Url = "https://github.com/org/frontend",
          MountPath = "/workspace/frontend",
          AuthorizationToken = "ghp_your_github_token",
      },
      new()
      {
          Url = "https://github.com/org/backend",
          MountPath = "/workspace/backend",
          AuthorizationToken = "ghp_your_github_token",
      },
  ];
  ```

  ```go Go
  resources := []anthropic.BetaSessionNewParamsResourceUnion{
  	{
  		OfGitHubRepository: &anthropic.BetaManagedAgentsGitHubRepositoryResourceParams{
  			URL:                "https://github.com/org/frontend",
  			MountPath:          anthropic.String("/workspace/frontend"),
  			AuthorizationToken: "ghp_your_github_token",
  		},
  	},
  	{
  		OfGitHubRepository: &anthropic.BetaManagedAgentsGitHubRepositoryResourceParams{
  			URL:                "https://github.com/org/backend",
  			MountPath:          anthropic.String("/workspace/backend"),
  			AuthorizationToken: "ghp_your_github_token",
  		},
  	},
  }
  ```

  ```java Java
  var resources = List.of(
      BetaManagedAgentsGitHubRepositoryResourceParams.builder()
          .url("https://github.com/org/frontend")
          .mountPath("/workspace/frontend")
          .authorizationToken("ghp_your_github_token")
          .build(),
      BetaManagedAgentsGitHubRepositoryResourceParams.builder()
          .url("https://github.com/org/backend")
          .mountPath("/workspace/backend")
          .authorizationToken("ghp_your_github_token")
          .build());
  ```

  ```php PHP
  $resources = [
      [
          'type' => 'github_repository',
          'url' => 'https://github.com/org/frontend',
          'mountPath' => '/workspace/frontend',
          'authorizationToken' => 'ghp_your_github_token',
      ],
      [
          'type' => 'github_repository',
          'url' => 'https://github.com/org/backend',
          'mountPath' => '/workspace/backend',
          'authorizationToken' => 'ghp_your_github_token',
      ],
  ];
  ```

  ```ruby Ruby
  resources = [
    {
      type: "github_repository",
      url: "https://github.com/org/frontend",
      mount_path: "/workspace/frontend",
      authorization_token: "ghp_your_github_token"
    },
    {
      type: "github_repository",
      url: "https://github.com/org/backend",
      mount_path: "/workspace/backend",
      authorization_token: "ghp_your_github_token"
    }
  ]
  ```

  ```rust Rust
  let resources = [
      BetaManagedAgentsGitHubRepositoryResourceParams::new("https://github.com/org/frontend")
          .mount_path("/workspace/frontend")
          .authorization_token("ghp_your_github_token"),
      BetaManagedAgentsGitHubRepositoryResourceParams::new("https://github.com/org/backend")
          .mount_path("/workspace/backend")
          .authorization_token("ghp_your_github_token"),
  ];
  ```
</CodeGroup>

## Managing repositories on a running session

After you create a session, you can list its repository resources and rotate their authorization tokens. Each resource has an `id` (csharp, go: `ID`) returned at session creation time (or through `GET /v1/sessions/{session_id}/resources` (python, typescript, ruby: `client.beta.sessions.resources.list()`; go, csharp: `client.Beta.Sessions.Resources.List()`; java, rust: `client.beta().sessions().resources().list()`; php: `$client->beta->sessions->resources->list()`; cli: `ant beta:sessions:resources list`)) that you use for updates. Repositories are attached for the lifetime of the session; to change which repositories are mounted, create a new session.

<CodeGroup>
  ```bash cURL
  # List resources on the session
  curl -fsS "https://api.anthropic.com/v1/sessions/$session_id/resources" \
    -H "x-api-key: $ANTHROPIC_API_KEY" \
    -H "anthropic-version: 2026-10-21" \
    -H "anthropic-beta: managed-agents-2026-04-01" \
    -H "content-type: application/json"

  # Rotate the authorization token
  curl -fsS \
    "https://api.anthropic.com/v1/sessions/$session_id/resources/$repo_resource_id" \
    # ...
    -d @- <<'JSON'
  {
    "authorization_token": "ghp_your_new_github_token"
  }
  JSON
  ```

  ```bash CLI
  # List resources on the session
  ant beta:sessions:resources list --session-id "$SESSION_ID"

  # Rotate the authorization token on a specific resource
  ant beta:sessions:resources update \
    --session-id "$SESSION_ID" \
    --resource-id "$RESOURCE_ID" \
    --authorization-token "ghp_your_new_github_token"
  ```

  ```python Python
  # List resources on the session
  listed = client.beta.sessions.resources.list(session.id)
  repo_resource_id = listed.data[0].id
  print(repo_resource_id)  # "sesrsc_01ABC..."

  # Rotate the authorization token
  client.beta.sessions.resources.update(
      repo_resource_id,
      session_id=session.id,
      authorization_token="ghp_your_new_github_token",
  )
  ```

  ```typescript TypeScript
  // List resources on the session
  const listed = await client.beta.sessions.resources.list(session.id);
  const repoResource = listed.data.find((entry) => entry.type === "github_repository");
  if (!repoResource) {
    throw new Error("No GitHub repository resource on the session");
  }
  const repoResourceId = repoResource.id;
  console.log(repoResourceId); // "sesrsc_01ABC..."

  // Rotate the authorization token
  await client.beta.sessions.resources.update(repoResourceId, {
    session_id: session.id,
    authorization_token: "ghp_your_new_github_token"
  });
  ```

  ```csharp C#
  // List resources on the session
  var listed = await client.Beta.Sessions.Resources.List(session.ID);
  var repoResourceId = (await listed.Paginate().FirstAsync()).ID;
  Console.WriteLine(repoResourceId); // "sesrsc_01ABC..."

  // Rotate the authorization token
  await client.Beta.Sessions.Resources.Update(repoResourceId, new()
  {
      SessionID = session.ID,
      AuthorizationToken = "ghp_your_new_github_token",
  });
  ```

  ```go Go
  // List resources on the session
  listed, err := client.Beta.Sessions.Resources.List(ctx, session.ID, anthropic.BetaSessionResourceListParams{})
  if err != nil {
  	panic(err)
  }
  repoResourceID := listed.Data[0].ID
  fmt.Println(repoResourceID) // "sesrsc_01ABC..."

  // Rotate the authorization token
  _, err = client.Beta.Sessions.Resources.Update(ctx, repoResourceID, anthropic.BetaSessionResourceUpdateParams{
  	SessionID:          session.ID,
  	AuthorizationToken: "ghp_your_new_github_token",
  })
  if err != nil {
  	panic(err)
  }
  ```

  ```java Java
  // List resources on the session
  var listed = client.beta().sessions().resources().list(session.id());
  var repoResourceId = listed.data().getFirst().asGitHubRepository().id();
  IO.println(repoResourceId);  // "sesrsc_01ABC..."

  // Rotate the authorization token
  client.beta().sessions().resources().update(repoResourceId, ResourceUpdateParams.builder()
      .sessionId(session.id())
      .authorizationToken("ghp_your_new_github_token")
      .build());
  ```

  ```php PHP
  // List resources on the session
  $listed = $client->beta->sessions->resources->list($session->id);
  $repoResourceId = $listed->data[0]->id;
  echo $repoResourceId, PHP_EOL; // "sesrsc_01ABC..."

  // Rotate the authorization token
  $client->beta->sessions->resources->update(
      $repoResourceId,
      sessionID: $session->id,
      authorizationToken: 'ghp_your_new_github_token',
  );
  ```

  ```ruby Ruby
  # List resources on the session
  listed = client.beta.sessions.resources.list(session.id)
  repo_resource_id = listed.data.first.id
  puts repo_resource_id # "sesrsc_01ABC..."

  # Rotate the authorization token
  client.beta.sessions.resources.update(
    repo_resource_id,
    session_id: session.id,
    authorization_token: "ghp_your_new_github_token"
  )
  ```

  ```rust Rust
  let resources = client.beta().sessions().resources();

  // List resources on the session
  let listed = resources.list(&session.id).await?;
  let repo_resource_id = listed.data[0].id().context("the resource has no ID")?;
  println!("{repo_resource_id}"); // "sesrsc_01ABC..."

  // Rotate the authorization token
  let params = ResourceUpdateParams::builder()
      .session_id(&session.id)
      .resource_id(repo_resource_id)
      .authorization_token("ghp_your_new_github_token")
      .build();
  resources.update(params).await?;
  ```
</CodeGroup>

## Creating pull requests

With the GitHub MCP server, the agent can create branches, commit changes, and push them:

<CodeGroup>
  ```bash cURL
  curl -fsS "https://api.anthropic.com/v1/sessions/$session_id/events" \
    -H "x-api-key: $ANTHROPIC_API_KEY" \
    -H "anthropic-version: 2026-10-21" \
    -H "anthropic-beta: managed-agents-2026-04-01" \
    -H "content-type: application/json" \
    -d '{
      "events": [
        {
          "type": "user.message",
          "content": [
            {
              "type": "text",
              "text": "Fix the type error in src/utils.ts, commit it to a new branch, and push it."
            }
          ]
        }
      ]
    }'
  ```

  ```bash CLI
  ant beta:sessions:events send --session-id "$SESSION_ID" <<'EOF'
  events:
    - type: user.message
      content:
        - type: text
          text: Fix the type error in src/utils.ts, commit it to a new branch, and push it.
  EOF
  ```

  ```python Python
  client.beta.sessions.events.send(
      session.id,
      events=[
          {
              "type": "user.message",
              "content": [
                  {
                      "type": "text",
                      "text": "Fix the type error in src/utils.ts, commit it to a new branch, and push it.",
                  },
              ],
          },
      ],
  )
  ```

  ```typescript TypeScript
  await client.beta.sessions.events.send(session.id, {
    events: [
      {
        type: "user.message",
        content: [
          {
            type: "text",
            text: "Fix the type error in src/utils.ts, commit it to a new branch, and push it."
          }
        ]
      }
    ]
  });
  ```

  ```csharp C#
  await client.Beta.Sessions.Events.Send(session.ID, new()
  {
      Events =
      [
          new BetaManagedAgentsUserMessageEventParams
          {
              Content =
              [
                  new BetaManagedAgentsTextBlock
                  {
                      Text = "Fix the type error in src/utils.ts, commit it to a new branch, and push it.",
                  },
              ],
          },
      ],
  });
  ```

  ```go Go
  _, err = client.Beta.Sessions.Events.Send(ctx, session.ID, anthropic.BetaSessionEventSendParams{
  	Events: []anthropic.BetaManagedAgentsEventParamsUnion{
  		{
  			OfUserMessage: &anthropic.BetaManagedAgentsUserMessageEventParams{
  				Content: []anthropic.BetaManagedAgentsUserMessageEventParamsContentUnion{
  					{
  						OfText: &anthropic.BetaManagedAgentsTextBlockParam{
  							Text: "Fix the type error in src/utils.ts, commit it to a new branch, and push it.",
  						},
  					},
  				},
  			},
  		},
  	},
  })
  if err != nil {
  	panic(err)
  }
  ```

  ```java Java
  client.beta().sessions().events().send(session.id(), EventSendParams.builder()
      .addEvent(BetaManagedAgentsUserMessageEventParams.builder()
          .addContent(BetaManagedAgentsTextBlock.builder()
              .text("Fix the type error in src/utils.ts, commit it to a new branch, and push it.")
              .build())
          .build())
      .build());
  ```

  ```php PHP
  $client->beta->sessions->events->send(
      $session->id,
      events: [
          [
              'type' => 'user.message',
              'content' => [
                  [
                      'type' => 'text',
                      'text' => 'Fix the type error in src/utils.ts, commit it to a new branch, and push it.',
                  ],
              ],
          ],
      ],
  );
  ```

  ```ruby Ruby
  client.beta.sessions.events.send_(
    session.id,
    events: [
      {
        type: "user.message",
        content: [
          {
            type: "text",
            text: "Fix the type error in src/utils.ts, commit it to a new branch, and push it."
          }
        ]
      }
    ]
  )
  ```

  ```rust Rust
  let task = "Fix the type error in src/utils.ts, commit it to a new branch, and push it.";
  let params = EventSendParams::builder()
      .session_id(&session.id)
      .add_event(BetaManagedAgentsEventParams::user_message(task))
      .build();
  client.beta().sessions().events().send(params).await?;
  ```
</CodeGroup>

## Next steps

<CardGroup cols={2}>
  <Card title="Session event stream" icon="lightning" href="https://platform.claude.com/docs/en/managed-agents/events-and-streaming">
    Stream events and steer the agent while it opens the pull request
  </Card>

  <Card title="MCP connector" icon="link" href="https://platform.claude.com/docs/en/managed-agents/mcp-connector">
    Connect more MCP servers to give the agent additional tools
  </Card>

  <Card title="Adding files" icon="file" href="https://platform.claude.com/docs/en/managed-agents/files">
    Mount files in the sandbox alongside your repositories
  </Card>
</CardGroup>

## Availability

GitHub access is in beta on every model.

### API support

#### Claude API, [Claude Platform on AWS](https://platform.claude.com/docs/en/build-with-claude/claude-platform-on-aws), [Claude Models on Google Cloud (Anthropic managed)](https://platform.claude.com/docs/en/build-with-claude/claude-models-on-google-cloud/anthropic-managed)

| API | Status | Models |
| ----- | ----- | ----- |
| [Managed Agents](https://platform.claude.com/docs/en/managed-agents/overview) | Beta | [All models](https://platform.claude.com/docs/en/models/overview) |

### Required beta headers

[Beta headers overview](https://platform.claude.com/docs/en/api/beta-headers)

Beta headers allow you to access experimental features and new model capabilities before they become part of the standard API.

* `managed-agents-2026-04-01`

### Data handling

[Data handling overview](https://platform.claude.com/docs/en/manage-claude/api-and-data-retention#feature-eligibility)

| Item | Zero data retention | HIPAA |
| ----- | ----- | ----- |
| Status | Not eligible | Not eligible |
| Details | Not eligible for ZDR, except for self-hosted Managed Agents under Legacy ZDR. Sessions are stateful resources; transcripts persist until you delete them. [Learn more](https://platform.claude.com/docs/en/managed-agents/self-hosted-data-and-access#how-long-data-is-kept) | Not eligible for HIPAA. Applies to all Managed Agents sub-features. |

Applicable endpoints:

* `/v1/agents`
* `/v1/sessions`
* `/v1/environments`