---
title: Adding files
url: https://platform.claude.com/docs/en/managed-agents/files
description: Upload files and mount them in your sandbox for reading and processing.
featureMetadata:
  topic:
    title: Managed Agents
    url: https://platform.claude.com/docs/en/managed-agents/overview
  status: beta
  betaHeader: managed-agents-2026-04-01
  zdr:
    eligibility: not-eligible
    note: Not eligible for ZDR, except for self-hosted Managed Agents under Legacy ZDR. Sessions are stateful resources; transcripts persist until you delete them.
  supportedModels:
    - claude-fable-5-2
    - claude-mythos-5-2
    - claude-fable-5-1
    - claude-mythos-5-1
    - claude-fable-5
    - claude-mythos-5
    - claude-mythos-preview
    - claude-opus-5-6
    - claude-opus-5-5
    - claude-opus-5
    - claude-sonnet-5-6
    - claude-sonnet-5-5
    - claude-sonnet-5
    - claude-haiku-5-5
    - claude-haiku-4-5-20251001
    - claude-opus-4-8
    - claude-opus-4-7
    - claude-opus-4-6
    - claude-sonnet-4-6
    - claude-opus-4-5-20251101
  supportedPlatforms:
    Claude API: beta
    Amazon Bedrock: beta
    Claude Platform on AWS: beta
    Claude Models on Google Cloud (Anthropic managed): beta
---

You can provide files to your agent by uploading them through the Files API and mounting them in the session’s sandbox.

On Amazon Bedrock, sessions get files without the Files API, as [Claude Managed Agents for Amazon Bedrock](https://platform.claude.com/docs/en/managed-agents/amazon-bedrock#what-differs-from-the-other-guides) explains.

## Uploading files

First, upload a file using the [Files API](https://platform.claude.com/docs/en/build-with-claude/files):

<CodeGroup>
  ```bash cURL
  curl --fail-with-body -sS https://api.anthropic.com/v1/files \
    -H "x-api-key: $ANTHROPIC_API_KEY" \
    -H "anthropic-version: 2026-10-21" \
    -F file=@data.csv
  ```

  ```bash CLI
  ant files upload --file data.csv
  ```

  ```python Python
  file = client.files.upload(file=Path("data.csv"))
  print(f"File ID: {file.id}")
  ```

  ```typescript TypeScript
  const file = await client.files.upload({
    file: await toFile(readFile("data.csv"), "data.csv", { type: "text/csv" })
  });
  console.log(`File ID: ${file.id}`);
  ```

  ```csharp C#
  await using var stream = File.OpenRead(csvPath);
  var file = await client.Files.Upload(new() { File = stream });
  Console.WriteLine($"File ID: {file.ID}");
  ```

  ```go Go
  csvFile, err := os.Open("data.csv")
  if err != nil {
  	panic(err)
  }
  defer csvFile.Close()

  file, err := client.Files.Upload(ctx, anthropic.FileUploadParams{
  	File: csvFile,
  })
  if err != nil {
  	panic(err)
  }
  fmt.Printf("File ID: %s\n", file.ID)
  ```

  ```java Java
  var file = client.files().upload(
      FileUploadParams.builder()
          .file(dataCsv)
          .build()
  );
  IO.println("File ID: " + file.id());
  ```

  ```php PHP
  $file = $client->files->upload(
      file: FileParam::fromResource(fopen($csvPath, 'r'), filename: 'data.csv', contentType: 'text/csv'),
  );
  echo "File ID: {$file->id}\n";
  ```

  ```ruby Ruby
  file = client.files.upload(file: Pathname(csv_path))
  puts "File ID: #{file.id}"
  ```

  ```rust Rust
  let upload = Upload::from_path("data.csv").await?;
  let file = client.files().upload(upload).await?;
  println!("File ID: {}", file.id);
  ```
</CodeGroup>

## Mounting files in a session

Mount uploaded files into the sandbox by adding them to the `resources` (csharp, go: `Resources`) array when creating a session:

<Tip>
  The `mount_path` (java, php: `mountPath`; csharp, go: `MountPath`) is optional, but make sure the uploaded file has a descriptive name so the agent can identify it.
</Tip>

<CodeGroup>
  ```bash cURL
  curl --fail-with-body -sS https://api.anthropic.com/v1/sessions \
    -H "x-api-key: $ANTHROPIC_API_KEY" \
    -H "anthropic-version: 2026-10-21" \
    -H "anthropic-beta: managed-agents-2026-04-01" \
    -H "content-type: application/json" \
    -d '{
      "agent": "'"$AGENT_ID"'",
      "environment_id": "'"$ENVIRONMENT_ID"'",
      "resources": [
        {
          "type": "file",
          "file_id": "'"$FILE_ID"'",
          "mount_path": "/data.csv"
        }
      ]
    }'
  ```

  ```bash CLI
  ant beta:sessions create \
    --agent "$AGENT_ID" \
    --environment-id "$ENVIRONMENT_ID" <<EOF
  resources:
    - type: file
      file_id: $FILE_ID
      mount_path: /data.csv
  EOF
  ```

  ```python Python
  session = client.beta.sessions.create(
      agent=agent.id,
      environment_id=environment.id,
      resources=[
          {
              "type": "file",
              "file_id": file.id,
              "mount_path": "/data.csv",
          },
      ],
  )
  ```

  ```typescript TypeScript
  const session = await client.beta.sessions.create({
    agent: agent.id,
    environment_id: environment.id,
    resources: [
      {
        type: "file",
        file_id: file.id,
        mount_path: "/data.csv"
      }
    ]
  });
  ```

  ```csharp C#
  var session = await client.Beta.Sessions.Create(new()
  {
      Agent = agent.ID,
      EnvironmentID = environment.ID,
      Resources =
      [
          new BetaManagedAgentsFileResourceParams
          {
              FileID = file.ID,
              MountPath = "/data.csv",
          },
      ],
  });
  ```

  ```go Go
  session, err := client.Beta.Sessions.New(ctx, anthropic.BetaSessionNewParams{
  	Agent: anthropic.BetaSessionNewParamsAgentUnion{
  		OfString: anthropic.String(agent.ID),
  	},
  	EnvironmentID: environment.ID,
  	Resources: []anthropic.BetaSessionNewParamsResourceUnion{{
  		OfFile: &anthropic.BetaManagedAgentsFileResourceParams{
  			FileID:    file.ID,
  			MountPath: anthropic.String("/data.csv"),
  		},
  	}},
  })
  if err != nil {
  	panic(err)
  }
  ```

  ```java Java
  var session = client.beta().sessions().create(
      SessionCreateParams.builder()
          .agent(agent.id())
          .environmentId(environment.id())
          .addResource(
              BetaManagedAgentsFileResourceParams.builder()
                  .fileId(file.id())
                  .mountPath("/data.csv")
                  .build()
          )
          .build()
  );
  ```

  ```php PHP
  $session = $client->beta->sessions->create(
      agent: $agent->id,
      environmentID: $environment->id,
      resources: [
          BetaManagedAgentsFileResourceParams::with(
              fileID: $file->id,
              mountPath: '/data.csv',
          ),
      ],
  );
  ```

  ```ruby Ruby
  session = client.beta.sessions.create(
    agent: agent.id,
    environment_id: environment.id,
    resources: [
      {
        type: "file",
        file_id: file.id,
        mount_path: "/data.csv"
      }
    ]
  )
  ```

  ```rust Rust
  let params = SessionCreateParams::builder()
      .agent(&agent.id)
      .environment_id(&environment.id)
      .add_resource(BetaManagedAgentsFileResourceParams::new(&file.id).mount_path("/data.csv"))
      .build();
  let session = client.beta().sessions().create(params).await?;
  ```
</CodeGroup>

With the preceding `mount_path` (java, php: `mountPath`; csharp, go: `MountPath`), the agent reads the file at `/mnt/session/uploads/data.csv` (see [File paths](https://platform.claude.com/docs/en/managed-agents/files#file-paths)).

A new `file_id` (java: `fileId`; php: `fileID`; csharp, go: `FileID`) is created that references the instance of the file in the session. These copies do not count against your [storage limits](https://platform.claude.com/docs/en/build-with-claude/files).

## Multiple files

Mount multiple files by adding entries to the `resources` (csharp, go: `Resources`) array:

<CodeGroup>
  ```bash cURL
  curl -fsSL https://api.anthropic.com/v1/sessions \
    -H "x-api-key: $ANTHROPIC_API_KEY" \
    -H "anthropic-version: 2026-10-21" \
    -H "anthropic-beta: managed-agents-2026-04-01" \
    -H "content-type: application/json" \
    -d '{
      "agent": "agent_01J8XkN5uT3vHpLqRfWdY2",
      "environment_id": "env_01K2mPsT7hNwR4jXuLvCqD8",
      "resources": [
        {
          "type": "file",
          "file_id": "file_011CNha8iCJcU1wXNR6q4V8w",
          "mount_path": "/data.csv"
        },
        {
          "type": "file",
          "file_id": "file_011CPMxVD3fHLUhvTqtsQA5w",
          "mount_path": "/config.json"
        },
        {
          "type": "file",
          "file_id": "file_011CRb3kQ7tWx9ZsLmDe2Vh4",
          "mount_path": "/src/main.py"
        }
      ]
    }'
  ```

  ```bash CLI
  ant beta:sessions create \
    --agent agent_01J8XkN5uT3vHpLqRfWdY2 \
    --environment-id env_01K2mPsT7hNwR4jXuLvCqD8 <<YAML
  resources:
    - type: file
      file_id: file_011CNha8iCJcU1wXNR6q4V8w
      mount_path: /data.csv
    - type: file
      file_id: file_011CPMxVD3fHLUhvTqtsQA5w
      mount_path: /config.json
    - type: file
      file_id: file_011CRb3kQ7tWx9ZsLmDe2Vh4
      mount_path: /src/main.py
  YAML
  ```

  ```python Python
  resources = [
      {"type": "file", "file_id": "file_abc123", "mount_path": "/data.csv"},
      {"type": "file", "file_id": "file_def456", "mount_path": "/config.json"},
      {"type": "file", "file_id": "file_ghi789", "mount_path": "/src/main.py"},
  ]
  ```

  ```typescript TypeScript
  resources: [
    { type: "file", file_id: "file_abc123", mount_path: "/data.csv" },
    { type: "file", file_id: "file_def456", mount_path: "/config.json" },
    { type: "file", file_id: "file_ghi789", mount_path: "/src/main.py" }
  ]
  ```

  ```csharp C#
  using Anthropic.Models.Beta.Sessions;

  var resources = new[]
  {
      new BetaManagedAgentsFileResourceParams { FileID = "file_abc123", MountPath = "/data.csv" },
      new BetaManagedAgentsFileResourceParams { FileID = "file_def456", MountPath = "/config.json" },
      new BetaManagedAgentsFileResourceParams { FileID = "file_ghi789", MountPath = "/src/main.py" },
  };
  ```

  ```go Go
  resources := []anthropic.BetaSessionNewParamsResourceUnion{
  	{OfFile: &anthropic.BetaManagedAgentsFileResourceParams{Type: "file", FileID: "file_abc123", MountPath: anthropic.String("/data.csv")}},
  	{OfFile: &anthropic.BetaManagedAgentsFileResourceParams{Type: "file", FileID: "file_def456", MountPath: anthropic.String("/config.json")}},
  	{OfFile: &anthropic.BetaManagedAgentsFileResourceParams{Type: "file", FileID: "file_ghi789", MountPath: anthropic.String("/src/main.py")}},
  }
  ```

  ```java Java
  import com.anthropic.models.beta.sessions.*;
  import java.util.List;

  var resources = List.of(
      BetaManagedAgentsFileResourceParams.builder()
          .fileId("file_abc123")
          .mountPath("/data.csv")
          .build(),
      BetaManagedAgentsFileResourceParams.builder()
          .fileId("file_def456")
          .mountPath("/config.json")
          .build(),
      BetaManagedAgentsFileResourceParams.builder()
          .fileId("file_ghi789")
          .mountPath("/src/main.py")
          .build()
  );
  ```

  ```php PHP
  $resources = [
      ['type' => 'file', 'fileID' => 'file_abc123', 'mountPath' => '/data.csv'],
      ['type' => 'file', 'fileID' => 'file_def456', 'mountPath' => '/config.json'],
      ['type' => 'file', 'fileID' => 'file_ghi789', 'mountPath' => '/src/main.py'],
  ];
  ```

  ```ruby Ruby
  resources = [
    {type: "file", file_id: "file_abc123", mount_path: "/data.csv"},
    {type: "file", file_id: "file_def456", mount_path: "/config.json"},
    {type: "file", file_id: "file_ghi789", mount_path: "/src/main.py"}
  ]
  ```

  ```rust Rust
  use anthropic::types::beta::sessions::BetaManagedAgentsFileResourceParams;

  let resources = [
      BetaManagedAgentsFileResourceParams::new("file_abc123").mount_path("/data.csv"),
      BetaManagedAgentsFileResourceParams::new("file_def456").mount_path("/config.json"),
      BetaManagedAgentsFileResourceParams::new("file_ghi789").mount_path("/src/main.py"),
  ];
  ```
</CodeGroup>

A maximum of 500 files is supported for each session.

## Managing files on a running session

You can add or remove files from a session after creation using the session resources API. Each resource has an `id` (csharp, go: `ID`) returned when it is added (or listed), which you use for deletes.

<CodeGroup>
  ```bash cURL
  curl --fail-with-body -sS "https://api.anthropic.com/v1/sessions/$SESSION_ID/resources" \
    -H "x-api-key: $ANTHROPIC_API_KEY" \
    -H "anthropic-version: 2026-10-21" \
    -H "anthropic-beta: managed-agents-2026-04-01" \
    -H "content-type: application/json" \
    -d '{
      "type": "file",
      "file_id": "'"$FILE_ID"'"
    }'
  ```

  ```bash CLI
  ant beta:sessions:resources add \
    --session-id "$SESSION_ID" \
    --type file \
    --file-id "$FILE_ID"
  ```

  ```python Python
  resource = client.beta.sessions.resources.add(
      session.id,
      type="file",
      file_id=file.id,
  )
  print(resource.id)  # "sesrsc_01ABC..."
  ```

  ```typescript TypeScript
  const resource = await client.beta.sessions.resources.add(session.id, {
    type: "file",
    file_id: file.id
  });
  if (resource.type !== "file") {
    throw new Error(`Unexpected resource type: ${resource.type}`);
  }
  console.log(resource.id); // "sesrsc_01ABC..."
  ```

  ```csharp C#
  var resource = await client.Beta.Sessions.Resources.Add(session.ID, new()
  {
      FileID = file.ID,
  });
  Console.WriteLine(resource.ID);  // "sesrsc_01ABC..."
  ```

  ```go Go
  resource, err := client.Beta.Sessions.Resources.Add(ctx, session.ID, anthropic.BetaSessionResourceAddParams{
  	BetaManagedAgentsFileResourceParams: anthropic.BetaManagedAgentsFileResourceParams{
  		FileID: file.ID,
  	},
  })
  if err != nil {
  	panic(err)
  }
  fmt.Println(resource.ID) // "sesrsc_01ABC..."
  ```

  ```java Java
  var resource = client.beta().sessions().resources().add(
      session.id(),
      ResourceAddParams.builder()
          .betaManagedAgentsFileResourceParams(
              BetaManagedAgentsFileResourceParams.builder()
                  .fileId(file.id())
                  .build()
          )
          .build()
  );
  IO.println(resource.id()); // "sesrsc_01ABC..."
  ```

  ```php PHP
  $resource = $client->beta->sessions->resources->add(
      $session->id,
      fileID: $file->id,
  );
  echo "{$resource->id}\n";  // "sesrsc_01ABC..."
  ```

  ```ruby Ruby
  resource = client.beta.sessions.resources.add(
    session.id,
    type: "file",
    file_id: file.id
  )
  puts resource.id # "sesrsc_01ABC..."
  ```

  ```rust Rust
  let params = ResourceAddParams::builder()
      .session_id(&session.id)
      .body(ResourceAddBody::file(&file.id))
      .build();
  let resource = client.beta().sessions().resources().add(params).await?;
  println!("{}", resource.id); // "sesrsc_01ABC..."
  ```
</CodeGroup>

List all resources on a session with `GET /v1/sessions/{session_id}/resources` (python, typescript, ruby: `client.beta.sessions.resources.list()`; go, csharp: `client.Beta.Sessions.Resources.List()`; java, rust: `client.beta().sessions().resources().list()`; php: `$client->beta->sessions->resources->list()`; cli: `ant beta:sessions:resources list`). To remove a file, call `DELETE /v1/sessions/{session_id}/resources/{resource_id}` (python, typescript, ruby: `client.beta.sessions.resources.delete()`; go, csharp: `client.Beta.Sessions.Resources.Delete()`; java, rust: `client.beta().sessions().resources().delete()`; php: `$client->beta->sessions->resources->delete()`; cli: `ant beta:sessions:resources delete`) with the resource ID:

<CodeGroup>
  ```bash cURL
  curl --fail-with-body -sS "https://api.anthropic.com/v1/sessions/$SESSION_ID/resources" \
    -H "x-api-key: $ANTHROPIC_API_KEY" \
    -H "anthropic-version: 2026-10-21" \
    -H "anthropic-beta: managed-agents-2026-04-01"

  curl --fail-with-body -sS -X DELETE "https://api.anthropic.com/v1/sessions/$SESSION_ID/resources/$RESOURCE_ID" \
    -H "x-api-key: $ANTHROPIC_API_KEY" \
    -H "anthropic-version: 2026-10-21" \
    -H "anthropic-beta: managed-agents-2026-04-01"
  ```

  ```bash CLI
  ant beta:sessions:resources list --session-id "$SESSION_ID"

  ant beta:sessions:resources delete \
    --session-id "$SESSION_ID" \
    --resource-id "$RESOURCE_ID"
  ```

  ```python Python
  listed = client.beta.sessions.resources.list(session.id)
  for entry in listed.data:
      print(entry.id, entry.type)

  client.beta.sessions.resources.delete(resource.id, session_id=session.id)
  ```

  ```typescript TypeScript
  const listed = await client.beta.sessions.resources.list(session.id);
  for (const entry of listed.data) {
    if (entry.type !== "memory_store") {
      console.log(entry.id, entry.type);
    }
  }

  await client.beta.sessions.resources.delete(resource.id, {
    session_id: session.id
  });
  ```

  ```csharp C#
  var listed = await client.Beta.Sessions.Resources.List(session.ID);
  await foreach (var entry in listed.Paginate())
  {
      Console.WriteLine($"{entry.ID} {entry.Type.Raw()}");
  }

  await client.Beta.Sessions.Resources.Delete(resource.ID, new() { SessionID = session.ID });
  ```

  ```go Go
  listed, err := client.Beta.Sessions.Resources.List(ctx, session.ID, anthropic.BetaSessionResourceListParams{})
  if err != nil {
  	panic(err)
  }
  for _, entry := range listed.Data {
  	fmt.Println(entry.ID, entry.Type)
  }

  if _, err := client.Beta.Sessions.Resources.Delete(ctx, resource.ID, anthropic.BetaSessionResourceDeleteParams{
  	SessionID: session.ID,
  }); err != nil {
  	panic(err)
  }
  ```

  ```java Java
  var listed = client.beta().sessions().resources().list(session.id());
  for (var entry : listed.data()) {
      switch (entry.type().value()) {
          case FILE -> {
              var fileResource = entry.asFile();
              IO.println(fileResource.id() + " " + fileResource._type());
          }
          case GITHUB_REPOSITORY -> {
              var repoResource = entry.asGitHubRepository();
              IO.println(repoResource.id() + " " + repoResource._type());
          }
      }
  }

  client.beta().sessions().resources().delete(
      resource.id(),
      ResourceDeleteParams.builder()
          .sessionId(session.id())
          .build()
  );
  ```

  ```php PHP
  $listed = $client->beta->sessions->resources->list($session->id);
  foreach ($listed->data as $entry) {
      echo "{$entry->id} {$entry->type}\n";
  }

  $client->beta->sessions->resources->delete($resource->id, sessionID: $session->id);
  ```

  ```ruby Ruby
  listed = client.beta.sessions.resources.list(session.id)
  listed.data.each { puts "#{it.id} #{it.type}" }

  client.beta.sessions.resources.delete(resource.id, session_id: session.id)
  ```

  ```rust Rust
  let resources = client.beta().sessions().resources();
  let listed = resources.list(&session.id).await?;
  for entry in listed.data {
      println!("{} {}", entry.id().unwrap_or_default(), entry.kind());
  }

  let params = ResourceDeleteParams::builder()
      .session_id(&session.id)
      .resource_id(&resource.id)
      .build();
  resources.delete(params).await?;
  ```
</CodeGroup>

## Listing and downloading session files

Use the [Files API](https://platform.claude.com/docs/en/build-with-claude/files) to list files scoped to a session and download them. Files the agent writes to `/mnt/session/outputs/` appear in the list shortly after the agent finishes writing them, sometimes a few seconds after the session goes idle. If an output file you expect is missing, list again after a short delay; once it appears in the list, its upload is complete.

Filtering by `scope_id` (java: `scopeId`; php: `scopeID`; csharp, go: `ScopeID`) requires the `managed-agents-2026-04-01` beta header, so the list examples call `GET /v1/files` (python, typescript, ruby: `client.beta.files.list()`; go, csharp: `client.Beta.Files.List()`; java, rust: `client.beta().files().list()`; php: `$client->beta->files->list()`; cli: `ant beta:files list`) and pass that header explicitly.

<CodeGroup>
  ```bash cURL
  # List files associated with a session
  curl -fsSL "https://api.anthropic.com/v1/files?scope_id=sesn_abc123" \
    -H "x-api-key: $ANTHROPIC_API_KEY" \
    -H "anthropic-version: 2026-10-21" \
    -H "anthropic-beta: managed-agents-2026-04-01"

  # Download a file
  curl -fsSL "https://api.anthropic.com/v1/files/$FILE_ID/content" \
    -H "x-api-key: $ANTHROPIC_API_KEY" \
    -H "anthropic-version: 2026-10-21" \
    -o output.txt
  ```

  ```bash CLI
  # List files associated with a session
  ant beta:files list --scope-id sesn_abc123 --beta managed-agents-2026-04-01

  # Download a file
  ant files download --file-id "$FILE_ID" --output output.txt
  ```

  ```python Python
  # List files associated with a session
  files = client.beta.files.list(
      scope_id="sesn_abc123",
      betas=["managed-agents-2026-04-01"],
  )
  for file in files:
      print(file.id, file.filename)

  # Download a file
  content = client.files.download(files.data[0].id)
  content.write_to_file("output.txt")
  ```

  ```typescript TypeScript
  import { writeFile } from "node:fs/promises";

  // List files associated with a session
  const files = await client.beta.files.list({
    scope_id: "sesn_abc123",
    betas: ["managed-agents-2026-04-01"]
  });
  for (const file of files.data) {
    console.log(file.id, file.filename);
  }

  // Download a file
  const content = await client.files.download(files.data[0].id);
  await writeFile("output.txt", new Uint8Array(await content.arrayBuffer()));
  ```

  ```csharp C#
  // List files associated with a session
  var files = await client.Beta.Files.List(new()
  {
      ScopeID = "sesn_abc123",
      Betas = ["managed-agents-2026-04-01"],
  });

  // Download a file
  using var content = await client.Files.Download(files.Items[0].ID);
  await using var output = File.Create("output.txt");
  await (await content.ReadAsStream()).CopyToAsync(output);
  ```

  ```go Go
  // List files associated with a session
  files, err := client.Beta.Files.List(ctx, anthropic.BetaFileListParams{
  	ScopeID: anthropic.String("sesn_abc123"),
  	Betas:   []anthropic.AnthropicBeta{"managed-agents-2026-04-01"},
  })
  if err != nil {
  	panic(err)
  }

  // Download a file
  resp, err := client.Files.Download(ctx, files.Data[0].ID, anthropic.FileDownloadParams{})
  if err != nil {
  	panic(err)
  }
  defer resp.Body.Close()
  out, err := os.Create("output.txt")
  if err != nil {
  	panic(err)
  }
  defer out.Close()
  if _, err := io.Copy(out, resp.Body); err != nil {
  	panic(err)
  }
  ```

  ```java Java
  // List files associated with a session
  var files = client.beta().files().list(FileListParams.builder()
      .scopeId("sesn_abc123")
      .addBeta(AnthropicBeta.of("managed-agents-2026-04-01"))
      .build());

  // Download a file
  try (HttpResponse response = client.files().download(files.data().get(0).id())) {
      try (InputStream body = response.body()) {
          Files.copy(body, Path.of("output.txt"), StandardCopyOption.REPLACE_EXISTING);
      }
  }
  ```

  ```php PHP
  // List files associated with a session
  $files = $client->beta->files->list(
      scopeID: 'sesn_abc123',
      betas: ['managed-agents-2026-04-01'],
  );
  foreach ($files->getItems() as $file) {
      echo "{$file->id} {$file->filename}\n";
  }

  // Download a file
  $content = $client->files->download($files->getItems()[0]->id);
  file_put_contents('output.txt', $content);
  ```

  ```ruby Ruby
  # List files associated with a session
  files = client.beta.files.list(
    scope_id: "sesn_abc123",
    betas: ["managed-agents-2026-04-01"]
  )

  # Download a file
  content = client.files.download(files.data[0].id)
  File.binwrite("output.txt", content.read)
  ```

  ```rust Rust
  // List files associated with a session
  let params = FileListParams::new()
      .scope_id("sesn_abc123")
      .add_beta(AnthropicBeta::ManagedAgents2026_04_01);
  let files = client.beta().files().list(params).await?;
  for file in &files.data {
      println!("{} {}", file.id, file.filename);
  }

  // Download a file
  if let Some(file) = files.data.first() {
      let content = client.files().download(&file.id).await?;
      content.save_to("output.txt").await?;
  }
  ```
</CodeGroup>

## Supported file types

The agent can work with any file type, including:

* Source code (`.py`, `.js`, `.ts`, `.go`, `.rs`, and others)
* Data files (`.csv`, `.json`, `.xml`, `.yaml`)
* Documents (`.txt`, `.md`)
* Archives (`.zip`, `.tar.gz`) - the agent can extract these using bash
* Binary files - the agent can process these with appropriate tools

## File paths

<Note>
  Files mounted in the sandbox are read-only copies. The agent can read them but cannot modify the original uploaded file. To work with modified versions, the agent writes to new paths within the sandbox.
</Note>

* The path you specify is rooted under the session’s uploads directory: a `mount_path` (java, php: `mountPath`; csharp, go: `MountPath`) of `/data.csv` places the file at `/mnt/session/uploads/data.csv` in the sandbox.
* If you omit `mount_path` (java, php: `mountPath`; csharp, go: `MountPath`), the file is placed at `/mnt/session/uploads/<file_id>`.
* Parent directories are created automatically.
* Paths should be absolute (starting with `/`).
* Files the agent writes to `/mnt/session/outputs/` become available through the Files API, scoped to the session; see [Listing and downloading session files](https://platform.claude.com/docs/en/managed-agents/files#listing-and-downloading-session-files).
