---
title: Dreams
url: https://platform.claude.com/docs/en/managed-agents/dreams
description: Let Claude review past sessions to curate an agent's memory and surface new insights.
featureMetadata:
  status: research-preview
  betaHeader: managed-agents-2026-04-01, dreaming-2026-04-21
  zdr:
    eligibility: not-eligible
    note: Not eligible for ZDR, except for self-hosted Managed Agents under Legacy ZDR. Sessions are stateful resources; transcripts persist until you delete them.
  supportedModels:
    - claude-fable-5-2
    - claude-fable-5-1
    - claude-fable-5
    - claude-opus-5-6
    - claude-opus-5-5
    - claude-opus-5
    - claude-sonnet-5-6
    - claude-sonnet-5-5
    - claude-sonnet-5
    - claude-haiku-5-5
    - claude-opus-4-8
    - claude-opus-4-7
    - claude-sonnet-4-6
  supportedPlatforms:
    Claude API: research-preview
---

<Note>
  Dreams are in research preview.

  * [Request access](https://claude.com/form/claude-managed-agents)
</Note>

<Tip>
  Want more control over dreaming? The [Dreaming with a dynamic workflow](https://platform.claude.com/cookbook/managed-agents-cma-dreaming-with-a-dynamic-workflow) recipe in the Claude Cookbook shows how to build your own dream with prompts and models you choose. You decide when it runs, which transcripts it reads, and what it does with them.
</Tip>

Agents write to their [memory stores](https://platform.claude.com/docs/en/managed-agents/memory) as they work, but these writes are local and incremental: over many sessions a memory store accumulates duplicates, contradictions, and stale entries.

**Dreams** let Claude clean that up. A dream reads an existing memory store alongside past session transcripts, then produces a new, reorganized memory store: duplicates merged, stale or contradicted entries replaced with the latest value, and new insights surfaced.

The input store is never modified, so you can review the output and discard it if you don’t like the result.

## How it works

A **dream** is an asynchronous job that takes:

* a pre-existing **memory store:** the store Claude verifies, deduplicates, and reorganizes, and
* 1 to 100 **sessions:** past transcripts Claude mines for patterns and insights to fold into the output.

The dream produces another **output memory store**, separate from the input. The output store ID appears in the dream’s `outputs` (csharp, go: `Outputs`) array shortly after the dream starts `running`, once the workflow has cloned the input store; a `running` dream can briefly report an empty `outputs` (csharp, go: `Outputs`) array.

## Create a dream

<CodeGroup>
  ```bash cURL
  curl -s https://api.anthropic.com/v1/dreams \
    -H "x-api-key: $ANTHROPIC_API_KEY" \
    -H "anthropic-version: 2026-10-21" \
    -H "anthropic-beta: managed-agents-2026-04-01,dreaming-2026-04-21" \
    -H "content-type: application/json" \
    -d '{
      "inputs": [
        { "type": "memory_store", "memory_store_id": "'"$store_id"'" },
        { "type": "sessions", "session_ids": ["'"$session_a"'", "'"$session_b"'"] }
      ],
      "model": "claude-opus-5-6",
      "instructions": "Focus on coding-style preferences; ignore one-off debugging notes."
    }'
  ```

  ```bash CLI
  ant beta:dreams create <<YAML
  inputs:
    - type: memory_store
      memory_store_id: $store_id
    - type: sessions
      session_ids: [$session_a, $session_b]
  model: claude-opus-5-6
  instructions: Focus on coding-style preferences; ignore one-off debugging notes.
  YAML
  ```

  ```python Python
  dream = client.beta.dreams.create(
      inputs=[
          {"type": "memory_store", "memory_store_id": store_id},
          {"type": "sessions", "session_ids": [session_a, session_b]},
      ],
      model="claude-opus-5-6",
      instructions="Focus on coding-style preferences; ignore one-off debugging notes.",
  )
  print(dream.id)  # drm_01...
  ```

  ```typescript TypeScript
  let dream = await client.beta.dreams.create({
    inputs: [
      { type: "memory_store", memory_store_id: storeId },
      { type: "sessions", session_ids: [sessionA, sessionB] }
    ],
    model: "claude-opus-5-6",
    instructions: "Focus on coding-style preferences; ignore one-off debugging notes."
  });
  console.log(dream.id); // drm_01...
  ```

  ```csharp C#
  var dream = await client.Beta.Dreams.Create(new()
  {
      Inputs =
      [
          new BetaDreamMemoryStoreInput { MemoryStoreID = storeID },
          new BetaDreamSessionsInput { SessionIds = [sessionA, sessionB] },
      ],
      Model = "claude-opus-5-6",
      Instructions = "Focus on coding-style preferences; ignore one-off debugging notes.",
  });
  Console.WriteLine(dream.ID);  // drm_01...
  ```

  ```go Go
  dream, err := client.Beta.Dreams.New(ctx, anthropic.BetaDreamNewParams{
  	Inputs: []anthropic.BetaDreamInputUnionParam{
  		anthropic.BetaDreamInputParamOfMemoryStore(storeID),
  		anthropic.BetaDreamInputParamOfSessions([]string{sessionA, sessionB}),
  	},
  	Model: anthropic.BetaDreamNewParamsModelUnion{
  		OfString: anthropic.String("claude-opus-5-6"),
  	},
  	Instructions: anthropic.String("Focus on coding-style preferences; ignore one-off debugging notes."),
  })
  if err != nil {
  	panic(err)
  }
  fmt.Println(dream.ID) // drm_01...
  ```

  ```java Java
  var dream = client.beta().dreams().create(
      DreamCreateParams.builder()
          .addMemoryStoreInput(storeId)
          .addSessionsInput(List.of(sessionA, sessionB))
          .model("claude-opus-5-6")
          .instructions("Focus on coding-style preferences; ignore one-off debugging notes.")
          .build()
  );
  IO.println(dream.id());  // drm_01...
  ```

  ```php PHP
  $dream = $client->beta->dreams->create(
      inputs: [
          ['type' => 'memory_store', 'memory_store_id' => $storeId],
          ['type' => 'sessions', 'session_ids' => [$sessionA, $sessionB]],
      ],
      model: 'claude-opus-5-6',
      instructions: 'Focus on coding-style preferences; ignore one-off debugging notes.',
  );
  echo "{$dream->id}\n"; // drm_01...
  ```

  ```ruby Ruby
  dream = client.beta.dreams.create(
    inputs: [
      {type: "memory_store", memory_store_id: store_id},
      {type: "sessions", session_ids: [session_a, session_b]}
    ],
    model: "claude-opus-5-6",
    instructions: "Focus on coding-style preferences; ignore one-off debugging notes."
  )
  puts dream.id # drm_01...
  ```

  ```rust Rust
  let params = DreamCreateParams::builder()
      .add_input(BetaDreamInput::memory_store(store_id))
      .add_input(BetaDreamInput::sessions([session_a, session_b]))
      .model("claude-opus-5-6")
      .instructions("Focus on coding-style preferences; ignore one-off debugging notes.")
      .build();
  let mut dream = client.beta().dreams().create(params).await?;
  println!("{}", dream.id); // drm_01...
  ```
</CodeGroup>

Dreaming inputs include the pre-existing memory store and an array of sessions. The model you choose runs the dreaming pipeline. Only [select models](https://platform.claude.com/docs/en/managed-agents/dreams#feature-availability) are supported. You can optionally pass `instructions` (csharp, go: `Instructions`) to steer the dreaming process. See [Steer with instructions](https://platform.claude.com/docs/en/managed-agents/dreams#steer-with-instructions).

The response is the full `dream` resource with `status: "pending"`:

```json
{
  "type": "dream",
  "id": "drm_01AbCDefGhIjKlMnOpQrStUv",
  "status": "pending",
  "inputs": [
    { "type": "memory_store", "memory_store_id": "memstore_01Hx..." },
    { "type": "sessions", "session_ids": ["sesn_01...", "sesn_02..."] }
  ],
  "outputs": [],
  "model": { "id": "claude-opus-5-6" },
  "instructions": "Focus on coding-style preferences; ignore one-off debugging notes.",
  "session_id": null,
  "created_at": "2026-04-29T17:04:10Z",
  "ended_at": null,
  "archived_at": null,
  "usage": {
    "input_tokens": 0,
    "output_tokens": 0,
    "cache_read_input_tokens": 0,
    "cache_creation_input_tokens": 0
  },
  "error": null
}
```

<Tip>
  If you only have session transcripts and no existing store, [create an empty memory store](https://platform.claude.com/docs/en/managed-agents/memory#create-a-memory-store) first and pass it as the `memory_store` input.
</Tip>

### Steer with instructions

The optional `instructions` (csharp, go: `Instructions`) field steers what the dreaming pipeline synthesizes. It is applied throughout the pipeline: what to read closely, what to merge or drop, and how to structure the output store.

Use `instructions` (csharp, go: `Instructions`) for high-level synthesis guidance such as focus areas (“focus on coding-style preferences”), content to preserve unchanged, or output conventions you want applied across the store. The pipeline is a synthesis pass over the inputs, not an editor applied to the text of the store, so imperative directives that target specific lines (“change sentence X to Y,” “fix the count in section Z”) generally produce no change. To make targeted edits to individual memories, use the [Memory Stores API](https://platform.claude.com/docs/en/managed-agents/memory#view-and-edit-memories) on the output store directly.

## Track progress

Dreams run asynchronously and typically take minutes to a few hours, driven by the number of input transcripts. Poll the dream by ID to check status:

<CodeGroup>
  ```bash cURL
  curl -s "https://api.anthropic.com/v1/dreams/$dream_id" \
    -H "x-api-key: $ANTHROPIC_API_KEY" \
    -H "anthropic-version: 2026-10-21" \
    -H "anthropic-beta: managed-agents-2026-04-01,dreaming-2026-04-21"
  ```

  ```bash CLI
  ant beta:dreams retrieve --dream-id "$dream_id"
  ```

  ```python Python
  while dream.status in ("pending", "running"):
      time.sleep(10)
      dream = client.beta.dreams.retrieve(dream.id)
      print(f"status={dream.status} input_tokens={dream.usage.input_tokens}")
  ```

  ```typescript TypeScript
  while (dream.status === "pending" || dream.status === "running") {
    await new Promise((resolve) => setTimeout(resolve, 10_000));
    dream = await client.beta.dreams.retrieve(dream.id);
    console.log(`status=${dream.status} input_tokens=${dream.usage.input_tokens}`);
  }
  ```

  ```csharp C#
  while (dream.Status.Value() is BetaDreamStatus.Pending or BetaDreamStatus.Running)
  {
      await Task.Delay(TimeSpan.FromSeconds(10));
      dream = await client.Beta.Dreams.Retrieve(dream.ID);
      Console.WriteLine($"status={dream.Status.Raw()} input_tokens={dream.Usage.InputTokens}");
  }
  ```

  ```go Go
  for dream.Status == anthropic.BetaDreamStatusPending || dream.Status == anthropic.BetaDreamStatusRunning {
  	time.Sleep(10 * time.Second)
  	dream, err = client.Beta.Dreams.Get(ctx, dream.ID, anthropic.BetaDreamGetParams{})
  	if err != nil {
  		panic(err)
  	}
  	fmt.Printf("status=%s input_tokens=%d\n", dream.Status, dream.Usage.InputTokens)
  }
  ```

  ```java Java
  while (dream.status().equals(BetaDreamStatus.PENDING)
          || dream.status().equals(BetaDreamStatus.RUNNING)) {
      Thread.sleep(10_000);
      dream = client.beta().dreams().retrieve(dream.id());
      IO.println("status=" + dream.status() + " input_tokens=" + dream.usage().inputTokens());
  }
  ```

  ```php PHP
  while (in_array($dream->status, [BetaDreamStatus::PENDING->value, BetaDreamStatus::RUNNING->value], true)) {
      sleep(10);
      $dream = $client->beta->dreams->retrieve($dream->id);
      echo "status={$dream->status} input_tokens={$dream->usage->inputTokens}\n";
  }
  ```

  ```ruby Ruby
  while %i[pending running].include?(dream.status)
    sleep 10
    dream = client.beta.dreams.retrieve(dream.id)
    puts "status=#{dream.status} input_tokens=#{dream.usage.input_tokens}"
  end
  ```

  ```rust Rust
  while let BetaDreamStatus::Pending | BetaDreamStatus::Running = dream.status {
      tokio::time::sleep(Duration::from_secs(10)).await;
      dream = client.beta().dreams().retrieve(&dream.id).await?;
      println!(
          "status={} input_tokens={}",
          dream.status, dream.usage.input_tokens
      );
  }
  ```
</CodeGroup>

### Lifecycle

| `status` (csharp, go: `Status`) | Meaning |
| ----- | ----- |
| `pending` | Dream successfully created and queued. |
| `running` | The pipeline is processing. `usage` (csharp, go: `Usage`) updates as work progresses. |
| `completed` | Finished successfully. The `outputs` (csharp, go: `Outputs`) value is the new memory store. |
| `failed` | Dreaming run ended with an error. The output memory store is left as-is with whatever was written before failure. |
| `canceled` | Dreaming run canceled. The output memory store is left as-is. |

### Watch the pipeline run

Once a dream is `running`, its `session_id` (java: `sessionId`; php: `sessionID`; csharp, go: `SessionID`) field points at the underlying [session](https://platform.claude.com/docs/en/managed-agents/sessions) running the pipeline. You can stream that session’s [events](https://platform.claude.com/docs/en/managed-agents/events-and-streaming) to observe what the dream is reading and writing in real time. The session is archived (not deleted) when the dream reaches a terminal state, so the transcript remains available afterward.

## Use the output

When `status` (csharp, go: `Status`) reaches `completed`, the `memory_store` entry in `outputs` (csharp, go: `Outputs`) references a fully populated store. It’s an ordinary memory store in your workspace. Review it with the [Memory Stores API](https://platform.claude.com/docs/en/managed-agents/memory#view-and-edit-memories) or in the Claude Console, then either:

* **Use it:** attach it to future sessions as a `memory_store` resource in place of (or alongside) the input memory store, or
* **Discard it:** [delete the memory store](https://platform.claude.com/docs/en/api/beta/memory_stores/delete) or [archive the memory store](https://platform.claude.com/docs/en/api/beta/memory_stores/archive).

<CodeGroup>
  ```bash cURL
  # Retrieve the completed dream, then set output_store_id to the memory_store_id in its outputs
  curl -s https://api.anthropic.com/v1/sessions \
    -H "x-api-key: $ANTHROPIC_API_KEY" \
    -H "anthropic-version: 2026-10-21" \
    -H "anthropic-beta: managed-agents-2026-04-01" \
    -H "content-type: application/json" \
    -d '{
      "agent": "'"$agent_id"'",
      "environment_id": "'"$environment_id"'",
      "resources": [
        { "type": "memory_store", "memory_store_id": "'"$output_store_id"'" }
      ]
    }'
  ```

  ```bash CLI
  # Retrieve the completed dream, then set output_store_id to the memory_store_id in its outputs
  ant beta:sessions create <<YAML
  agent: $agent_id
  environment_id: $environment_id
  resources:
    - type: memory_store
      memory_store_id: $output_store_id
  YAML
  ```

  ```python Python
  # After the dream ends, the output holds the rebuilt memory store
  output_store_id = next(
      output.memory_store_id for output in dream.outputs if output.type == "memory_store"
  )

  session = client.beta.sessions.create(
      agent=agent_id,
      environment_id=environment_id,
      resources=[
          {"type": "memory_store", "memory_store_id": output_store_id},
      ],
  )
  ```

  ```typescript TypeScript
  // After the dream ends, the output holds the rebuilt memory store
  const output = dream.outputs.find((entry) => entry.type === "memory_store");
  const outputStoreId = output!.memory_store_id;

  await client.beta.sessions.create({
    agent: agentId,
    environment_id: environmentId,
    resources: [{ type: "memory_store", memory_store_id: outputStoreId }]
  });
  ```

  ```csharp C#
  var output = dream.Outputs.FirstOrDefault(entry => entry.Type.GetString() == "memory_store");
  if (output is { MemoryStoreID: var outputStoreID })
  {
      await client.Beta.Sessions.Create(new()
      {
          Agent = agentID,
          EnvironmentID = environmentID,
          Resources =
          [
              new BetaManagedAgentsMemoryStoreResourceParam { MemoryStoreID = outputStoreID },
          ],
      });
  }
  ```

  ```go Go
  for _, output := range dream.Outputs {
  	if output.Type != "memory_store" {
  		continue
  	}
  	outputStoreID := output.MemoryStoreID

  	session, err := client.Beta.Sessions.New(ctx, anthropic.BetaSessionNewParams{
  		Agent: anthropic.BetaSessionNewParamsAgentUnion{
  			OfString: anthropic.String(agentID),
  		},
  		EnvironmentID: environmentID,
  		Resources: []anthropic.BetaSessionNewParamsResourceUnion{{
  			OfMemoryStore: &anthropic.BetaManagedAgentsMemoryStoreResourceParam{
  				MemoryStoreID: outputStoreID,
  			},
  		}},
  	})
  	if err != nil {
  		panic(err)
  	}
  	fmt.Println(session.ID)
  	break
  }
  ```

  ```java Java
  var output = dream.outputs().stream()
      .filter(entry -> entry._type().equals(JsonValue.from("memory_store")))
      .findFirst();
  if (output.isPresent()) {
      var outputStoreId = output.get().memoryStoreId();

      var session = client.beta().sessions().create(
          SessionCreateParams.builder()
              .agent(agentId)
              .environmentId(environmentId)
              .addMemoryStoreResource(outputStoreId)
              .build()
      );
  }
  ```

  ```php PHP
  $matches = array_filter($dream->outputs, fn($output) => $output->type === 'memory_store');
  $output = $matches ? reset($matches) : null;
  if ($output !== null) {
      $session = $client->beta->sessions->create(
          agent: $agentId,
          environmentID: $environmentId,
          resources: [
              ['type' => 'memory_store', 'memory_store_id' => $output->memoryStoreID],
          ],
      );
  }
  ```

  ```ruby Ruby
  output = dream.outputs.find { it.type == :memory_store }
  if output
    client.beta.sessions.create(
      agent: agent_id,
      environment_id: environment_id,
      resources: [
        {type: "memory_store", memory_store_id: output.memory_store_id}
      ]
    )
  end
  ```

  ```rust Rust
  // After the dream ends, the output holds the rebuilt memory store
  let output_store_id = dream
      .outputs
      .iter()
      .find_map(|output| match output {
          BetaDreamOutput::MemoryStore(store) => Some(&store.memory_store_id),
          _ => None,
      })
      .expect("the dream has a memory store");

  let resource = BetaManagedAgentsSessionResourceParams::memory_store(output_store_id);
  let params = SessionCreateParams::builder()
      .agent(agent_id)
      .environment_id(environment_id)
      .add_resource(resource)
      .build();
  let session = client.beta().sessions().create(params).await?;
  ```
</CodeGroup>

The dream itself never deletes or modifies its inputs. On `failed` or `canceled` the output store persists with partial contents so you can inspect what was produced before stopping; clean it up through the Memory Stores API if you don’t need it.

<Warning>
  While a dream is `pending` or `running`, the 400 guard applies to archiving the dream itself, not its stores. Archiving or deleting an *input* memory store mid-run (or deleting an input session) will cause the dream to fail with `input_memory_store_unavailable` or `input_session_unavailable`.
</Warning>

## Cancel a dream

Cancel moves a `pending` or `running` dream to `canceled` immediately. Canceling an already-`canceled` dream is an idempotent no-op; canceling a `completed` or `failed` dream returns 400.

<Note>
  After cancellation, the dream’s `usage` (csharp, go: `Usage`) fields might continue to update for a few seconds while in-flight work winds down. Poll the dream until `usage` (csharp, go: `Usage`) stabilizes if you need the final count.
</Note>

<CodeGroup>
  ```bash cURL
  curl -s -X POST "https://api.anthropic.com/v1/dreams/$dream_id/cancel" \
    -H "x-api-key: $ANTHROPIC_API_KEY" \
    -H "anthropic-version: 2026-10-21" \
    -H "anthropic-beta: managed-agents-2026-04-01,dreaming-2026-04-21"
  ```

  ```bash CLI
  ant beta:dreams cancel --dream-id "$dream_id"
  ```

  ```python Python
  client.beta.dreams.cancel(dream.id)
  ```

  ```typescript TypeScript
  await client.beta.dreams.cancel(dream.id);
  ```

  ```csharp C#
  await client.Beta.Dreams.Cancel(dream.ID);
  ```

  ```go Go
  dream, err = client.Beta.Dreams.Cancel(ctx, dream.ID, anthropic.BetaDreamCancelParams{})
  if err != nil {
  	panic(err)
  }
  ```

  ```java Java
  client.beta().dreams().cancel(dream.id());
  ```

  ```php PHP
  $client->beta->dreams->cancel($dream->id);
  ```

  ```ruby Ruby
  client.beta.dreams.cancel(dream.id)
  ```

  ```rust Rust
  client.beta().dreams().cancel(&dream.id).await?;
  ```
</CodeGroup>

## Archive a dream

Archive sets `archived_at` (java, php: `archivedAt`; csharp, go: `ArchivedAt`) on a dream that has reached a terminal state (`completed`, `failed`, or `canceled`); `status` (csharp, go: `Status`) is left unchanged. Archived dreams are excluded from default list responses but remain readable by ID. Archiving an already-archived dream is an idempotent no-op. Archiving a `pending` or `running` dream returns 400; cancel it first. There is no unarchive.

<CodeGroup>
  ```bash cURL
  curl -s -X POST "https://api.anthropic.com/v1/dreams/$dream_id/archive" \
    -H "x-api-key: $ANTHROPIC_API_KEY" \
    -H "anthropic-version: 2026-10-21" \
    -H "anthropic-beta: managed-agents-2026-04-01,dreaming-2026-04-21"
  ```

  ```bash CLI
  ant beta:dreams archive --dream-id "$dream_id"
  ```

  ```python Python
  client.beta.dreams.archive(dream.id)
  ```

  ```typescript TypeScript
  await client.beta.dreams.archive(dream.id);
  ```

  ```csharp C#
  await client.Beta.Dreams.Archive(dream.ID);
  ```

  ```go Go
  dream, err = client.Beta.Dreams.Archive(ctx, dream.ID, anthropic.BetaDreamArchiveParams{})
  if err != nil {
  	panic(err)
  }
  ```

  ```java Java
  client.beta().dreams().archive(dream.id());
  ```

  ```php PHP
  $client->beta->dreams->archive($dream->id);
  ```

  ```ruby Ruby
  client.beta.dreams.archive(dream.id)
  ```

  ```rust Rust
  client.beta().dreams().archive(&dream.id).await?;
  ```
</CodeGroup>

Archiving a dream does not touch its output memory store; manage that separately through the [Memory Stores API](https://platform.claude.com/docs/en/managed-agents/memory#view-and-edit-memories).

## List dreams

Returns all non-archived dreams in the workspace, newest first. Use `limit` (csharp, go: `Limit`) (default 20, max 100) and the `page` (csharp, go: `Page`) cursor to paginate. Set `include_archived` (java, php: `includeArchived`; csharp, go: `IncludeArchived`) to `true` to include archived dreams.

<CodeGroup>
  ```bash cURL
  curl -s "https://api.anthropic.com/v1/dreams?limit=20" \
    -H "x-api-key: $ANTHROPIC_API_KEY" \
    -H "anthropic-version: 2026-10-21" \
    -H "anthropic-beta: managed-agents-2026-04-01,dreaming-2026-04-21"
  ```

  ```bash CLI
  ant beta:dreams list --limit 20
  ```

  ```python Python
  for listed_dream in client.beta.dreams.list(limit=20):
      print(listed_dream.id, listed_dream.status)
  ```

  ```typescript TypeScript
  for await (const listedDream of client.beta.dreams.list({ limit: 20 })) {
    console.log(listedDream.id, listedDream.status);
  }
  ```

  ```csharp C#
  var page = await client.Beta.Dreams.List(new() { Limit = 20 });
  await foreach (var listed in page.Paginate())
  {
      Console.WriteLine($"{listed.ID} {listed.Status.Raw()}");
  }
  ```

  ```go Go
  dreams := client.Beta.Dreams.ListAutoPaging(ctx, anthropic.BetaDreamListParams{
  	Limit: anthropic.Int(20),
  })
  for dreams.Next() {
  	listed := dreams.Current()
  	fmt.Println(listed.ID, listed.Status)
  }
  if err := dreams.Err(); err != nil {
  	panic(err)
  }
  ```

  ```java Java
  for (var listedDream : client.beta().dreams().list(
      DreamListParams.builder()
          .limit(20)
          .build()
  ).autoPager()) {
      IO.println(listedDream.id() + " " + listedDream.status());
  }
  ```

  ```php PHP
  foreach ($client->beta->dreams->list(limit: 20)->pagingEachItem() as $dream) {
      echo "{$dream->id} {$dream->status}\n";
  }
  ```

  ```ruby Ruby
  client.beta.dreams.list(limit: 20).auto_paging_each do
    puts "#{it.id} #{it.status}"
  end
  ```

  ```rust Rust
  let params = DreamListParams::new().limit(20);
  let mut dreams = client.beta().dreams().list(params).auto_pager();
  while let Some(dream) = dreams.try_next().await? {
      println!("{} {}", dream.id, dream.status);
  }
  ```
</CodeGroup>

## Errors

A non-exhaustive list of possible dreaming errors follows.

| `error.type` | When |
| ----- | ----- |
| `timeout` | The pipeline exceeded its runtime budget. |
| `internal_error` | Unclassified pipeline failure. |
| `memory_store_org_limit_exceeded` | Your organization hit its memory-store cap while the pipeline was provisioning working storage. |
| `input_memory_store_too_large` | The input memory store exceeds the pipeline’s size limit. |
| `input_memory_store_unavailable` | The input memory store was archived or deleted after the dream was created. |
| `input_session_unavailable` | An input session was deleted after the dream was created. |

## Billing

Dreams are billed at standard API token rates for the model you select; `usage` (csharp, go: `Usage`) on the resource reports the exact totals. Cost scales roughly linearly with the number and length of input sessions. Start with a small batch of sessions and scale up once you’re satisfied with the curation quality.

## Limits

Default rate limits apply to dream creation while this feature is in research preview. [Contact support](https://support.claude.com) if you need higher limits.

## Availability

Dreams are in research preview on select models.

### API support

#### Claude API

| API | Status | Models |
| ----- | ----- | ----- |
| [Managed Agents](https://platform.claude.com/docs/en/managed-agents/overview) | Research preview | [Claude Fable 5.2](https://platform.claude.com/docs/en/models/fable-5-2/overview), [Claude Fable 5.1](https://platform.claude.com/docs/en/models/fable-5-1/overview), [Claude Fable 5](https://platform.claude.com/docs/en/models/fable-5/overview), [Claude Opus 5.6](https://platform.claude.com/docs/en/models/opus-5-6/overview), [Claude Opus 5.5](https://platform.claude.com/docs/en/models/opus-5-5/overview), [Claude Opus 5](https://platform.claude.com/docs/en/models/opus-5/overview), [Claude Opus 4.8](https://platform.claude.com/docs/en/models/opus-4-8/overview), [Claude Opus 4.7](https://platform.claude.com/docs/en/models/opus-4-7/overview), [Claude Sonnet 5.6](https://platform.claude.com/docs/en/models/sonnet-5-6/overview), [Claude Sonnet 5.5](https://platform.claude.com/docs/en/models/sonnet-5-5/overview), [Claude Sonnet 5](https://platform.claude.com/docs/en/models/sonnet-5/overview), [Claude Sonnet 4.6](https://platform.claude.com/docs/en/models/sonnet-4-6/overview), [Claude Haiku 5.5](https://platform.claude.com/docs/en/models/haiku-5-5/overview) |

### Required beta headers

[Beta headers overview](https://platform.claude.com/docs/en/api/beta-headers)

Beta headers allow you to access experimental features and new model capabilities before they become part of the standard API.

* `managed-agents-2026-04-01`
* `dreaming-2026-04-21`

Dream endpoints require the `dreaming-2026-04-21` beta header. The `managed-agents-2026-04-01` header on its own doesn’t grant access to dreams. Session calls use `managed-agents-2026-04-01`, and memory store calls use `agent-memory-2026-07-22`. The SDK sets the right header on each call.

### Data handling

[Data handling overview](https://platform.claude.com/docs/en/manage-claude/api-and-data-retention#feature-eligibility)

| Item | Zero data retention | HIPAA |
| ----- | ----- | ----- |
| Status | Not eligible | Not eligible |
| Details | Not eligible for ZDR, except for self-hosted Managed Agents under Legacy ZDR. Sessions are stateful resources; transcripts persist until you delete them. [Learn more](https://platform.claude.com/docs/en/managed-agents/self-hosted-data-and-access#how-long-data-is-kept) | Not eligible for HIPAA. Applies to all Managed Agents sub-features. |

Applicable endpoints:

* `/v1/agents`
* `/v1/sessions`
* `/v1/environments`