---
title: Using agent memory
url: https://platform.claude.com/docs/en/managed-agents/memory
description: Give your agents persistent memory that survives across sessions using memory stores.
featureMetadata:
  status: beta
  zdr:
    eligibility: not-eligible
    note: Not eligible for ZDR, except for self-hosted Managed Agents under Legacy ZDR. Sessions are stateful resources; transcripts persist until you delete them.
  supportedModels:
    - claude-fable-5-2
    - claude-mythos-5-2
    - claude-fable-5-1
    - claude-mythos-5-1
    - claude-fable-5
    - claude-mythos-5
    - claude-mythos-preview
    - claude-opus-5-6
    - claude-opus-5-5
    - claude-opus-5
    - claude-sonnet-5-6
    - claude-sonnet-5-5
    - claude-sonnet-5
    - claude-haiku-5-5
    - claude-haiku-4-5-20251001
    - claude-opus-4-8
    - claude-opus-4-7
    - claude-opus-4-6
    - claude-sonnet-4-6
    - claude-opus-4-5-20251101
  supportedPlatforms:
    Claude API:
      availability: beta
      note: Sending `managed-agents-2026-04-01` together with `agent-memory-2026-07-22` on a memory store call returns a 400 error.
    Amazon Bedrock:
      availability: beta
      note: On Amazon Bedrock, memory store requests use the `managed-agents-2026-04-01` beta header, not `agent-memory-2026-07-22`. The agent reaches a store through memory tools that the service runs, not through a directory mounted in the sandbox. To set this up, follow AWS's documentation.
    Claude Platform on AWS:
      availability: beta
      note: On Claude Platform on AWS, sessions on self-hosted environments can't attach memory stores. Sending `managed-agents-2026-04-01` together with `agent-memory-2026-07-22` on a memory store call returns a 400 error.
    Claude Models on Google Cloud (Anthropic managed):
      availability: beta
      note: On Claude Models on Google Cloud (Anthropic managed), memory stores aren't supported for sessions on self-hosted environments. Sending `managed-agents-2026-04-01` together with `agent-memory-2026-07-22` on a memory store call returns a 400 error.
---

Each Managed Agents session starts with a fresh context by default. When a session ends, any state the agent built up is gone. Memory stores let the agent carry information across sessions: user preferences, project conventions, prior mistakes, and domain context.

<Note>
  Don’t combine `agent-memory-2026-07-22` with `managed-agents-2026-04-01` on a memory store request: sending both returns a `400` error. If your code sets beta headers explicitly, replace `managed-agents-2026-04-01` with `agent-memory-2026-07-22` on memory store calls rather than adding a second beta. Session endpoints, including attaching a memory store to a session, use `managed-agents-2026-04-01`. On Amazon Bedrock, memory store requests use `managed-agents-2026-04-01` too. Don’t send `agent-memory-2026-07-22` there.

  `GET /v1/memory_stores/{memory_store_id}/memories` behaves the same under either header: results come back in a stable, server-defined order, and `path_prefix` and `depth` apply the same way.
</Note>

## Overview

A **memory store** is a workspace-scoped collection of text documents optimized for Claude. When you attach a store to a session, it is mounted as a directory inside the session’s sandbox. The agent reads and writes it with the same file tools it uses for the rest of the filesystem, and a note describing each mount is automatically added to the system prompt, telling the agent where to look. The [agent toolset](https://platform.claude.com/docs/en/managed-agents/tools) is required for these interactions; make sure to enable it during [agent creation](https://platform.claude.com/docs/en/managed-agents/agent-setup). On [self-hosted sandboxes](https://platform.claude.com/docs/en/managed-agents/self-hosted-sandboxes-memory), that directory is not a live mount. Instead, your environment worker downloads each attached store into your sandbox before the agent’s tools run and keeps that copy in sync with the store.

Each **memory** in a store is addressed by a path and can be read and edited directly through the API or the Claude Console, allowing for tuning, importing, and exporting.

Every change to a memory creates an immutable **memory version**, giving you an audit trail and point-in-time recovery for everything the agent writes.

## Create a memory store

Give the store a `name` (csharp, go: `Name`) and a `description` (csharp, go: `Description`). The description is passed to the agent, telling it what the store contains.

<CodeGroup defaultLanguage="CLI">
  ```bash cURL
  curl -s https://api.anthropic.com/v1/memory_stores \
    -H "x-api-key: $ANTHROPIC_API_KEY" \
    -H "anthropic-version: 2026-10-21" \
    -H "anthropic-beta: agent-memory-2026-07-22" \
    -H "content-type: application/json" \
    -d '{
      "name": "User Preferences",
      "description": "Per-user preferences and project context."
    }'
  ```

  <CodeGroupItem>
    ```bash CLI
    ant apply memory_store.yaml
    ```

    <File filename="memory_store.yaml">
      ```yaml
      # yaml-language-server: $schema=https://platform.claude.com/schemas/ant/beta/memory_store.json
      name: User Preferences
      description: Per-user preferences and project context.
      ```
    </File>
  </CodeGroupItem>

  ```python Python
  store = client.beta.memory_stores.create(
      name="User Preferences",
      description="Per-user preferences and project context.",
  )
  print(store.id)  # memstore_01Hx...
  ```

  ```typescript TypeScript
  const store = await client.beta.memoryStores.create({
    name: "User Preferences",
    description: "Per-user preferences and project context."
  });
  console.log(store.id); // memstore_01Hx...
  ```

  ```csharp C#
  var store = await client.Beta.MemoryStores.Create(new()
  {
      Name = "User Preferences",
      Description = "Per-user preferences and project context.",
  });
  Console.WriteLine(store.ID);  // memstore_01Hx...
  ```

  ```go Go
  store, err := client.Beta.MemoryStores.New(ctx, anthropic.BetaMemoryStoreNewParams{
  	Name:        "User Preferences",
  	Description: anthropic.String("Per-user preferences and project context."),
  })
  if err != nil {
  	panic(err)
  }
  fmt.Println(store.ID) // memstore_01Hx...
  ```

  ```java Java
  var store = client.beta().memoryStores().create(
      MemoryStoreCreateParams.builder()
          .name("User Preferences")
          .description("Per-user preferences and project context.")
          .build()
  );
  IO.println(store.id());  // memstore_01Hx...
  ```

  ```php PHP
  use Anthropic\Client;

  $client = new Client();

  $store = $client->beta->memoryStores->create(
      name: 'User Preferences',
      description: 'Per-user preferences and project context.',
  );
  echo "{$store->id}\n"; // memstore_01Hx...
  ```

  ```ruby Ruby
  require "anthropic"

  client = Anthropic::Client.new

  store = client.beta.memory_stores.create(
    name: "User Preferences",
    description: "Per-user preferences and project context."
  )
  puts store.id # memstore_01Hx...
  ```

  ```rust Rust
  let params = MemoryStoreCreateParams::new("User Preferences")
      .description("Per-user preferences and project context.");
  let store = client.beta().memory_stores().create(params).await?;
  println!("{}", store.id); // memstore_01Hx...
  ```

  ```hcl Terraform
  resource "anthropic_beta_memory_store" "user_preferences" {
    name        = "User Preferences"
    description = "Per-user preferences and project context."
  }
  ```
</CodeGroup>

The memory store `id` (csharp, go: `ID`) (`memstore_...`) is what you pass when attaching the store to a session.

### Seed it with content (optional)

Pre-load a store with reference material before any agent runs:

<CodeGroup>
  ```bash cURL
  curl -s "https://api.anthropic.com/v1/memory_stores/$store_id/memories" \
    -H "x-api-key: $ANTHROPIC_API_KEY" \
    -H "anthropic-version: 2026-10-21" \
    -H "anthropic-beta: agent-memory-2026-07-22" \
    -H "content-type: application/json" \
    -d '{
      "path": "/formatting_standards.md",
      "content": "All reports use GAAP formatting. Dates are ISO-8601..."
    }'
  ```

  ```bash CLI
  ant beta:memory-stores:memories create \
    --memory-store-id "$store_id" \
    --path "/formatting_standards.md" \
    --content "All reports use GAAP formatting. Dates are ISO-8601..."
  ```

  ```python Python
  client.beta.memory_stores.memories.create(
      store.id,
      path="/formatting_standards.md",
      content="All reports use GAAP formatting. Dates are ISO-8601...",
  )
  ```

  ```typescript TypeScript
  await client.beta.memoryStores.memories.create(store.id, {
    path: "/formatting_standards.md",
    content: "All reports use GAAP formatting. Dates are ISO-8601..."
  });
  ```

  ```csharp C#
  await client.Beta.MemoryStores.Memories.Create(store.ID, new()
  {
      Path = "/formatting_standards.md",
      Content = "All reports use GAAP formatting. Dates are ISO-8601...",
  });
  ```

  ```go Go
  _, err = client.Beta.MemoryStores.Memories.New(ctx, store.ID, anthropic.BetaMemoryStoreMemoryNewParams{
  	Path:    "/formatting_standards.md",
  	Content: anthropic.String("All reports use GAAP formatting. Dates are ISO-8601..."),
  })
  if err != nil {
  	panic(err)
  }
  ```

  ```java Java
  client.beta().memoryStores().memories().create(
      store.id(),
      MemoryCreateParams.builder()
          .path("/formatting_standards.md")
          .content("All reports use GAAP formatting. Dates are ISO-8601...")
          .build()
  );
  ```

  ```php PHP
  $client->beta->memoryStores->memories->create(
      $store->id,
      path: '/formatting_standards.md',
      content: 'All reports use GAAP formatting. Dates are ISO-8601...',
  );
  ```

  ```ruby Ruby
  client.beta.memory_stores.memories.create(
    store.id,
    path: "/formatting_standards.md",
    content: "All reports use GAAP formatting. Dates are ISO-8601..."
  )
  ```

  ```rust Rust
  let memories = client.beta().memory_stores().memories();
  let params = MemoryCreateParams::builder()
      .memory_store_id(&store.id)
      .path("/formatting_standards.md")
      .content("All reports use GAAP formatting. Dates are ISO-8601...")
      .build();
  memories.create(params).await?;
  ```

  ```hcl Terraform
  resource "anthropic_beta_memory" "formatting_standards" {
    memory_store_id = anthropic_beta_memory_store.user_preferences.id
    path            = "/formatting_standards.md"
    content         = "All reports use GAAP formatting. Dates are ISO-8601..."

    # Agents edit memories during sessions; keep their changes.
    lifecycle {
      ignore_changes = [content]
    }
  }
  ```
</CodeGroup>

<Tip>
  Individual memories within the store are capped at 100 kB (\~25k tokens). A store holds a maximum of 10,000 memories. Structure memory as many small focused files, not a few large ones.
</Tip>

## Attach a memory store to a session

Memory stores are attached in the session’s `resources` (csharp, go: `Resources`) array when the [session is created](https://platform.claude.com/docs/en/managed-agents/sessions#creating-a-session). Unlike file resources, memory stores can only be attached at session creation time; adding or removing one from a running session is not supported. You attach memory stores the same way for sessions on cloud and [self-hosted environments](https://platform.claude.com/docs/en/managed-agents/self-hosted-sandboxes-memory); self-hosted environments accept only `memory_store` resources.

Optionally include `instructions` (csharp, go: `Instructions`) to provide session-specific guidance for how the agent should use this store. It is shown to the agent alongside the store’s `name` (csharp, go: `Name`) and `description` (csharp, go: `Description`), and is capped at 4,096 characters.

You can configure `access` (csharp, go: `Access`) as well. It defaults to `read_write` (shown explicitly in the following example), but `read_only` is also supported.

<CodeGroup>
  ```bash cURL
  curl -s https://api.anthropic.com/v1/sessions \
    -H "x-api-key: $ANTHROPIC_API_KEY" \
    -H "anthropic-version: 2026-10-21" \
    -H "anthropic-beta: managed-agents-2026-04-01" \
    -H "content-type: application/json" \
    -d '{
      "agent": "'"$agent_id"'",
      "environment_id": "'"$environment_id"'",
      "resources": [
        {
          "type": "memory_store",
          "memory_store_id": "'"$store_id"'",
          "access": "read_write",
          "instructions": "User preferences and project context. Check before starting any task."
        }
      ]
    }'
  ```

  ```bash CLI
  ant beta:sessions create <<YAML
  agent: $agent_id
  environment_id: $environment_id
  resources:
    - type: memory_store
      memory_store_id: $store_id
      access: read_write
      instructions: User preferences and project context. Check before starting any task.
  YAML
  ```

  ```python Python
  session = client.beta.sessions.create(
      agent=agent.id,
      environment_id=environment.id,
      resources=[
          {
              "type": "memory_store",
              "memory_store_id": store.id,
              "access": "read_write",
              "instructions": "User preferences and project context. Check before starting any task.",
          }
      ],
  )
  ```

  ```typescript TypeScript
  const session = await client.beta.sessions.create({
    agent: agent.id,
    environment_id: environment.id,
    resources: [
      {
        type: "memory_store",
        memory_store_id: store.id,
        access: "read_write",
        instructions: "User preferences and project context. Check before starting any task."
      }
    ]
  });
  ```

  ```csharp C#
  var session = await client.Beta.Sessions.Create(new()
  {
      Agent = agent.ID,
      EnvironmentID = environment.ID,
      Resources =
      [
          new BetaManagedAgentsMemoryStoreResourceParam
          {
              MemoryStoreID = store.ID,
              Access = "read_write",
              Instructions = "User preferences and project context. Check before starting any task.",
          },
      ],
  });
  ```

  ```go Go
  session, err := client.Beta.Sessions.New(ctx, anthropic.BetaSessionNewParams{
  	Agent: anthropic.BetaSessionNewParamsAgentUnion{
  		OfString: anthropic.String(agent.ID),
  	},
  	EnvironmentID: environment.ID,
  	Resources: []anthropic.BetaSessionNewParamsResourceUnion{{
  		OfMemoryStore: &anthropic.BetaManagedAgentsMemoryStoreResourceParam{
  			MemoryStoreID: store.ID,
  			Access:        anthropic.BetaManagedAgentsMemoryStoreResourceParamAccessReadWrite,
  			Instructions:  anthropic.String("User preferences and project context. Check before starting any task."),
  		},
  	}},
  })
  if err != nil {
  	panic(err)
  }
  ```

  ```java Java
  var session = client.beta().sessions().create(
      SessionCreateParams.builder()
          .agent(agent.id())
          .environmentId(environment.id())
          .addResource(
              BetaManagedAgentsMemoryStoreResourceParam.builder()
                  .memoryStoreId(store.id())
                  .access(BetaManagedAgentsMemoryStoreResourceParam.Access.READ_WRITE)
                  .instructions("User preferences and project context. Check before starting any task.")
                  .build()
          )
          .build()
  );
  ```

  ```php PHP
  $session = $client->beta->sessions->create(
      agent: $agent->id,
      environmentID: $environment->id,
      resources: [
          [
              'type' => 'memory_store',
              'memory_store_id' => $store->id,
              'access' => 'read_write',
              'instructions' => 'User preferences and project context. Check before starting any task.',
          ],
      ],
  );
  ```

  ```ruby Ruby
  session = client.beta.sessions.create(
    agent: agent.id,
    environment_id: environment.id,
    resources: [
      {
        type: "memory_store",
        memory_store_id: store.id,
        access: "read_write",
        instructions: "User preferences and project context. Check before starting any task."
      }
    ]
  )
  ```

  ```rust Rust
  let resource = BetaManagedAgentsMemoryStoreResourceParam::new(&store.id)
      .access(BetaManagedAgentsMountMode::ReadWrite)
      .instructions("User preferences and project context. Check before starting any task.");
  let params = SessionCreateParams::builder()
      .agent(&agent.id)
      .environment_id(&environment.id)
      .add_resource(resource)
      .build();
  let session = client.beta().sessions().create(params).await?;
  ```
</CodeGroup>

<Warning>
  Memory stores attach with `read_write` access by default. If the agent processes untrusted input (user-supplied prompts, fetched web content, or third-party tool output), a successful prompt injection could write malicious content into the store. Later sessions then read that content as trusted memory. Use `read_only` for reference material, shared lookups, and any store the agent does not need to modify.
</Warning>

A maximum of **8 memory stores** is supported for each session. Attach multiple stores when different parts of memory have different owners or access rules. Common reasons:

* **Shared reference material:** one read-only store attached to many sessions (standards, conventions, domain knowledge), kept separate from each session’s own read-write store
* **Mapping to your product’s structure:** one store for each end user, team, or project, while sharing a single agent configuration
* **Different lifecycles:** a store that outlives any single session, or one you want to archive on its own schedule

### How the agent accesses memory

Each attached store is mounted inside the session’s sandbox as a directory under `/mnt/memory/`. The directory name is the store’s display name sanitized to a filesystem-safe slug (lowercased, with each non-alphanumeric run replaced by a single hyphen), so a store named “Demo Memory” mounts at `/mnt/memory/demo-memory/`. The exact path is returned in the `mount_path` (java, php: `mountPath`; csharp, go: `MountPath`) field on the session’s memory-store resource; read it from there rather than constructing it yourself. The agent reads and writes the store with the standard [agent toolset](https://platform.claude.com/docs/en/managed-agents/tools). Writes under the mount path are persisted back to the store and stay in sync across sessions that share it; writes to any other path under `/mnt/memory/` fail, because the sandbox mounts that parent directory read-only. A short description of each mount (display name, mount path, access mode, store `description` (csharp, go: `Description`), and any `instructions` (csharp, go: `Instructions`)) is automatically added to the system prompt.

`access` (csharp, go: `Access`) is enforced at the filesystem level: a `read_only` mount rejects writes, whereas writes to a `read_write` mount produce [memory versions](https://platform.claude.com/docs/en/managed-agents/memory#audit-memory-changes) attributed to the session.

<Note>
  On self-hosted sandboxes, each store’s directory is a local copy that the worker syncs with the store, not a live mount. A change reaches the store, and other sessions, only at a sync. See [How the worker handles memory](https://platform.claude.com/docs/en/managed-agents/self-hosted-sandboxes-memory#how-the-worker-handles-memory) and [Read-only stores and conflicts](https://platform.claude.com/docs/en/managed-agents/self-hosted-sandboxes-memory#read-only-stores-and-conflicts).
</Note>

The agent’s reads and writes appear in the [event stream](https://platform.claude.com/docs/en/managed-agents/events-and-streaming) as ordinary `agent.tool_use` and `agent.tool_result` events for whichever tool touched the mount.

## View and edit memories

Memory stores can be managed directly through the API. Use this for building review workflows, correcting bad memories, or seeding stores before any session runs.

### List memories

List the memories in a store. Results are returned in a stable, server-defined order.

* `path_prefix` scopes the list to one directory. It must end with `/` and matches whole path segments, so `path_prefix=/notes/` returns `/notes/todo.md` but not `/notes-archive/todo.md`.
* `depth` controls how deep the list goes below `path_prefix`: omit it (or pass `0`) to list the whole subtree, or pass `1` to list only the immediate children. Other values return a `400` error.

<CodeGroup>
  ```bash cURL
  curl -s "https://api.anthropic.com/v1/memory_stores/$store_id/memories?path_prefix=/" \
    -H "x-api-key: $ANTHROPIC_API_KEY" \
    -H "anthropic-version: 2026-10-21" \
    -H "anthropic-beta: agent-memory-2026-07-22"
  ```

  ```bash CLI
  ant beta:memory-stores:memories list \
    --memory-store-id "$store_id" \
    --path-prefix "/"
  ```

  ```python Python
  page = client.beta.memory_stores.memories.list(
      store.id,
      path_prefix="/",
  )
  for item in page.data:
      print(item.type, item.path)
  ```

  ```typescript TypeScript
  const page = await client.beta.memoryStores.memories.list(store.id, {
    path_prefix: "/"
  });
  for (const item of page.data) {
    console.log(item.type, item.path);
  }
  ```

  ```csharp C#
  var page = await client.Beta.MemoryStores.Memories.List(store.ID, new()
  {
      PathPrefix = "/",
  });
  await foreach (var item in page.Paginate())
  {
      var line = item.Match(
          memoryItem => $"memory  {memoryItem.Path}",
          prefixItem => $"memory_prefix  {prefixItem.Path}");
      Console.WriteLine(line);
  }
  ```

  ```go Go
  page, err := client.Beta.MemoryStores.Memories.List(ctx, store.ID, anthropic.BetaMemoryStoreMemoryListParams{
  	PathPrefix: anthropic.String("/"),
  })
  if err != nil {
  	panic(err)
  }
  for _, item := range page.Data {
  	fmt.Println(item.Type, item.Path)
  }
  ```

  ```java Java
  var page = client.beta().memoryStores().memories().list(
      store.id(),
      MemoryListParams.builder()
          .pathPrefix("/")
          .build()
  );
  for (var item : page.data()) {
      item.memory().ifPresent(memoryItem -> IO.println("memory  " + memoryItem.path()));
      item.memoryPrefix().ifPresent(prefixItem -> IO.println("memory_prefix  " + prefixItem.path()));
  }
  ```

  ```php PHP
  $page = $client->beta->memoryStores->memories->list(
      $store->id,
      pathPrefix: '/',
  );
  foreach ($page->data as $item) {
      echo "{$item->type}  {$item->path}\n";
  }
  ```

  ```ruby Ruby
  page = client.beta.memory_stores.memories.list(
    store.id,
    path_prefix: "/"
  )
  page.data.each do |entry|
    puts "#{entry.type}  #{entry.path}"
  end
  ```

  ```rust Rust
  let memories = client.beta().memory_stores().memories();
  let params = MemoryListParams::new(&store.id).path_prefix("/");
  let page = memories.list(params).await?;
  for item in page.data {
      println!("{} {}", item.kind(), item.path().unwrap_or_default());
  }
  ```
</CodeGroup>

See the [List memories](https://platform.claude.com/docs/en/api/beta/memory_stores/memories/list) reference for full parameters and response schema.

### Read a memory

Fetching an individual memory returns the full content.

<CodeGroup>
  ```bash cURL
  curl -s "https://api.anthropic.com/v1/memory_stores/$store_id/memories/$mem_id" \
    -H "x-api-key: $ANTHROPIC_API_KEY" \
    -H "anthropic-version: 2026-10-21" \
    -H "anthropic-beta: agent-memory-2026-07-22"
  ```

  ```bash CLI
  ant beta:memory-stores:memories retrieve \
    --memory-store-id "$store_id" \
    --memory-id "$mem_id"
  ```

  ```python Python
  retrieved = client.beta.memory_stores.memories.retrieve(
      mem.id,
      memory_store_id=store.id,
  )
  print(retrieved.content)
  ```

  ```typescript TypeScript
  const retrieved = await client.beta.memoryStores.memories.retrieve(mem.id, {
    memory_store_id: store.id
  });
  console.log(retrieved.content);
  ```

  ```csharp C#
  var retrieved = await client.Beta.MemoryStores.Memories.Retrieve(mem.ID, new()
  {
      MemoryStoreID = store.ID,
  });
  Console.WriteLine(retrieved.Content);
  ```

  ```go Go
  retrieved, err := client.Beta.MemoryStores.Memories.Get(ctx, mem.ID, anthropic.BetaMemoryStoreMemoryGetParams{
  	MemoryStoreID: store.ID,
  })
  if err != nil {
  	panic(err)
  }
  fmt.Println(retrieved.Content)
  ```

  ```java Java
  var retrieved = client.beta().memoryStores().memories().retrieve(
      mem.id(),
      MemoryRetrieveParams.builder()
          .memoryStoreId(store.id())
          .build()
  );
  IO.println(retrieved.content().orElseThrow());
  ```

  ```php PHP
  $retrieved = $client->beta->memoryStores->memories->retrieve($mem->id, memoryStoreID: $store->id);
  echo "{$retrieved->content}\n";
  ```

  ```ruby Ruby
  retrieved = client.beta.memory_stores.memories.retrieve(
    mem.id,
    memory_store_id: store.id
  )
  puts retrieved.content
  ```

  ```rust Rust
  let memories = client.beta().memory_stores().memories();
  let params = MemoryRetrieveParams::builder()
      .memory_store_id(&store.id)
      .memory_id(&memory.id)
      .build();
  let retrieved = memories.retrieve(params).await?;
  println!("{}", retrieved.content.unwrap_or_default());
  ```
</CodeGroup>

See the [Retrieve a memory](https://platform.claude.com/docs/en/api/beta/memory_stores/memories/retrieve) reference for full parameters and response schema.

### Create a memory

`POST /v1/memory_stores/{memory_store_id}/memories` (python, ruby: `client.beta.memory_stores.memories.create()`; typescript: `client.beta.memoryStores.memories.create()`; go: `client.Beta.MemoryStores.Memories.New()`; java: `client.beta().memoryStores().memories().create()`; csharp: `client.Beta.MemoryStores.Memories.Create()`; php: `$client->beta->memoryStores->memories->create()`; cli: `ant beta:memory-stores:memories create`; rust: `client.beta().memory_stores().memories().create()`) creates a memory at a given `path` (csharp, go: `Path`). Create does not overwrite; to [update an existing memory](https://platform.claude.com/docs/en/managed-agents/memory#update-a-memory), use `POST /v1/memory_stores/{memory_store_id}/memories/{memory_id}` (python, ruby: `client.beta.memory_stores.memories.update()`; typescript: `client.beta.memoryStores.memories.update()`; go, csharp: `client.Beta.MemoryStores.Memories.Update()`; java: `client.beta().memoryStores().memories().update()`; php: `$client->beta->memoryStores->memories->update()`; cli: `ant beta:memory-stores:memories update`; rust: `client.beta().memory_stores().memories().update()`).

<CodeGroup>
  ```bash cURL
  curl -s "https://api.anthropic.com/v1/memory_stores/$store_id/memories" \
    -H "x-api-key: $ANTHROPIC_API_KEY" \
    -H "anthropic-version: 2026-10-21" \
    -H "anthropic-beta: agent-memory-2026-07-22" \
    -H "content-type: application/json" \
    -d '{
      "path": "/preferences/formatting.md",
      "content": "Always use tabs, not spaces."
    }'
  ```

  ```bash CLI
  ant beta:memory-stores:memories create \
    --memory-store-id "$store_id" \
    --path "/preferences/formatting.md" \
    --content "Always use tabs, not spaces."
  ```

  ```python Python
  mem = client.beta.memory_stores.memories.create(
      store.id,
      path="/preferences/formatting.md",
      content="Always use tabs, not spaces.",
  )
  ```

  ```typescript TypeScript
  const mem = await client.beta.memoryStores.memories.create(store.id, {
    path: "/preferences/formatting.md",
    content: "Always use tabs, not spaces."
  });
  ```

  ```csharp C#
  var mem = await client.Beta.MemoryStores.Memories.Create(store.ID, new()
  {
      Path = "/preferences/formatting.md",
      Content = "Always use tabs, not spaces.",
  });
  ```

  ```go Go
  mem, err := client.Beta.MemoryStores.Memories.New(ctx, store.ID, anthropic.BetaMemoryStoreMemoryNewParams{
  	Path:    "/preferences/formatting.md",
  	Content: anthropic.String("Always use tabs, not spaces."),
  })
  if err != nil {
  	panic(err)
  }
  ```

  ```java Java
  var mem = client.beta().memoryStores().memories().create(
      store.id(),
      MemoryCreateParams.builder()
          .path("/preferences/formatting.md")
          .content("Always use tabs, not spaces.")
          .build()
  );
  ```

  ```php PHP
  $mem = $client->beta->memoryStores->memories->create(
      $store->id,
      path: '/preferences/formatting.md',
      content: 'Always use tabs, not spaces.',
  );
  ```

  ```ruby Ruby
  mem = client.beta.memory_stores.memories.create(
    store.id,
    path: "/preferences/formatting.md",
    content: "Always use tabs, not spaces."
  )
  ```

  ```rust Rust
  let memories = client.beta().memory_stores().memories();
  let params = MemoryCreateParams::builder()
      .memory_store_id(&store.id)
      .path("/preferences/formatting.md")
      .content("Always use tabs, not spaces.")
      .build();
  let memory = memories.create(params).await?;
  ```
</CodeGroup>

See the [Create a memory](https://platform.claude.com/docs/en/api/beta/memory_stores/memories/create) reference for full parameters and response schema.

### Update a memory

`POST /v1/memory_stores/{memory_store_id}/memories/{memory_id}` (python, ruby: `client.beta.memory_stores.memories.update()`; typescript: `client.beta.memoryStores.memories.update()`; go, csharp: `client.Beta.MemoryStores.Memories.Update()`; java: `client.beta().memoryStores().memories().update()`; php: `$client->beta->memoryStores->memories->update()`; cli: `ant beta:memory-stores:memories update`; rust: `client.beta().memory_stores().memories().update()`) modifies an existing memory by ID. You can change `content` (csharp, go: `Content`), `path` (csharp, go: `Path`) (a rename), or both. The example renames a memory to an archive path:

<CodeGroup>
  ```bash cURL
  curl -s -X POST "https://api.anthropic.com/v1/memory_stores/$store_id/memories/$mem_id" \
    -H "x-api-key: $ANTHROPIC_API_KEY" \
    -H "anthropic-version: 2026-10-21" \
    -H "anthropic-beta: agent-memory-2026-07-22" \
    -H "content-type: application/json" \
    -d '{"path": "/archive/2026_q1_formatting.md"}'
  ```

  ```bash CLI
  ant beta:memory-stores:memories update \
    --memory-store-id "$store_id" \
    --memory-id "$mem_id" \
    --path "/archive/2026_q1_formatting.md"
  ```

  ```python Python
  client.beta.memory_stores.memories.update(
      mem.id,
      memory_store_id=store.id,
      path="/archive/2026_q1_formatting.md",
  )
  ```

  ```typescript TypeScript
  await client.beta.memoryStores.memories.update(mem.id, {
    memory_store_id: store.id,
    path: "/archive/2026_q1_formatting.md"
  });
  ```

  ```csharp C#
  await client.Beta.MemoryStores.Memories.Update(mem.ID, new()
  {
      MemoryStoreID = store.ID,
      Path = "/archive/2026_q1_formatting.md",
  });
  ```

  ```go Go
  _, err = client.Beta.MemoryStores.Memories.Update(ctx, mem.ID, anthropic.BetaMemoryStoreMemoryUpdateParams{
  	MemoryStoreID: store.ID,
  	Path:          anthropic.String("/archive/2026_q1_formatting.md"),
  })
  if err != nil {
  	panic(err)
  }
  ```

  ```java Java
  client.beta().memoryStores().memories().update(
      mem.id(),
      MemoryUpdateParams.builder()
          .memoryStoreId(store.id())
          .path("/archive/2026_q1_formatting.md")
          .build()
  );
  ```

  ```php PHP
  $client->beta->memoryStores->memories->update(
      $mem->id,
      memoryStoreID: $store->id,
      path: '/archive/2026_q1_formatting.md',
  );
  ```

  ```ruby Ruby
  client.beta.memory_stores.memories.update(
    mem.id,
    memory_store_id: store.id,
    path: "/archive/2026_q1_formatting.md"
  )
  ```

  ```rust Rust
  let memories = client.beta().memory_stores().memories();
  let params = MemoryUpdateParams::builder()
      .memory_store_id(&store.id)
      .memory_id(&memory.id)
      .path("/archive/2026_q1_formatting.md")
      .build();
  memories.update(params).await?;
  ```
</CodeGroup>

See the [Update a memory](https://platform.claude.com/docs/en/api/beta/memory_stores/memories/update) reference for full parameters and response schema.

#### Safe content edits (optimistic concurrency)

To avoid overwriting a concurrent write, pass a `content_sha256` precondition. The update only applies if the stored content hash still matches the one you read; on mismatch, re-read the memory and retry against the fresh state.

<CodeGroup>
  ```bash cURL
  curl -s -X POST "https://api.anthropic.com/v1/memory_stores/$store_id/memories/$mem_id" \
    -H "x-api-key: $ANTHROPIC_API_KEY" \
    -H "anthropic-version: 2026-10-21" \
    -H "anthropic-beta: agent-memory-2026-07-22" \
    -H "content-type: application/json" \
    -d '{
      "content": "CORRECTED: Always use 2-space indentation.",
      "precondition": {"type": "content_sha256", "content_sha256": "'"$mem_sha"'"}
    }'
  ```

  ```bash CLI
  ant beta:memory-stores:memories update \
    --memory-store-id "$store_id" \
    --memory-id "$mem_id" \
    --content "CORRECTED: Always use 2-space indentation." \
    --precondition "{type: content_sha256, content_sha256: $mem_sha}"
  ```

  ```python Python
  client.beta.memory_stores.memories.update(
      memory_id=mem.id,
      memory_store_id=store.id,
      content="CORRECTED: Always use 2-space indentation.",
      precondition={"type": "content_sha256", "content_sha256": mem.content_sha256},
  )
  ```

  ```typescript TypeScript
  await client.beta.memoryStores.memories.update(mem.id, {
    memory_store_id: store.id,
    content: "CORRECTED: Always use 2-space indentation.",
    precondition: { type: "content_sha256", content_sha256: mem.content_sha256 }
  });
  ```

  ```csharp C#
  await client.Beta.MemoryStores.Memories.Update(mem.ID, new()
  {
      MemoryStoreID = store.ID,
      Content = "CORRECTED: Always use 2-space indentation.",
      Precondition = new BetaManagedAgentsPrecondition { ContentSha256 = mem.ContentSha256 },
  });
  ```

  ```go Go
  _, err = client.Beta.MemoryStores.Memories.Update(ctx, mem.ID, anthropic.BetaMemoryStoreMemoryUpdateParams{
  	MemoryStoreID: store.ID,
  	Content:       anthropic.String("CORRECTED: Always use 2-space indentation."),
  	Precondition: anthropic.BetaManagedAgentsPreconditionParam{
  		ContentSha256: anthropic.String(mem.ContentSha256),
  	},
  })
  if err != nil {
  	panic(err)
  }
  ```

  ```java Java
  client.beta().memoryStores().memories().update(
      mem.id(),
      MemoryUpdateParams.builder()
          .memoryStoreId(store.id())
          .content("CORRECTED: Always use 2-space indentation.")
          .precondition(
              BetaManagedAgentsPrecondition.builder()
                  .contentSha256(mem.contentSha256())
                  .build()
          )
          .build()
  );
  ```

  ```php PHP
  $client->beta->memoryStores->memories->update(
      $mem->id,
      memoryStoreID: $store->id,
      content: 'CORRECTED: Always use 2-space indentation.',
      precondition: ['type' => 'content_sha256', 'content_sha256' => $mem->contentSha256],
  );
  ```

  ```ruby Ruby
  client.beta.memory_stores.memories.update(
    mem.id,
    memory_store_id: store.id,
    content: "CORRECTED: Always use 2-space indentation.",
    precondition: {type: "content_sha256", content_sha256: mem.content_sha256}
  )
  ```

  ```rust Rust
  let memories = client.beta().memory_stores().memories();
  let precondition = BetaManagedAgentsPrecondition::content_sha256(&memory.content_sha256);
  let params = MemoryUpdateParams::builder()
      .memory_store_id(&store.id)
      .memory_id(&memory.id)
      .content("CORRECTED: Always use 2-space indentation.")
      .precondition(precondition)
      .build();
  memories.update(params).await?;
  ```
</CodeGroup>

### Delete a memory

<CodeGroup>
  ```bash cURL
  curl -s -X DELETE "https://api.anthropic.com/v1/memory_stores/$store_id/memories/$mem_id" \
    -H "x-api-key: $ANTHROPIC_API_KEY" \
    -H "anthropic-version: 2026-10-21" \
    -H "anthropic-beta: agent-memory-2026-07-22"
  ```

  ```bash CLI
  ant beta:memory-stores:memories delete \
    --memory-store-id "$store_id" \
    --memory-id "$mem_id"
  ```

  ```python Python
  client.beta.memory_stores.memories.delete(
      mem.id,
      memory_store_id=store.id,
  )
  ```

  ```typescript TypeScript
  await client.beta.memoryStores.memories.delete(mem.id, {
    memory_store_id: store.id
  });
  ```

  ```csharp C#
  await client.Beta.MemoryStores.Memories.Delete(mem.ID, new()
  {
      MemoryStoreID = store.ID,
  });
  ```

  ```go Go
  _, err = client.Beta.MemoryStores.Memories.Delete(ctx, mem.ID, anthropic.BetaMemoryStoreMemoryDeleteParams{
  	MemoryStoreID: store.ID,
  })
  if err != nil {
  	panic(err)
  }
  ```

  ```java Java
  client.beta().memoryStores().memories().delete(
      mem.id(),
      MemoryDeleteParams.builder()
          .memoryStoreId(store.id())
          .build()
  );
  ```

  ```php PHP
  $client->beta->memoryStores->memories->delete($mem->id, memoryStoreID: $store->id);
  ```

  ```ruby Ruby
  client.beta.memory_stores.memories.delete(
    mem.id,
    memory_store_id: store.id
  )
  ```

  ```rust Rust
  let memories = client.beta().memory_stores().memories();
  let params = MemoryDeleteParams::builder()
      .memory_store_id(&store.id)
      .memory_id(&memory.id)
      .build();
  memories.delete(params).await?;
  ```
</CodeGroup>

See the [Delete a memory](https://platform.claude.com/docs/en/api/beta/memory_stores/memories/delete) reference for full parameters and response schema.

## Audit memory changes

Every mutation to a memory creates an immutable **memory version** (`memver_...`). Use the version endpoints to audit who changed what and when, to inspect or restore a prior snapshot, and to scrub sensitive content out of history with redact.

Versions belong to the store, not the individual memory. Deleting a memory doesn’t delete its versions, so the audit trail also covers deleted memories. Each version is kept for 30 days after it’s written. However, the recent versions of a live memory are always kept, whatever their age. So, memories that change infrequently might retain history beyond 30 days. The live `GET /v1/memory_stores/{memory_store_id}/memories/{memory_id}` (python, ruby: `client.beta.memory_stores.memories.retrieve()`; typescript: `client.beta.memoryStores.memories.retrieve()`; go: `client.Beta.MemoryStores.Memories.Get()`; java: `client.beta().memoryStores().memories().retrieve()`; csharp: `client.Beta.MemoryStores.Memories.Retrieve()`; php: `$client->beta->memoryStores->memories->retrieve()`; cli: `ant beta:memory-stores:memories retrieve`; rust: `client.beta().memory_stores().memories().retrieve()`) call always returns the latest version. The version endpoints give you the retained history.

There is no dedicated restore endpoint; to roll back, retrieve the version you want and write its `content` (csharp, go: `Content`) back with `POST /v1/memory_stores/{memory_store_id}/memories/{memory_id}` (python, ruby: `client.beta.memory_stores.memories.update()`; typescript: `client.beta.memoryStores.memories.update()`; go, csharp: `client.Beta.MemoryStores.Memories.Update()`; java: `client.beta().memoryStores().memories().update()`; php: `$client->beta->memoryStores->memories->update()`; cli: `ant beta:memory-stores:memories update`; rust: `client.beta().memory_stores().memories().update()`) (or `POST /v1/memory_stores/{memory_store_id}/memories` (python, ruby: `client.beta.memory_stores.memories.create()`; typescript: `client.beta.memoryStores.memories.create()`; go: `client.Beta.MemoryStores.Memories.New()`; java: `client.beta().memoryStores().memories().create()`; csharp: `client.Beta.MemoryStores.Memories.Create()`; php: `$client->beta->memoryStores->memories->create()`; cli: `ant beta:memory-stores:memories create`; rust: `client.beta().memory_stores().memories().create()`) if the parent memory has been deleted, provided the version you want is still retained).

Past memory versions might be deleted after 30 days. To preserve memory history for longer, export versions through the API.

### List versions

List version history for a store, newest first. The example filters to a single memory’s history:

<CodeGroup>
  ```bash cURL
  curl -s "https://api.anthropic.com/v1/memory_stores/$store_id/memory_versions?memory_id=$mem_id" \
    -H "x-api-key: $ANTHROPIC_API_KEY" \
    -H "anthropic-version: 2026-10-21" \
    -H "anthropic-beta: agent-memory-2026-07-22"
  ```

  ```bash CLI
  ant beta:memory-stores:memory-versions list \
    --memory-store-id "$store_id" \
    --memory-id "$mem_id" \
    --format json
  ```

  ```python Python
  versions = client.beta.memory_stores.memory_versions.list(
      store.id,
      memory_id=mem.id,
  )
  for version in versions:
      print(f"{version.id}: {version.operation}")

  version_id = versions.data[1].id
  ```

  ```typescript TypeScript
  const versions = await client.beta.memoryStores.memoryVersions.list(store.id, {
    memory_id: mem.id
  });
  for await (const memoryVersion of versions) {
    console.log(`${memoryVersion.id}: ${memoryVersion.operation}`);
  }

  const versionId = versions.data[1].id;
  ```

  ```csharp C#
  var versions = await client.Beta.MemoryStores.MemoryVersions.List(store.ID, new()
  {
      MemoryID = mem.ID,
  });
  var versionIds = new List<string>();
  await foreach (var memoryVersion in versions.Paginate())
  {
      Console.WriteLine($"{memoryVersion.ID}: {memoryVersion.Operation.Raw()}");
      versionIds.Add(memoryVersion.ID);
  }

  var versionId = versionIds[1];
  ```

  ```go Go
  versions := client.Beta.MemoryStores.MemoryVersions.ListAutoPaging(ctx, store.ID, anthropic.BetaMemoryStoreMemoryVersionListParams{
  	MemoryID: anthropic.String(mem.ID),
  })
  for versions.Next() {
  	memoryVersion := versions.Current()
  	fmt.Printf("%s: %s\n", memoryVersion.ID, memoryVersion.Operation)
  }
  if err := versions.Err(); err != nil {
  	panic(err)
  }

  vpage, err := client.Beta.MemoryStores.MemoryVersions.List(ctx, store.ID, anthropic.BetaMemoryStoreMemoryVersionListParams{
  	MemoryID: anthropic.String(mem.ID),
  })
  if err != nil {
  	panic(err)
  }
  versionID := vpage.Data[1].ID
  ```

  ```java Java
  var versions = client.beta().memoryStores().memoryVersions().list(
      store.id(),
      MemoryVersionListParams.builder()
          .memoryId(mem.id())
          .build()
  );
  for (var memoryVersion : versions.autoPager()) {
      IO.println(memoryVersion.id() + ": " + memoryVersion.operation());
  }

  var versionId = versions.data().get(1).id();
  ```

  ```php PHP
  $versions = $client->beta->memoryStores->memoryVersions->list(
      $store->id,
      memoryID: $mem->id,
  );
  foreach ($versions->pagingEachItem() as $memoryVersion) {
      echo "{$memoryVersion->id}: {$memoryVersion->operation}\n";
  }

  $versionId = $versions->data[1]->id;
  ```

  ```ruby Ruby
  versions = client.beta.memory_stores.memory_versions.list(
    store.id,
    memory_id: mem.id
  )
  versions.auto_paging_each do |version|
    puts "#{version.id}: #{version.operation}"
  end

  version_id = versions.data[1].id
  ```

  ```rust Rust
  let memory_versions = client.beta().memory_stores().memory_versions();
  let params = MemoryVersionListParams::new(&store.id).memory_id(&memory.id);
  let mut versions = memory_versions.list(params).auto_pager();
  let mut version_ids = Vec::new();
  while let Some(version) = versions.try_next().await? {
      println!("{}: {}", version.id, version.operation);
      version_ids.push(version.id);
  }

  let version_id = &version_ids[1];
  ```
</CodeGroup>

See the [List memory versions](https://platform.claude.com/docs/en/api/beta/memory_stores/memory_versions/list) reference for full parameters and response schema.

### Retrieve a version

Fetching an individual version returns the same fields as the list response plus the full `content` (csharp, go: `Content`) body.

<CodeGroup>
  ```bash cURL
  curl -s "https://api.anthropic.com/v1/memory_stores/$store_id/memory_versions/$version_id" \
    -H "x-api-key: $ANTHROPIC_API_KEY" \
    -H "anthropic-version: 2026-10-21" \
    -H "anthropic-beta: agent-memory-2026-07-22"
  ```

  ```bash CLI
  ant beta:memory-stores:memory-versions retrieve \
    --memory-store-id "$store_id" \
    --memory-version-id "$version_id"
  ```

  ```python Python
  version = client.beta.memory_stores.memory_versions.retrieve(
      version_id,
      memory_store_id=store.id,
  )
  print(version.content)
  ```

  ```typescript TypeScript
  const version = await client.beta.memoryStores.memoryVersions.retrieve(versionId, {
    memory_store_id: store.id
  });
  console.log(version.content);
  ```

  ```csharp C#
  var version = await client.Beta.MemoryStores.MemoryVersions.Retrieve(versionId, new()
  {
      MemoryStoreID = store.ID,
  });
  Console.WriteLine(version.Content);
  ```

  ```go Go
  version, err := client.Beta.MemoryStores.MemoryVersions.Get(ctx, versionID, anthropic.BetaMemoryStoreMemoryVersionGetParams{
  	MemoryStoreID: store.ID,
  })
  if err != nil {
  	panic(err)
  }
  fmt.Println(version.Content)
  ```

  ```java Java
  var version = client.beta().memoryStores().memoryVersions().retrieve(
      versionId,
      MemoryVersionRetrieveParams.builder()
          .memoryStoreId(store.id())
          .build()
  );
  IO.println(version.content().orElseThrow());
  ```

  ```php PHP
  $version = $client->beta->memoryStores->memoryVersions->retrieve(
      $versionId,
      memoryStoreID: $store->id,
  );
  echo "{$version->content}\n";
  ```

  ```ruby Ruby
  version = client.beta.memory_stores.memory_versions.retrieve(
    version_id,
    memory_store_id: store.id
  )
  puts version.content
  ```

  ```rust Rust
  let memory_versions = client.beta().memory_stores().memory_versions();
  let params = MemoryVersionRetrieveParams::builder()
      .memory_store_id(&store.id)
      .memory_version_id(version_id)
      .build();
  let version = memory_versions.retrieve(params).await?;
  println!("{}", version.content.unwrap_or_default());
  ```
</CodeGroup>

See the [Retrieve a memory version](https://platform.claude.com/docs/en/api/beta/memory_stores/memory_versions/retrieve) reference for full parameters and response schema.

### Redact a version

Redact scrubs content out of a historical version while preserving the audit trail (who did what, when). Use it for compliance workflows such as removing leaked secrets or PII, or fulfilling user deletion requests.

A version that is the current head of a live memory cannot be redacted. Write a new version first (or delete the memory), then redact the old one.

<CodeGroup>
  ```bash cURL
  curl -s -X POST "https://api.anthropic.com/v1/memory_stores/$store_id/memory_versions/$version_id/redact" \
    -H "x-api-key: $ANTHROPIC_API_KEY" \
    -H "anthropic-version: 2026-10-21" \
    -H "anthropic-beta: agent-memory-2026-07-22" \
    -H "content-type: application/json" \
    -d '{}'
  ```

  ```bash CLI
  ant beta:memory-stores:memory-versions redact \
    --memory-store-id "$store_id" \
    --memory-version-id "$version_id"
  ```

  ```python Python
  client.beta.memory_stores.memory_versions.redact(
      version_id,
      memory_store_id=store.id,
  )
  ```

  ```typescript TypeScript
  await client.beta.memoryStores.memoryVersions.redact(versionId, {
    memory_store_id: store.id
  });
  ```

  ```csharp C#
  await client.Beta.MemoryStores.MemoryVersions.Redact(versionId, new()
  {
      MemoryStoreID = store.ID,
  });
  ```

  ```go Go
  _, err = client.Beta.MemoryStores.MemoryVersions.Redact(ctx, versionID, anthropic.BetaMemoryStoreMemoryVersionRedactParams{
  	MemoryStoreID: store.ID,
  })
  if err != nil {
  	panic(err)
  }
  ```

  ```java Java
  client.beta().memoryStores().memoryVersions().redact(
      versionId,
      MemoryVersionRedactParams.builder()
          .memoryStoreId(store.id())
          .build()
  );
  ```

  ```php PHP
  $client->beta->memoryStores->memoryVersions->redact(
      $versionId,
      memoryStoreID: $store->id,
  );
  ```

  ```ruby Ruby
  client.beta.memory_stores.memory_versions.redact(
    version_id,
    memory_store_id: store.id
  )
  ```

  ```rust Rust
  let memory_versions = client.beta().memory_stores().memory_versions();
  let params = MemoryVersionRedactParams::builder()
      .memory_store_id(&store.id)
      .memory_version_id(version_id)
      .build();
  memory_versions.redact(params).await?;
  ```
</CodeGroup>

See the [Redact a memory version](https://platform.claude.com/docs/en/api/beta/memory_stores/memory_versions/redact) reference for full parameters and response schema.

## Manage memory stores

In addition to [`create`](https://platform.claude.com/docs/en/api/beta/memory_stores/create), memory stores support [`retrieve`](https://platform.claude.com/docs/en/api/beta/memory_stores/retrieve), [`update`](https://platform.claude.com/docs/en/api/beta/memory_stores/update), [`list`](https://platform.claude.com/docs/en/api/beta/memory_stores/list), [`archive`](https://platform.claude.com/docs/en/api/beta/memory_stores/archive), and [`delete`](https://platform.claude.com/docs/en/api/beta/memory_stores/delete).

### List stores

List stores in the workspace. Archived stores are excluded by default; set `include_archived` (java, php: `includeArchived`; csharp, go: `IncludeArchived`) to `true` to include them.

<CodeGroup>
  ```bash cURL
  curl -s "https://api.anthropic.com/v1/memory_stores?include_archived=true" \
    -H "x-api-key: $ANTHROPIC_API_KEY" \
    -H "anthropic-version: 2026-10-21" \
    -H "anthropic-beta: agent-memory-2026-07-22"
  ```

  ```bash CLI
  ant beta:memory-stores list --include-archived
  ```

  ```python Python
  for memory_store in client.beta.memory_stores.list(include_archived=True):
      print(memory_store.id, memory_store.name, memory_store.archived_at)
  ```

  ```typescript TypeScript
  for await (const memoryStore of client.beta.memoryStores.list({ include_archived: true })) {
    console.log(memoryStore.id, memoryStore.name, memoryStore.archived_at);
  }
  ```

  ```csharp C#
  var stores = await client.Beta.MemoryStores.List(new() { IncludeArchived = true });
  await foreach (var memoryStore in stores.Paginate())
  {
      Console.WriteLine($"{memoryStore.ID} {memoryStore.Name} {memoryStore.ArchivedAt}");
  }
  ```

  ```go Go
  stores := client.Beta.MemoryStores.ListAutoPaging(ctx, anthropic.BetaMemoryStoreListParams{
  	IncludeArchived: anthropic.Bool(true),
  })
  for stores.Next() {
  	memoryStore := stores.Current()
  	fmt.Println(memoryStore.ID, memoryStore.Name, memoryStore.ArchivedAt)
  }
  if err := stores.Err(); err != nil {
  	panic(err)
  }
  ```

  ```java Java
  for (var memoryStore : client.beta().memoryStores().list(
      MemoryStoreListParams.builder()
          .includeArchived(true)
          .build()
  ).autoPager()) {
      IO.println(memoryStore.id() + " " + memoryStore.name() + " " + memoryStore.archivedAt());
  }
  ```

  ```php PHP
  foreach ($client->beta->memoryStores->list(includeArchived: true)->pagingEachItem() as $memoryStore) {
      // archivedAt is only set on archived stores.
      $archivedAt = isset($memoryStore->archivedAt) ? $memoryStore->archivedAt->format(DATE_ATOM) : '';
      echo "{$memoryStore->id} {$memoryStore->name} {$archivedAt}\n";
  }
  ```

  ```ruby Ruby
  client.beta.memory_stores.list(include_archived: true).auto_paging_each do |memory_store|
    puts "#{memory_store.id} #{memory_store.name} #{memory_store.archived_at}"
  end
  ```

  ```rust Rust
  let params = MemoryStoreListParams::new().include_archived(true);
  let mut stores = client.beta().memory_stores().list(params).auto_pager();
  while let Some(store) = stores.try_next().await? {
      println!("{} {} {:?}", store.id, store.name, store.archived_at);
  }
  ```
</CodeGroup>

See the [List memory stores](https://platform.claude.com/docs/en/api/beta/memory_stores/list) reference for full parameters and response schema.

### Archive a store

Archiving makes a store read-only and prevents it from being attached to new sessions. Archiving is one-way; there is no unarchive.

<CodeGroup>
  ```bash cURL
  curl -s -X POST "https://api.anthropic.com/v1/memory_stores/$store_id/archive" \
    -H "x-api-key: $ANTHROPIC_API_KEY" \
    -H "anthropic-version: 2026-10-21" \
    -H "anthropic-beta: agent-memory-2026-07-22"
  ```

  ```bash CLI
  ant beta:memory-stores archive --memory-store-id "$store_id"
  ```

  ```python Python
  client.beta.memory_stores.archive(store.id)
  ```

  ```typescript TypeScript
  await client.beta.memoryStores.archive(store.id);
  ```

  ```csharp C#
  await client.Beta.MemoryStores.Archive(store.ID);
  ```

  ```go Go
  _, err = client.Beta.MemoryStores.Archive(ctx, store.ID, anthropic.BetaMemoryStoreArchiveParams{})
  if err != nil {
  	panic(err)
  }
  ```

  ```java Java
  client.beta().memoryStores().archive(store.id());
  ```

  ```php PHP
  $client->beta->memoryStores->archive($store->id);
  ```

  ```ruby Ruby
  client.beta.memory_stores.archive(store.id)
  ```

  ```rust Rust
  client.beta().memory_stores().archive(&store.id).await?;
  ```
</CodeGroup>

See the [Archive a memory store](https://platform.claude.com/docs/en/api/beta/memory_stores/archive) reference for full parameters and response schema.

To [permanently delete a store](https://platform.claude.com/docs/en/api/beta/memory_stores/delete) along with all of its memories and versions, call `DELETE /v1/memory_stores/{memory_store_id}` (python, ruby: `client.beta.memory_stores.delete()`; typescript: `client.beta.memoryStores.delete()`; go, csharp: `client.Beta.MemoryStores.Delete()`; java: `client.beta().memoryStores().delete()`; php: `$client->beta->memoryStores->delete()`; cli: `ant beta:memory-stores delete`; rust: `client.beta().memory_stores().delete()`).

## Best practices for memory management

When a store reaches its 10,000-memory limit, writes to new memories fail: both direct `POST /v1/memory_stores/{memory_store_id}/memories` (python, ruby: `client.beta.memory_stores.memories.create()`; typescript: `client.beta.memoryStores.memories.create()`; go: `client.Beta.MemoryStores.Memories.New()`; java: `client.beta().memoryStores().memories().create()`; csharp: `client.Beta.MemoryStores.Memories.Create()`; php: `$client->beta->memoryStores->memories->create()`; cli: `ant beta:memory-stores:memories create`; rust: `client.beta().memory_stores().memories().create()`) calls and the agent’s file writes to unmapped paths. Existing memories remain readable and editable. The following practices help you stay well under the limit and recover gracefully if you reach it.

* **Use focused stores.** Rather than one large general-purpose store, use smaller purpose-built stores: one for each user, one for shared domain knowledge, and one for project-specific context. Each store has its own 10,000-memory limit, so keeping stores scoped reduces the chance any single one fills up.

* **Condense or prune before the store fills up.** Delete stale or redundant memories with `DELETE /v1/memory_stores/{memory_store_id}/memories/{memory_id}` (python, ruby: `client.beta.memory_stores.memories.delete()`; typescript: `client.beta.memoryStores.memories.delete()`; go, csharp: `client.Beta.MemoryStores.Memories.Delete()`; java: `client.beta().memoryStores().memories().delete()`; php: `$client->beta->memoryStores->memories->delete()`; cli: `ant beta:memory-stores:memories delete`; rust: `client.beta().memory_stores().memories().delete()`). You can also run a [dreaming session](https://platform.claude.com/docs/en/managed-agents/dreams), which consolidates fragmented content into a separate new output store rather than modifying the original. Switch your sessions over to that output store, then archive or delete the original.

* **Attach a new store when it makes sense.** If a store has grown beyond its useful scope, attach a fresh one for new content and attach the original with `read_only` access. The agent can read from both while only writing to the new one.

* **Limit write access where appropriate.** Sessions that only read shared reference material don’t need `read_write`. Keeping write access scoped to sessions that actually add new memories makes it easier to track where growth is coming from.

## Availability

Memory stores are in beta on every model.

### API support

#### Claude API

| API | Status | Models |
| ----- | ----- | ----- |
| [Managed Agents](https://platform.claude.com/docs/en/managed-agents/overview) | Beta<sup>1</sup> | [All models](https://platform.claude.com/docs/en/models/overview) |

1. Sending `managed-agents-2026-04-01` together with `agent-memory-2026-07-22` on a memory store call returns a 400 error.

#### [Amazon Bedrock](https://platform.claude.com/docs/en/build-with-claude/claude-in-amazon-bedrock)

| API | Status | Models |
| ----- | ----- | ----- |
| [Managed Agents](https://platform.claude.com/docs/en/managed-agents/overview) | Beta<sup>1</sup> | All models |

1. On Amazon Bedrock, memory store requests use the `managed-agents-2026-04-01` beta header, not `agent-memory-2026-07-22`. The agent reaches a store through memory tools that the service runs, not through a directory mounted in the sandbox. To set this up, follow AWS’s documentation.

#### [Claude Platform on AWS](https://platform.claude.com/docs/en/build-with-claude/claude-platform-on-aws)

| API | Status | Models |
| ----- | ----- | ----- |
| [Managed Agents](https://platform.claude.com/docs/en/managed-agents/overview) | Beta<sup>1</sup> | All models |

1. On Claude Platform on AWS, sessions on self-hosted environments can’t attach memory stores. Sending `managed-agents-2026-04-01` together with `agent-memory-2026-07-22` on a memory store call returns a 400 error.

#### [Claude Models on Google Cloud (Anthropic managed)](https://platform.claude.com/docs/en/build-with-claude/claude-models-on-google-cloud/anthropic-managed)

| API | Status | Models |
| ----- | ----- | ----- |
| [Managed Agents](https://platform.claude.com/docs/en/managed-agents/overview) | Beta<sup>1</sup> | All models |

1. On Claude Models on Google Cloud (Anthropic managed), memory stores aren’t supported for sessions on self-hosted environments. Sending `managed-agents-2026-04-01` together with `agent-memory-2026-07-22` on a memory store call returns a 400 error.

### Required beta headers

[Beta headers overview](https://platform.claude.com/docs/en/api/beta-headers)

Beta headers allow you to access experimental features and new model capabilities before they become part of the standard API.

| Header | Cloud platforms |
| ----- | ----- |
| `agent-memory-2026-07-22` | Claude API, Claude Platform on AWS, Claude Models on Google Cloud (Anthropic managed) |
| `managed-agents-2026-04-01` | Amazon Bedrock |

### Data handling

[Data handling overview](https://platform.claude.com/docs/en/manage-claude/api-and-data-retention#feature-eligibility)

| Item | Zero data retention | HIPAA |
| ----- | ----- | ----- |
| Status | Not eligible | Not eligible |
| Details | Not eligible for ZDR, except for self-hosted Managed Agents under Legacy ZDR. Sessions are stateful resources; transcripts persist until you delete them. [Learn more](https://platform.claude.com/docs/en/managed-agents/self-hosted-data-and-access#how-long-data-is-kept) | Not eligible for HIPAA. Applies to all Managed Agents sub-features. |

Applicable endpoints:

* `/v1/agents`
* `/v1/sessions`
* `/v1/environments`
