---
title: Multiagent orchestration
url: https://platform.claude.com/docs/en/managed-agents/multiagent-orchestration
description: Coordinate multiple agents within a single session.
featureMetadata:
  topic:
    title: Managed Agents
    url: https://platform.claude.com/docs/en/managed-agents/overview
  status: beta
  betaHeader: managed-agents-2026-04-01
  zdr:
    eligibility: not-eligible
    note: Not eligible for ZDR, except for self-hosted Managed Agents under Legacy ZDR. Sessions are stateful resources; transcripts persist until you delete them.
  supportedModels:
    - claude-fable-5-2
    - claude-mythos-5-2
    - claude-fable-5-1
    - claude-mythos-5-1
    - claude-fable-5
    - claude-mythos-5
    - claude-mythos-preview
    - claude-opus-5-6
    - claude-opus-5-5
    - claude-opus-5
    - claude-sonnet-5-6
    - claude-sonnet-5-5
    - claude-sonnet-5
    - claude-haiku-5-5
    - claude-haiku-4-5-20251001
    - claude-opus-4-8
    - claude-opus-4-7
    - claude-opus-4-6
    - claude-sonnet-4-6
    - claude-opus-4-5-20251101
  supportedPlatforms:
    Claude API: beta
    Amazon Bedrock:
      availability: beta
      note: On Amazon Bedrock, the agent's `multiagent` block takes only the `coordinator` type. The `multiagent_20261001` type and advisor models are not available.
    Claude Platform on AWS: beta
    Claude Models on Google Cloud (Anthropic managed): beta
---

Multiagent orchestration lets one agent coordinate with others to complete complex work. Agents can act in parallel with their own isolated context, which helps improve output quality and can also improve time to completion.

Not sure a multiagent setup fits your problem? See [when to use multiagent systems (and when not to)](https://claude.com/blog/building-multi-agent-systems-when-and-how-to-use-them).

## Hand work to other agents

The agent that a session runs can hand work to other agents in two ways. With **subagents**, it delegates tasks itself and reads what each subagent reports. With **dynamic workflows**, it writes a workflow: a program that runs many agents in the background and combines their results. It can also consult an **advisor** model for guidance while it does the work itself.

You decide which of these the agent can use, and the agent determines when to use them. To guide that choice, tell the agent in its system prompt when to use a workflow run. See [Tell the agent when to use a run](https://platform.claude.com/docs/en/managed-agents/multiagent-orchestration#tell-the-agent-when-to-use-a-run). You can also limit the agent to agents that you list.

With subagents, the agent itself determines what happens next. A [subagent’s thread](https://platform.claude.com/docs/en/managed-agents/session-threads) stays available until you archive it, so the agent can send it follow-up messages. With dynamic workflows, Claude writes a program to orchestrate agents without Claude’s direct involvement. Context and results are passed programmatically from one agent to another, freeing up the main session thread to communicate with the user and check in on one or several running workflows to report on progress. The agent can’t send follow-up messages to a run’s threads, and the server archives each one by the end of its run.

| Approach | What happens | Use it when | Consider |
| ----- | ----- | ----- | ----- |
| [Delegate to subagents](https://platform.claude.com/docs/en/managed-agents/multiagent-orchestration#delegate-to-subagents) | The agent delegates tasks to its subagents. Each subagent works in its own [session thread](https://platform.claude.com/docs/en/managed-agents/session-threads), which you can list and stream. | The agent should follow up with a subagent after it reports, or it needs specialists that you list, with their own system prompts and tools. | Delegation is one level deep, and a session can have at most 25 child threads at a time, idle ones included. Advisor threads and a workflow run’s threads don’t count. |
| [Dynamic workflows](https://platform.claude.com/docs/en/managed-agents/multiagent-orchestration#dynamic-workflows) | The agent writes a workflow: a program that runs many agents in phases and combines their results. The server runs it in the background as one workflow run, which you can follow. The workflow defines the agents or picks them from a list you give. | Most work that needs more than one agent: work with many pieces, parallel work, or a long task that should complete sooner. Examples are audits, migrations, deep research, and cross-checking. | Every agent in a run uses tokens, so set a [session budget](https://platform.claude.com/docs/en/managed-agents/budgets) to cap the session’s spend, runs included. Tell the agent in its system prompt when to use a run. You follow the run by its phases and can read each of its threads. |
| [Give the session an advisor](https://platform.claude.com/docs/en/managed-agents/multiagent-orchestration#give-the-session-an-advisor) | The session’s [primary thread](https://platform.claude.com/docs/en/managed-agents/multiagent-orchestration#how-it-works) consults an advisor model mid-turn for guidance, such as planning an approach or reviewing work, and keeps doing the work itself. | One agent should do the work, with an advisor model’s judgment at key moments such as planning or a final review. | Only the primary thread can consult the advisor, and consultations are billed at the advisor model’s rates. |

You set these up in the `multiagent` block of the agent’s definition, which has a `type`. With the `multiagent_20261001` type, an agent can use all three together, and you can turn each one on or off. By default, `subagents` and `workflows` are both enabled. `subagents` and `workflows` each have `inline_agents` enabled, the setting for [agents that the agent or a workflow defines itself](https://platform.claude.com/docs/en/managed-agents/multiagent-orchestration#predefined-and-inline-agents):

```json
{
  "multiagent": { "type": "multiagent_20261001" }
}
```

To set which agents the agent can call, see [Predefined and inline agents](https://platform.claude.com/docs/en/managed-agents/multiagent-orchestration#predefined-and-inline-agents). To turn a setting off, see [Turn on dynamic workflows](https://platform.claude.com/docs/en/managed-agents/multiagent-orchestration#turn-on-dynamic-workflows).

## Predefined and inline agents

Every subagent, and every agent in a workflow run, is one of two kinds:

* **Predefined agent:** An agent that you have already [created](https://platform.claude.com/docs/en/managed-agents/agent-setup), and that you list in the `multiagent` (csharp, go: `Multiagent`) block. It uses its own configuration: model, system prompt, tools, MCP servers, and skills.
* **Inline agent:** An agent that is not saved. The agent that the session runs, or a workflow, defines it when it hands out the work. It uses that agent’s model, tools, MCP servers, and skills.

Both kinds work under `subagents` and under `workflows`:

| Kind of agent | Under `subagents` | Under `workflows` |
| ----- | ----- | ----- |
| Predefined | The agent can delegate to the agents that you list in `subagents.predefined_agents`. | A workflow can use the agents that you list in `workflows.predefined_agents`. |
| Inline | The agent can define an inline agent when it delegates. `subagents.inline_agents` turns this on or off. | A workflow can define inline agents, and it writes a system prompt for each. `workflows.inline_agents` turns this on or off. |

`subagents.predefined_agents` and `workflows.predefined_agents` are two separate lists. An agent in one list is not added to the other. Both lists are empty by default. An entry of either list takes one of these forms:

* `{"type": "agent", "id": agent.id}` references a previously created `agent` by ID. If no `version` is specified, the reference is pinned to the agent’s latest version when the agent that lists it is created, or when an update sends the list.
* `{"type": "agent", "id": agent.id, "version": agent.version}` pins a specific agent version.
* `agent.id` alone, as a string, is short for `{"type": "agent", "id": agent.id}`.
* `{"type": "self"}` lists the agent itself, so that copies of it can do the work. If the session was created with [agent configuration overrides](https://platform.claude.com/docs/en/managed-agents/sessions#override-agent-configuration-for-a-session), those overrides also apply to these copies. Entries referenced by ID are unaffected.

The rules for these entries, and for the agents that they name, apply to both lists. See [List the subagents](https://platform.claude.com/docs/en/managed-agents/multiagent-orchestration#list-the-subagents).

Inline agents are on by default under both settings. To allow only the agents that you list, set `inline_agents` to `{"type": "disabled"}` under `subagents`, under `workflows`, or under both. A setting with inline agents off needs at least one agent in its `predefined_agents` list. With an empty list, the request fails with a 400 error. On an update, the server checks the settings as they stand after the update.

The following agent allows only the agents that it lists. It can delegate to one agent and to copies of itself, and a workflow can use version 2 of another agent:

```json
{
  "multiagent": {
    "type": "multiagent_20261001",
    "subagents": {
      "type": "enabled",
      "inline_agents": { "type": "disabled" },
      "predefined_agents": ["agent_01J8XkN5uT3vHpLqRfWdY2", { "type": "self" }]
    },
    "workflows": {
      "type": "enabled",
      "inline_agents": { "type": "disabled" },
      "predefined_agents": [
        { "type": "agent", "id": "agent_01Lm4cV8yQ2tNs7XbKdR5h", "version": 2 }
      ]
    }
  }
}
```

## Delegate to subagents

### What to delegate

Multiagent coordination is best suited for complex tasks that either require work across a variety of surfaces or consist of multiple well-scoped tasks that contribute to an overall goal.

Patterns that work well:

* **Parallelization:** Fan out independent subtasks simultaneously (searching multiple sources, analyzing separate files) and have the agent synthesize the results.
* **Specialization:** Route to agents with domain-focused system prompts and tools, such as a security agent or a documentation agent, rather than loading a single agent with every capability.
* **Escalation:** Consult a more capable agent or model for a subset of complex subtasks. To consult a model, [give the session an advisor](https://platform.claude.com/docs/en/managed-agents/multiagent-orchestration#give-the-session-an-advisor).

### How it works

All agents share the same sandbox, filesystem, and [vault credentials](https://platform.claude.com/docs/en/managed-agents/vaults), but each agent runs in its own **session thread**, a context-isolated event stream with its own conversation history. The agent that the session runs reports activity in the **primary thread**, which is the session-level [event stream](https://platform.claude.com/docs/en/managed-agents/events-and-streaming). Additional threads are spawned at runtime when it delegates work. A workflow run also creates threads.

A subagent’s thread is persistent. The agent can send a follow-up to a subagent it called earlier, and that subagent retains everything from its previous turns.

Which configuration a subagent uses depends on whether it is a [predefined or an inline agent](https://platform.claude.com/docs/en/managed-agents/multiagent-orchestration#predefined-and-inline-agents). Session-level [agent configuration overrides](https://platform.claude.com/docs/en/managed-agents/sessions#override-agent-configuration-for-a-session) apply to the agent that the session runs and to its `self` copies. Each agent keeps its own conversation history.

### List the subagents

When [defining your agent](https://platform.claude.com/docs/en/managed-agents/agent-setup), set the `predefined_agents` (java, php: `predefinedAgents`; csharp, go: `PredefinedAgents`) list of `subagents` (csharp, go: `Subagents`) in the `multiagent` (csharp, go: `Multiagent`) block to list the agents that it can delegate to:

<CodeGroup defaultLanguage="CLI">
  ```bash cURL
  curl -fsS https://api.anthropic.com/v1/agents \
    -H "x-api-key: $ANTHROPIC_API_KEY" \
    -H "anthropic-version: 2026-10-21" \
    -H "anthropic-beta: managed-agents-2026-04-01" \
    -H "content-type: application/json" \
    -d '{
      "name": "Engineering Lead",
      "model": "claude-opus-5-6",
      "system": "You coordinate engineering work. Delegate code review to the reviewer agent and test writing to the test agent.",
      "tools": [
        {
          "type": "agent_toolset_20260401"
        }
      ],
      "multiagent": {
        "type": "multiagent_20261001",
        "subagents": {
          "type": "enabled",
          "predefined_agents": [
            {"type": "agent", "id": "'"$REVIEWER_AGENT_ID"'"},
            {"type": "agent", "id": "'"$TEST_WRITER_AGENT_ID"'"}
          ]
        }
      }
    }'
  ```

  <CodeGroupItem>
    ```bash CLI
    ant apply engineering-lead.md reviewer.md test-writer.md
    ```

    <File filename="engineering-lead.md">
      ```markdown
      ---
      name: Engineering Lead
      model: claude-opus-5-6
      tools:
        - type: agent_toolset_20260401
      multiagent:
        type: multiagent_20261001
        subagents:
          type: enabled
          predefined_agents: # ant apply replaces each path with {type: agent, id, version}
            - ./reviewer.md
            - ./test-writer.md
      ---

      You coordinate engineering work. Delegate code review to the reviewer agent
      and test writing to the test agent.
      ```
    </File>

    <File filename="reviewer.md">
      ```markdown
      ---
      name: reviewer
      model: claude-haiku-5-5
      ---

      You are a code reviewer.
      ```
    </File>

    <File filename="test-writer.md">
      ```markdown
      ---
      name: test-writer
      model: claude-haiku-5-5
      ---

      You write unit tests.
      ```
    </File>
  </CodeGroupItem>

  ```python Python
  lead_agent = client.beta.agents.create(
      name="Engineering Lead",
      model="claude-opus-5-6",
      system="You coordinate engineering work. Delegate code review to the reviewer agent and test writing to the test agent.",
      tools=[
          {"type": "agent_toolset_20260401"},
      ],
      multiagent={
          "type": "multiagent_20261001",
          "subagents": {
              "type": "enabled",
              "predefined_agents": [
                  {"type": "agent", "id": reviewer_agent.id},
                  {"type": "agent", "id": test_writer_agent.id},
              ],
          },
      },
  )
  ```

  ```typescript TypeScript
  const leadAgent = await client.beta.agents.create({
    name: "Engineering Lead",
    model: "claude-opus-5-6",
    system:
      "You coordinate engineering work. Delegate code review to the reviewer agent and test writing to the test agent.",
    tools: [{ type: "agent_toolset_20260401" }],
    multiagent: {
      type: "multiagent_20261001",
      subagents: {
        type: "enabled",
        predefined_agents: [
          { type: "agent", id: reviewerAgent.id },
          { type: "agent", id: testWriterAgent.id }
        ]
      }
    }
  });
  ```

  ```csharp C#
  var leadAgent = await client.Beta.Agents.Create(new()
  {
      Name = "Engineering Lead",
      Model = BetaManagedAgentsModel.ClaudeOpus5_6,
      System = "You coordinate engineering work. Delegate code review to the reviewer agent and test writing to the test agent.",
      Tools = [new BetaManagedAgentsAgentToolset20260401Params()],
      Multiagent = new BetaManagedAgentsMultiagent20261001Params
      {
          Subagents = new BetaManagedAgentsMultiagentSubagentsEnabledParams
          {
              PredefinedAgents = [reviewerAgent.ID, testWriterAgent.ID],
          },
      },
  });
  ```

  ```go Go
  leadAgent, err := client.Beta.Agents.New(ctx, anthropic.BetaAgentNewParams{
  	Name:   "Engineering Lead",
  	Model:  anthropic.BetaManagedAgentsModelConfigParams{ID: anthropic.BetaManagedAgentsModelClaudeOpus5_6},
  	System: anthropic.String("You coordinate engineering work. Delegate code review to the reviewer agent and test writing to the test agent."),
  	Tools: []anthropic.BetaAgentNewParamsToolUnion{{
  		OfAgentToolset20260401: &anthropic.BetaManagedAgentsAgentToolset20260401Params{},
  	}},
  	Multiagent: anthropic.BetaManagedAgentsMultiagentParamsUnion{
  		OfMultiagent20261001: &anthropic.BetaManagedAgentsMultiagent20261001Params{
  			Subagents: anthropic.BetaManagedAgentsMultiagentSubagentsParamsUnion{
  				OfEnabled: &anthropic.BetaManagedAgentsMultiagentSubagentsEnabledParams{
  					PredefinedAgents: []anthropic.BetaManagedAgentsMultiagentPredefinedAgentParamsUnion{
  						{OfString: anthropic.String(reviewerAgent.ID)},
  						{OfString: anthropic.String(testWriterAgent.ID)},
  					},
  				},
  			},
  		},
  	},
  })
  if err != nil {
  	panic(err)
  }
  ```

  ```java Java
  var leadAgent = client.beta().agents().create(
      AgentCreateParams.builder()
          .name("Engineering Lead")
          .model(BetaManagedAgentsModel.CLAUDE_OPUS_5_6)
          .system("You coordinate engineering work. Delegate code review to the reviewer agent and test writing to the test agent.")
          .addTool(BetaManagedAgentsAgentToolset20260401Params.builder().build())
          .multiagent(BetaManagedAgentsMultiagent20261001Params.builder()
              .subagents(BetaManagedAgentsMultiagentSubagentsEnabledParams.builder()
                  .addPredefinedAgent(BetaManagedAgentsAgentParams.builder()
                      .id(reviewerAgent.id())
                      .build())
                  .addPredefinedAgent(BetaManagedAgentsAgentParams.builder()
                      .id(testWriterAgent.id())
                      .build())
                  .build())
              .build())
          .build()
  );
  ```

  ```php PHP
  $leadAgent = $client->beta->agents->create(
      name: 'Engineering Lead',
      model: 'claude-opus-5-6',
      system: 'You coordinate engineering work. Delegate code review to the reviewer agent and test writing to the test agent.',
      tools: [
          ['type' => 'agent_toolset_20260401'],
      ],
      multiagent: [
          'type' => 'multiagent_20261001',
          'subagents' => [
              'type' => 'enabled',
              'predefined_agents' => [
                  ['type' => 'agent', 'id' => $reviewerAgent->id],
                  ['type' => 'agent', 'id' => $testWriterAgent->id],
              ],
          ],
      ],
  );
  ```

  ```ruby Ruby
  lead_agent = client.beta.agents.create(
    name: "Engineering Lead",
    model: Anthropic::Beta::BetaManagedAgentsModel::CLAUDE_OPUS_5_6,
    system: "You coordinate engineering work. Delegate code review to the reviewer agent and test writing to the test agent.",
    tools: [
      {type: "agent_toolset_20260401"}
    ],
    multiagent: {
      type: "multiagent_20261001",
      subagents: {
        type: "enabled",
        predefined_agents: [
          {type: "agent", id: reviewer_agent.id},
          {type: "agent", id: test_writer_agent.id}
        ]
      }
    }
  )
  ```

  ```rust Rust
  let system = "You coordinate engineering work. Delegate code review to the reviewer agent \
                and test writing to the test agent.";
  let subagents = BetaManagedAgentsMultiagentSubagentsEnabledParams::new()
      .add_predefined_agent(BetaManagedAgentsAgentParams::new(&reviewer_agent.id))
      .add_predefined_agent(BetaManagedAgentsAgentParams::new(&test_writer_agent.id));
  let params = AgentCreateParams::builder()
      .name("Engineering Lead")
      .model(BetaManagedAgentsModel::ClaudeOpus5_6)
      .system(system)
      .add_tool(BetaManagedAgentsAgentToolParams::agent_toolset_20260401())
      .multiagent(BetaManagedAgentsMultiagent20261001Params::new().subagents(subagents))
      .build();
  let lead_agent = client.beta().agents().create(params).await?;
  ```

  ```hcl Terraform
  resource "anthropic_beta_agent" "reviewer" {
    name   = "reviewer"
    model  = { id = "claude-haiku-5-5" }
    system = "You are a code reviewer."
  }

  resource "anthropic_beta_agent" "test_writer" {
    name   = "test-writer"
    model  = { id = "claude-haiku-5-5" }
    system = "You write unit tests."
  }

  resource "anthropic_beta_agent" "engineering_lead" {
    name  = "Engineering Lead"
    model = { id = "claude-opus-5-6" }
    tools = [
      { agent_toolset_20260401 = {} },
    ]
    multiagent = {
      multiagent_20261001 = {
        subagents = {
          enabled = {
            predefined_agents = [
              { agent = { id = anthropic_beta_agent.reviewer.id, version = anthropic_beta_agent.reviewer.version } },
              { agent = { id = anthropic_beta_agent.test_writer.id, version = anthropic_beta_agent.test_writer.version } },
            ]
          }
        }
      }
    }
    system = "You coordinate engineering work. Delegate code review to the reviewer agent and test writing to the test agent."
  }
  ```
</CodeGroup>

The agent can also delegate to inline agents unless you turn them off. For that setting, and for the forms that an entry of the `predefined_agents` (java, php: `predefinedAgents`; csharp, go: `PredefinedAgents`) list of `subagents` (csharp, go: `Subagents`) takes, see [Predefined and inline agents](https://platform.claude.com/docs/en/managed-agents/multiagent-orchestration#predefined-and-inline-agents).

`"advisor": {"type": "enabled", "model": "<model id>"}` gives the session’s primary thread an advisor it can consult mid-turn. The advisor is a setting in the `multiagent` (csharp, go: `Multiagent`) block, not an entry in this list. See [Give the session an advisor](https://platform.claude.com/docs/en/managed-agents/multiagent-orchestration#give-the-session-an-advisor).

Dynamic workflows are also enabled by default with this type, so this agent can plan large work that runs many agents in the background. To turn them off, or to list agents that a workflow can use, see [Turn on dynamic workflows](https://platform.claude.com/docs/en/managed-agents/multiagent-orchestration#turn-on-dynamic-workflows).

The following rules apply to the agents you list in the `predefined_agents` (java, php: `predefinedAgents`; csharp, go: `PredefinedAgents`) list of `subagents` (csharp, go: `Subagents`), and also to the agents you list in the `predefined_agents` (java, php: `predefinedAgents`; csharp, go: `PredefinedAgents`) list of `workflows` (csharp, go: `Workflows`):

* **Pinning:** The agent’s configuration, including the `predefined_agents` (java, php: `predefinedAgents`; csharp, go: `PredefinedAgents`) list of `subagents` (csharp, go: `Subagents`), is snapshotted when the agent is created or updated. Referenced agents stay pinned to the versions resolved then and don’t pick up later updates to their definitions. An update that doesn’t send the list keeps the versions that are already pinned. To delegate to a newer version of a referenced agent, [update the agent](https://platform.claude.com/docs/en/managed-agents/agent-setup#update-an-agent) so the `predefined_agents` (java, php: `predefinedAgents`; csharp, go: `PredefinedAgents`) list of `subagents` (csharp, go: `Subagents`) references that version.
* **One level:** The agent can delegate to only one level of agents. Referencing another agent that has `multiagent` (csharp, go: `Multiagent`) set fails the create or update request with a 400 validation error.
* **Up to 20 agents:** The `predefined_agents` (java, php: `predefinedAgents`; csharp, go: `PredefinedAgents`) list of `subagents` (csharp, go: `Subagents`) can list up to 20 unique agents. The limit is for each list: the `predefined_agents` (java, php: `predefinedAgents`; csharp, go: `PredefinedAgents`) list of `workflows` (csharp, go: `Workflows`) can also list up to 20. The agent can call multiple copies of each subagent, within the session’s [thread limit](https://platform.claude.com/docs/en/managed-agents/session-threads).
* **Inference geography:** The agent and every agent that you list, in the `predefined_agents` (java, php: `predefinedAgents`; csharp, go: `PredefinedAgents`) list of `subagents` (csharp, go: `Subagents`) or of `workflows` (csharp, go: `Workflows`), must pin the same [inference geography](https://platform.claude.com/docs/en/manage-claude/data-residency) (`inference_geo` (java, php: `inferenceGeo`; csharp, go: `InferenceGeo`) in the `model` (csharp, go: `Model`) of the [agent definition](https://platform.claude.com/docs/en/managed-agents/agent-setup)), or none of them can pin one. A mismatch in either list is rejected with a 400 validation error. That check runs both when the agent is saved and when a [session-create override](https://platform.claude.com/docs/en/managed-agents/sessions#override-agent-configuration-for-a-session) changes any of the pins.

### Create the session

Create a session referencing the agent. The agent delegates to the agents you list in the `predefined_agents` (java, php: `predefinedAgents`; csharp, go: `PredefinedAgents`) list of `subagents` (csharp, go: `Subagents`) as needed. It can also delegate to [inline agents](https://platform.claude.com/docs/en/managed-agents/multiagent-orchestration#predefined-and-inline-agents) unless you turn them off.

<CodeGroup>
  ```bash cURL
  curl -fsSL https://api.anthropic.com/v1/sessions \
    -H "x-api-key: $ANTHROPIC_API_KEY" \
    -H "anthropic-version: 2026-10-21" \
    -H "anthropic-beta: managed-agents-2026-04-01" \
    -H "content-type: application/json" \
    -d '{
      "agent": "'"$LEAD_AGENT_ID"'",
      "environment_id": "'"$ENVIRONMENT_ID"'"
    }'
  ```

  ```bash CLI
  ant beta:sessions create \
    --agent "$LEAD_AGENT_ID" \
    --environment-id "$ENVIRONMENT_ID"
  ```

  ```python Python
  session = client.beta.sessions.create(
      agent=lead_agent.id,
      environment_id=environment.id,
  )
  ```

  ```typescript TypeScript
  const session = await client.beta.sessions.create({
    agent: leadAgent.id,
    environment_id: environment.id
  });
  ```

  ```csharp C#
  var session = await client.Beta.Sessions.Create(new()
  {
      Agent = leadAgent.ID,
      EnvironmentID = environment.ID,
  });
  ```

  ```go Go
  session, err := client.Beta.Sessions.New(ctx, anthropic.BetaSessionNewParams{
  	Agent: anthropic.BetaSessionNewParamsAgentUnion{
  		OfString: anthropic.String(leadAgent.ID),
  	},
  	EnvironmentID: environment.ID,
  })
  if err != nil {
  	panic(err)
  }
  ```

  ```java Java
  var session = client.beta().sessions().create(SessionCreateParams.builder()
      .agent(leadAgent.id())
      .environmentId(environment.id())
      .build());
  ```

  ```php PHP
  $session = $client->beta->sessions->create(
      agent: $leadAgent->id,
      environmentID: $environment->id,
  );
  ```

  ```ruby Ruby
  session = client.beta.sessions.create(
    agent: lead_agent.id,
    environment_id: environment.id
  )
  ```

  ```rust Rust
  let params = SessionCreateParams::builder()
      .agent(&lead_agent.id)
      .environment_id(&environment.id)
      .build();
  let session = client.beta().sessions().create(params).await?;
  ```
</CodeGroup>

### Connect agents to MCP servers

MCP servers are agent-scoped: each agent definition declares its own servers and tools. An inline agent has no agent definition, so it uses the MCP servers and tools of the agent that the session runs. Vault credentials are session-scoped: `vault_ids` (java: `vaultIds`; php: `vaultIDs`; csharp: `VaultIds`; go: `VaultIDs`) passed at session creation apply to every thread. Two implications for your integration:

* To authenticate MCP servers, include a vault credential for every MCP server used across all agents.
* To limit an agent’s access, declare only the servers it needs in its agent definition. You can’t limit an inline agent this way. To allow only the agents you list, disable `inline_agents` (java, php: `inlineAgents`; csharp, go: `InlineAgents`) in both `subagents` (csharp, go: `Subagents`) and `workflows` (csharp, go: `Workflows`), and list at least one agent in each. See [Predefined and inline agents](https://platform.claude.com/docs/en/managed-agents/multiagent-orchestration#predefined-and-inline-agents).

[Agent configuration overrides](https://platform.claude.com/docs/en/managed-agents/sessions#override-agent-configuration-for-a-session) at session creation can replace the MCP servers of the agent that the session runs and those of its `self` copies.

With a `limited` [environment](https://platform.claude.com/docs/en/managed-agents/environments#networking), session creation fails with a 400 error when the agent, or an agent you list in the `predefined_agents` (java, php: `predefinedAgents`; csharp, go: `PredefinedAgents`) list of `subagents` (csharp, go: `Subagents`) or `workflows` (csharp, go: `Workflows`), declares an MCP server whose host is not in `allowed_hosts` (java, php: `allowedHosts`; csharp, go: `AllowedHosts`). Setting `allow_mcp_servers` (java: `allowMcpServers`; php: `allowMCPServers`; csharp: `AllowMcpServers`; go: `AllowMCPServers`) to `true` in the environment’s networking turns this check off.

Create the researcher, which declares the GitHub MCP server, and the agent that delegates to the researcher:

<CodeGroup defaultLanguage="CLI">
  ```bash cURL
  # Create the researcher
  curl --fail-with-body -sS https://api.anthropic.com/v1/agents \
    -H "x-api-key: $ANTHROPIC_API_KEY" \
    -H "anthropic-version: 2026-10-21" \
    -H "anthropic-beta: managed-agents-2026-04-01" \
    -H "content-type: application/json" \
    -d '{
      "name": "researcher",
      "model": "claude-haiku-5-5",
      "mcp_servers": [{"type": "url", "name": "github", "url": "https://api.githubcopilot.com/mcp/"}],
      "tools": [{"type": "mcp_toolset", "mcp_server_name": "github"}]
    }'

  # Create the agent that delegates to it: research_agent_id is the ID from the first response
  curl --fail-with-body -sS https://api.anthropic.com/v1/agents \
    -H "x-api-key: $ANTHROPIC_API_KEY" \
    -H "anthropic-version: 2026-10-21" \
    -H "anthropic-beta: managed-agents-2026-04-01" \
    -H "content-type: application/json" \
    -d '{
      "name": "lead",
      "model": "claude-opus-5-6",
      "tools": [{"type": "agent_toolset_20260401"}],
      "multiagent": {
        "type": "multiagent_20261001",
        "subagents": {
          "type": "enabled",
          "predefined_agents": [{"type": "agent", "id": "'"$research_agent_id"'"}]
        }
      }
    }'
  ```

  <CodeGroupItem>
    ```bash CLI
    ant apply lead.md researcher.md
    ```

    <File filename="lead.md">
      ```markdown
      ---
      name: lead
      model: claude-opus-5-6
      tools:
        - type: agent_toolset_20260401
      multiagent:
        type: multiagent_20261001
        subagents:
          type: enabled
          predefined_agents: # ant apply replaces each path with {type: agent, id, version}
            - ./researcher.md
      ---
      ```
    </File>

    <File filename="researcher.md">
      ```markdown
      ---
      name: researcher
      model: claude-haiku-5-5
      mcp_servers:
        - type: url
          name: github
          url: https://api.githubcopilot.com/mcp/
      tools:
        - type: mcp_toolset
          mcp_server_name: github
      ---
      ```
    </File>
  </CodeGroupItem>

  ```python Python
  research_agent = client.beta.agents.create(
      name="researcher",
      model="claude-haiku-5-5",
      mcp_servers=[
          {"type": "url", "name": "github", "url": "https://api.githubcopilot.com/mcp/"},
      ],
      tools=[{"type": "mcp_toolset", "mcp_server_name": "github"}],
  )

  lead_agent = client.beta.agents.create(
      name="lead",
      model="claude-opus-5-6",
      tools=[{"type": "agent_toolset_20260401"}],
      multiagent={
          "type": "multiagent_20261001",
          "subagents": {
              "type": "enabled",
              "predefined_agents": [{"type": "agent", "id": research_agent.id}],
          },
      },
  )
  ```

  ```typescript TypeScript
  const researchAgent = await client.beta.agents.create({
    name: "researcher",
    model: "claude-haiku-5-5",
    mcp_servers: [{ type: "url", name: "github", url: "https://api.githubcopilot.com/mcp/" }],
    tools: [{ type: "mcp_toolset", mcp_server_name: "github" }]
  });

  const leadAgent = await client.beta.agents.create({
    name: "lead",
    model: "claude-opus-5-6",
    tools: [{ type: "agent_toolset_20260401" }],
    multiagent: {
      type: "multiagent_20261001",
      subagents: {
        type: "enabled",
        predefined_agents: [{ type: "agent", id: researchAgent.id }]
      }
    }
  });
  ```

  ```csharp C#
  var researchAgent = await client.Beta.Agents.Create(new()
  {
      Name = "researcher",
      Model = BetaManagedAgentsModel.ClaudeHaiku5_5,
      McpServers =
      [
          new()
          {
              Name = "github",
              Url = "https://api.githubcopilot.com/mcp/",
          },
      ],
      Tools = [new BetaManagedAgentsMcpToolsetParams { McpServerName = "github" }],
  });

  var leadAgent = await client.Beta.Agents.Create(new()
  {
      Name = "lead",
      Model = BetaManagedAgentsModel.ClaudeOpus5_6,
      Tools = [new BetaManagedAgentsAgentToolset20260401Params()],
      Multiagent = new BetaManagedAgentsMultiagent20261001Params
      {
          Subagents = new BetaManagedAgentsMultiagentSubagentsEnabledParams
          {
              PredefinedAgents = [new BetaManagedAgentsAgentParams { ID = researchAgent.ID }],
          },
      },
  });
  ```

  ```go Go
  researcher, err := client.Beta.Agents.New(ctx, anthropic.BetaAgentNewParams{
  	Name:  "researcher",
  	Model: anthropic.BetaManagedAgentsModelConfigParams{ID: anthropic.BetaManagedAgentsModelClaudeHaiku5_5},
  	MCPServers: []anthropic.BetaManagedAgentsURLMCPServerParams{{
  		Name: "github",
  		URL:  "https://api.githubcopilot.com/mcp/",
  	}},
  	Tools: []anthropic.BetaAgentNewParamsToolUnion{{
  		OfMCPToolset: &anthropic.BetaManagedAgentsMCPToolsetParams{
  			MCPServerName: "github",
  		},
  	}},
  })
  if err != nil {
  	panic(err)
  }

  leadAgent, err := client.Beta.Agents.New(ctx, anthropic.BetaAgentNewParams{
  	Name:  "lead",
  	Model: anthropic.BetaManagedAgentsModelConfigParams{ID: anthropic.BetaManagedAgentsModelClaudeOpus5_6},
  	Tools: []anthropic.BetaAgentNewParamsToolUnion{{
  		OfAgentToolset20260401: &anthropic.BetaManagedAgentsAgentToolset20260401Params{},
  	}},
  	Multiagent: anthropic.BetaManagedAgentsMultiagentParamsUnion{
  		OfMultiagent20261001: &anthropic.BetaManagedAgentsMultiagent20261001Params{
  			Subagents: anthropic.BetaManagedAgentsMultiagentSubagentsParamsUnion{
  				OfEnabled: &anthropic.BetaManagedAgentsMultiagentSubagentsEnabledParams{
  					PredefinedAgents: []anthropic.BetaManagedAgentsMultiagentPredefinedAgentParamsUnion{{
  						OfBetaManagedAgentsAgent: &anthropic.BetaManagedAgentsAgentParams{
  							ID: researcher.ID,
  						},
  					}},
  				},
  			},
  		},
  	},
  })
  if err != nil {
  	panic(err)
  }
  ```

  ```java Java
  var researcher = client.beta().agents().create(
      AgentCreateParams.builder()
          .name("researcher")
          .model(BetaManagedAgentsModel.CLAUDE_HAIKU_5_5)
          .addMcpServer(BetaManagedAgentsUrlMcpServerParams.builder()
              .name("github")
              .url("https://api.githubcopilot.com/mcp/")
              .build())
          .addTool(BetaManagedAgentsMcpToolsetParams.builder()
              .mcpServerName("github")
              .build())
          .build()
  );

  var leadAgent = client.beta().agents().create(
      AgentCreateParams.builder()
          .name("lead")
          .model(BetaManagedAgentsModel.CLAUDE_OPUS_5_6)
          .addTool(BetaManagedAgentsAgentToolset20260401Params.builder().build())
          .multiagent(BetaManagedAgentsMultiagent20261001Params.builder()
              .subagents(BetaManagedAgentsMultiagentSubagentsEnabledParams.builder()
                  .addPredefinedAgent(BetaManagedAgentsAgentParams.builder()
                      .id(researcher.id())
                      .build())
                  .build())
              .build())
          .build()
  );
  ```

  ```php PHP
  $researchAgent = $client->beta->agents->create(
      name: 'researcher',
      model: 'claude-haiku-5-5',
      mcpServers: [
          ['type' => 'url', 'name' => 'github', 'url' => 'https://api.githubcopilot.com/mcp/'],
      ],
      tools: [
          ['type' => 'mcp_toolset', 'mcp_server_name' => 'github'],
      ],
  );

  $leadAgent = $client->beta->agents->create(
      name: 'lead',
      model: 'claude-opus-5-6',
      tools: [
          ['type' => 'agent_toolset_20260401'],
      ],
      multiagent: [
          'type' => 'multiagent_20261001',
          'subagents' => [
              'type' => 'enabled',
              'predefined_agents' => [
                  ['type' => 'agent', 'id' => $researchAgent->id],
              ],
          ],
      ],
  );
  ```

  ```ruby Ruby
  research_agent = client.beta.agents.create(
    name: "researcher",
    model: Anthropic::Beta::BetaManagedAgentsModel::CLAUDE_HAIKU_5_5,
    mcp_servers: [
      {type: "url", name: "github", url: "https://api.githubcopilot.com/mcp/"}
    ],
    tools: [
      {type: "mcp_toolset", mcp_server_name: "github"}
    ]
  )

  lead_agent = client.beta.agents.create(
    name: "lead",
    model: Anthropic::Beta::BetaManagedAgentsModel::CLAUDE_OPUS_5_6,
    tools: [
      {type: "agent_toolset_20260401"}
    ],
    multiagent: {
      type: "multiagent_20261001",
      subagents: {
        type: "enabled",
        predefined_agents: [
          {type: "agent", id: research_agent.id}
        ]
      }
    }
  )
  ```

  ```rust Rust
  let github = BetaManagedAgentsUrlMcpServerParams::builder()
      .name("github")
      .url("https://api.githubcopilot.com/mcp/")
      .build();
  let params = AgentCreateParams::builder()
      .name("researcher")
      .model(BetaManagedAgentsModel::ClaudeHaiku5_5)
      .add_mcp_server(github)
      .add_tool(BetaManagedAgentsAgentToolParams::mcp_toolset("github"))
      .build();
  let research_agent = client.beta().agents().create(params).await?;

  let subagents = BetaManagedAgentsMultiagentSubagentsEnabledParams::new()
      .add_predefined_agent(BetaManagedAgentsAgentParams::new(&research_agent.id));
  let params = AgentCreateParams::builder()
      .name("lead")
      .model(BetaManagedAgentsModel::ClaudeOpus5_6)
      .add_tool(BetaManagedAgentsAgentToolParams::agent_toolset_20260401())
      .multiagent(BetaManagedAgentsMultiagent20261001Params::new().subagents(subagents))
      .build();
  let lead_agent = client.beta().agents().create(params).await?;
  ```

  ```hcl Terraform
  resource "anthropic_beta_agent" "researcher" {
    name  = "researcher"
    model = { id = "claude-haiku-5-5" }
    mcp_servers = [
      { url = { name = "github", url = "https://api.githubcopilot.com/mcp/" } },
    ]
    tools = [
      {
        mcp_toolset = {
          mcp_server_name = "github"
        }
      },
    ]
  }

  resource "anthropic_beta_agent" "lead" {
    name  = "lead"
    model = { id = "claude-opus-5-6" }
    tools = [
      { agent_toolset_20260401 = {} },
    ]
    multiagent = {
      multiagent_20261001 = {
        subagents = {
          enabled = {
            predefined_agents = [
              { agent = { id = anthropic_beta_agent.researcher.id, version = anthropic_beta_agent.researcher.version } },
            ]
          }
        }
      }
    }
  }
  ```
</CodeGroup>

Then create the session with the vault that holds the GitHub credential:

<CodeGroup>
  ```bash cURL
  curl --fail-with-body -sS https://api.anthropic.com/v1/sessions \
    -H "x-api-key: $ANTHROPIC_API_KEY" \
    -H "anthropic-version: 2026-10-21" \
    -H "anthropic-beta: managed-agents-2026-04-01" \
    -H "content-type: application/json" \
    -d '{
      "agent": "'"$lead_agent_id"'",
      "environment_id": "'"$environment_id"'",
      "vault_ids": ["'"$vault_id"'"]
    }'
  ```

  ```bash CLI
  ant beta:sessions create \
    --agent "$lead_agent_id" \
    --environment-id "$environment_id" \
    --vault-id "$vault_id"
  ```

  ```python Python
  session = client.beta.sessions.create(
      agent=lead_agent.id,
      environment_id=environment.id,
      vault_ids=[vault.id],
  )
  print(session.id)
  ```

  ```typescript TypeScript
  const session = await client.beta.sessions.create({
    agent: leadAgent.id,
    environment_id: environment.id,
    vault_ids: [vault.id]
  });
  console.log(session.id);
  ```

  ```csharp C#
  var session = await client.Beta.Sessions.Create(new()
  {
      Agent = leadAgent.ID,
      EnvironmentID = environment.ID,
      VaultIds = [vault.ID],
  });
  Console.WriteLine(session.ID);
  ```

  ```go Go
  session, err := client.Beta.Sessions.New(ctx, anthropic.BetaSessionNewParams{
  	Agent: anthropic.BetaSessionNewParamsAgentUnion{
  		OfString: anthropic.String(leadAgent.ID),
  	},
  	EnvironmentID: environment.ID,
  	VaultIDs:      []string{vault.ID},
  })
  if err != nil {
  	panic(err)
  }
  fmt.Println(session.ID)
  ```

  ```java Java
  var session = client.beta().sessions().create(SessionCreateParams.builder()
      .agent(leadAgent.id())
      .environmentId(environment.id())
      .vaultIds(List.of(vault.id()))
      .build());
  IO.println(session.id());
  ```

  ```php PHP
  $session = $client->beta->sessions->create(
      agent: $leadAgent->id,
      environmentID: $environment->id,
      vaultIDs: [$vault->id],
  );
  echo "{$session->id}\n";
  ```

  ```ruby Ruby
  session = client.beta.sessions.create(
    agent: lead_agent.id,
    environment_id: environment.id,
    vault_ids: [vault.id]
  )
  puts session.id
  ```

  ```rust Rust
  let params = SessionCreateParams::builder()
      .agent(&lead_agent.id)
      .environment_id(&environment.id)
      .add_vault_id(&vault.id)
      .build();
  let session = client.beta().sessions().create(params).await?;
  println!("{}", session.id);
  ```
</CodeGroup>

In this example, only the researcher declares the GitHub MCP server, so the agent that the session runs does not have access. The session’s `vault_ids` (java: `vaultIds`; php: `vaultIDs`; csharp: `VaultIds`; go: `VaultIDs`) supply the GitHub credential to the researcher’s thread.

<Tip>
  If an agent’s MCP calls fail to authenticate after you declare the server, confirm the credential’s `mcp_server_url` (java: `mcpServerUrl`; php: `mcpServerURL`; csharp: `McpServerUrl`; go: `MCPServerURL`) refers to the same server as the agent’s `mcp_servers[].url` (java, php: `mcpServers[].url`; csharp: `McpServers[].Url`; go: `MCPServers[].URL`). Both URLs are normalized before matching (scheme and host lowercased, default ports and trailing slashes stripped), so differences in host casing, a default port, or a trailing slash don’t prevent a match; a different path, subdomain, or non-default port does.
</Tip>

### Threads

Each agent’s session thread has its own event stream. To list, interrupt, or archive threads, read their events, and handle tool permissions across them, see [Session threads](https://platform.claude.com/docs/en/managed-agents/session-threads).

## Dynamic workflows

With dynamic workflows, an agent can take on work with many pieces, such as reviewing hundreds of documents or cross-checking many sources. The agent writes a **workflow:** a program that runs many agents in phases and combines what they return. The server runs it in the background as a **workflow run**, while the agent keeps working or ends its turn. You turn dynamic workflows on or off with the `workflows` (csharp, go: `Workflows`) setting in the agent’s `multiagent` (csharp, go: `Multiagent`) block. A run’s agents can work at the same time, so a long task can complete sooner than if one agent did each piece in turn.

* **How a run starts:** You describe the work in a `user.message`. From that, the agent determines whether and when to start a run, so there’s no additional API call. Instead, you influence the agent’s determination by describing when to use a run in `user.message` or in the agent’s system prompt. (Permission policies apply to the tools that a run’s agents call, not to starting the run.)
* **Which agents it uses:** [Inline agents](https://platform.claude.com/docs/en/managed-agents/multiagent-orchestration#predefined-and-inline-agents) that the workflow defines, predefined agents that you list in the `predefined_agents` (java, php: `predefinedAgents`; csharp, go: `PredefinedAgents`) list of `workflows` (csharp, go: `Workflows`), or both. If you list none, the workflow defines them all. An inline agent uses the model of the agent that the session runs. To let a run use another model for some of its agents, create them as agents and list them in the `predefined_agents` (java, php: `predefinedAgents`; csharp, go: `PredefinedAgents`) list of `workflows` (csharp, go: `Workflows`).
* **How you follow it:** Run events arrive on the session’s event stream, and each agent in the run works in a [session thread](https://platform.claude.com/docs/en/managed-agents/session-threads) that you can list, read, and stream. See [Workflow runs](https://platform.claude.com/docs/en/managed-agents/workflow-runs) for the events, interrupts, [limits](https://platform.claude.com/docs/en/managed-agents/workflow-runs#limits), and [what a run’s threads show](https://platform.claude.com/docs/en/managed-agents/workflow-runs#a-runs-threads).

These complete examples use dynamic workflows:

* In the [Knowledge wiki with a dynamic workflow](https://github.com/anthropics/claude-quickstarts/tree/main/managed-agents/knowledge-wiki) quickstart on GitHub, a workflow run builds a wiki in a [memory store](https://platform.claude.com/docs/en/managed-agents/memory) from source documents.
* In the [Dreaming with a dynamic workflow](https://platform.claude.com/cookbook/managed-agents-cma-dreaming-with-a-dynamic-workflow) recipe in the Claude Cookbook, a workflow run distills past session transcripts into a memory store.

### Turn on dynamic workflows

When [defining your agent](https://platform.claude.com/docs/en/managed-agents/agent-setup), set `multiagent.type` to `"multiagent_20261001"` and enable `workflows` (csharp, go: `Workflows`). Dynamic workflows and delegating (`subagents` (csharp, go: `Subagents`)) are both on by default with this type. For dynamic workflows only, also set `subagents` (csharp, go: `Subagents`) to `{"type": "disabled"}`.

Before you change an existing agent’s `multiagent.type`, see [how to move an agent to this type](https://platform.claude.com/docs/en/managed-agents/multiagent-orchestration#move-from-the-coordinator-type).

This example also disables web search and web fetch, because reviewing contracts doesn’t use the web:

<CodeGroup defaultLanguage="CLI">
  ```bash cURL
  curl -fsS https://api.anthropic.com/v1/agents \
    -H "x-api-key: $ANTHROPIC_API_KEY" \
    -H "anthropic-version: 2026-10-21" \
    -H "anthropic-beta: managed-agents-2026-04-01" \
    -H "content-type: application/json" \
    -d '{
      "name": "Contract Reviewer",
      "model": "claude-opus-5-6",
      "system": "You review contracts. When you are asked to review more than a few contracts, start a workflow run that reads them in parallel and combines the findings. Review one or two contracts yourself, without a run.",
      "tools": [
        {
          "type": "agent_toolset_20260401",
          "configs": [
            {"name": "web_search", "enabled": false},
            {"name": "web_fetch", "enabled": false}
          ]
        }
      ],
      "multiagent": {"type": "multiagent_20261001", "workflows": {"type": "enabled"}}
    }'
  ```

  <CodeGroupItem>
    ```bash CLI
    ant apply contract-reviewer.md
    ```

    <File filename="contract-reviewer.md">
      ```markdown
      ---
      name: Contract Reviewer
      model: claude-opus-5-6
      tools:
        - type: agent_toolset_20260401
          configs:
            - name: web_search
              enabled: false
            - name: web_fetch
              enabled: false
      multiagent:
        type: multiagent_20261001
        workflows:
          type: enabled
      ---

      You review contracts. When you're asked to review more than a few contracts, start a workflow run that reads them in parallel and combines the findings. Review one or two contracts yourself, without a run.
      ```
    </File>
  </CodeGroupItem>

  ```python Python
  agent = client.beta.agents.create(
      name="Contract Reviewer",
      model="claude-opus-5-6",
      system="You review contracts. When you're asked to review more than a few contracts, start a workflow run that reads them in parallel and combines the findings. Review one or two contracts yourself, without a run.",
      tools=[
          {
              "type": "agent_toolset_20260401",
              "configs": [
                  {"name": "web_search", "enabled": False},
                  {"name": "web_fetch", "enabled": False},
              ],
          },
      ],
      multiagent={"type": "multiagent_20261001", "workflows": {"type": "enabled"}},
  )
  ```

  ```typescript TypeScript
  const agent = await client.beta.agents.create({
    name: "Contract Reviewer",
    model: "claude-opus-5-6",
    system:
      "You review contracts. When you're asked to review more than a few contracts, start a workflow run that reads them in parallel and combines the findings. Review one or two contracts yourself, without a run.",
    tools: [
      {
        type: "agent_toolset_20260401",
        configs: [
          { name: "web_search", enabled: false },
          { name: "web_fetch", enabled: false }
        ]
      }
    ],
    multiagent: { type: "multiagent_20261001", workflows: { type: "enabled" } }
  });
  ```

  ```csharp C#
  var agent = await client.Beta.Agents.Create(new()
  {
      Name = "Contract Reviewer",
      Model = BetaManagedAgentsModel.ClaudeOpus5_6,
      System = "You review contracts. When you're asked to review more than a few contracts, start a workflow run that reads them in parallel and combines the findings. Review one or two contracts yourself, without a run.",
      Tools =
      [
          new BetaManagedAgentsAgentToolset20260401Params
          {
              Configs =
              [
                  new BetaManagedAgentsWebSearchToolConfigParams { Enabled = false },
                  new BetaManagedAgentsWebFetchToolConfigParams { Enabled = false },
              ],
          },
      ],
      Multiagent = new BetaManagedAgentsMultiagent20261001Params
      {
          Workflows = new BetaManagedAgentsMultiagentWorkflowsEnabledParams(),
      },
  });
  ```

  ```go Go
  agent, err := client.Beta.Agents.New(ctx, anthropic.BetaAgentNewParams{
  	Name:   "Contract Reviewer",
  	Model:  anthropic.BetaManagedAgentsModelConfigParams{ID: anthropic.BetaManagedAgentsModelClaudeOpus5_6},
  	System: anthropic.String("You review contracts. When you're asked to review more than a few contracts, start a workflow run that reads them in parallel and combines the findings. Review one or two contracts yourself, without a run."),
  	Tools: []anthropic.BetaAgentNewParamsToolUnion{{
  		OfAgentToolset20260401: &anthropic.BetaManagedAgentsAgentToolset20260401Params{
  			Configs: []anthropic.BetaManagedAgentsAgentToolConfigParamsUnion{
  				{OfWebSearch: &anthropic.BetaManagedAgentsWebSearchToolConfigParams{
  					Enabled: anthropic.Bool(false),
  				}},
  				{OfWebFetch: &anthropic.BetaManagedAgentsWebFetchToolConfigParams{
  					Enabled: anthropic.Bool(false),
  				}},
  			},
  		},
  	}},
  	Multiagent: anthropic.BetaManagedAgentsMultiagentParamsUnion{
  		OfMultiagent20261001: &anthropic.BetaManagedAgentsMultiagent20261001Params{
  			Workflows: anthropic.BetaManagedAgentsMultiagentWorkflowsParamsUnion{
  				OfEnabled: &anthropic.BetaManagedAgentsMultiagentWorkflowsEnabledParams{},
  			},
  		},
  	},
  })
  if err != nil {
  	panic(err)
  }
  ```

  ```java Java
  var agent = client.beta().agents().create(
      AgentCreateParams.builder()
          .name("Contract Reviewer")
          .model(BetaManagedAgentsModel.CLAUDE_OPUS_5_6)
          .system("You review contracts. When you're asked to review more than a few contracts, start a workflow run that reads them in parallel and combines the findings. Review one or two contracts yourself, without a run.")
          .addTool(BetaManagedAgentsAgentToolset20260401Params.builder()
              .addConfig(BetaManagedAgentsWebSearchToolConfigParams.builder()
                  .enabled(false)
                  .build())
              .addConfig(BetaManagedAgentsWebFetchToolConfigParams.builder()
                  .enabled(false)
                  .build())
              .build())
          .multiagent(BetaManagedAgentsMultiagent20261001Params.builder()
              .workflows(BetaManagedAgentsMultiagentWorkflowsEnabledParams.builder().build())
              .build())
          .build()
  );
  ```

  ```php PHP
  use Anthropic\Beta\Agents\BetaManagedAgentsAgentToolset20260401Params;
  use Anthropic\Beta\Agents\BetaManagedAgentsModel;
  use Anthropic\Beta\Agents\BetaManagedAgentsWebFetchToolConfigParams;
  use Anthropic\Beta\Agents\BetaManagedAgentsWebSearchToolConfigParams;

  $agent = $client->beta->agents->create(
      name: 'Contract Reviewer',
      model: BetaManagedAgentsModel::CLAUDE_OPUS_5_6,
      system: "You review contracts. When you're asked to review more than a few contracts, start a workflow run that reads them in parallel and combines the findings. Review one or two contracts yourself, without a run.",
      tools: [
          BetaManagedAgentsAgentToolset20260401Params::with(
              configs: [
                  BetaManagedAgentsWebSearchToolConfigParams::with(enabled: false),
                  BetaManagedAgentsWebFetchToolConfigParams::with(enabled: false),
              ],
          ),
      ],
      multiagent: ['type' => 'multiagent_20261001', 'workflows' => ['type' => 'enabled']],
  );
  ```

  ```ruby Ruby
  agent = client.beta.agents.create(
    name: "Contract Reviewer",
    model: Anthropic::Beta::BetaManagedAgentsModel::CLAUDE_OPUS_5_6,
    system_: "You review contracts. When you're asked to review more than a few contracts, start a workflow run that reads them in parallel and combines the findings. Review one or two contracts yourself, without a run.",
    tools: [
      {
        type: "agent_toolset_20260401",
        configs: [
          {name: "web_search", enabled: false},
          {name: "web_fetch", enabled: false}
        ]
      }
    ],
    multiagent: {type: "multiagent_20261001", workflows: {type: "enabled"}}
  )
  ```

  ```rust Rust
  let system = "You review contracts. When you're asked to review more than a few contracts, \
                start a workflow run that reads them in parallel and combines the findings. \
                Review one or two contracts yourself, without a run.";
  let toolset = BetaManagedAgentsAgentToolset20260401Params::new()
      .add_config(BetaManagedAgentsWebSearchToolConfigParams::new().enabled(false))
      .add_config(BetaManagedAgentsWebFetchToolConfigParams::new().enabled(false));
  let multiagent = BetaManagedAgentsMultiagent20261001Params::new()
      .workflows(BetaManagedAgentsMultiagentWorkflowsParams::enabled());
  let params = AgentCreateParams::builder()
      .name("Contract Reviewer")
      .model(BetaManagedAgentsModel::ClaudeOpus5_6)
      .system(system)
      .add_tool(toolset)
      .multiagent(multiagent)
      .build();
  let agent = client.beta().agents().create(params).await?;
  ```

  ```hcl Terraform
  resource "anthropic_beta_agent" "contract_reviewer" {
    name   = "Contract Reviewer"
    model  = { id = "claude-opus-5-6" }
    system = "You review contracts. When you're asked to review more than a few contracts, start a workflow run that reads them in parallel and combines the findings. Review one or two contracts yourself, without a run."
    tools = [
      {
        agent_toolset_20260401 = {
          configs = [
            { web_search = { enabled = false } },
            { web_fetch = { enabled = false } },
          ]
        }
      },
    ]
    multiagent = {
      multiagent_20261001 = {
        workflows = { enabled = {} }
      }
    }
  }
  ```
</CodeGroup>

To let a workflow use agents you’ve already created, list them in `workflows.predefined_agents`. The `subagents` and `advisor` settings go in the same `multiagent` block. To list subagents, see [Delegate to subagents](https://platform.claude.com/docs/en/managed-agents/multiagent-orchestration#delegate-to-subagents). To set an advisor, see [Give the session an advisor](https://platform.claude.com/docs/en/managed-agents/multiagent-orchestration#give-the-session-an-advisor). This agent lets a workflow use one agent you created, lists two subagents, and has an advisor:

```json
{
  "multiagent": {
    "type": "multiagent_20261001",
    "workflows": {
      "type": "enabled",
      "predefined_agents": [{ "type": "agent", "id": "agent_01Lm4cV8yQ2tNs7XbKdR5h" }]
    },
    "subagents": {
      "type": "enabled",
      "predefined_agents": [
        { "type": "agent", "id": "agent_01J8XkN5uT3vHpLqRfWdY2" },
        { "type": "agent", "id": "agent_01HqR2k7vXbZ9mNpL3wYcT" }
      ]
    },
    "advisor": { "type": "enabled", "model": "claude-opus-5-6" }
  }
}
```

Each setting is enabled or disabled on its own:

| Setting | What it turns on | Agents go in | Default |
| ----- | ----- | ----- | ----- |
| `workflows` | Dynamic workflows | `workflows.predefined_agents`, up to 20 | Enabled |
| `subagents` | Delegating to subagents: the agents you list, and agents the agent defines itself | `subagents.predefined_agents`, up to 20 | Enabled |
| `advisor` | An advisor model | None. Set `model`. | Disabled |

For what goes in each list, and for how to allow only the agents that you list, see [Predefined and inline agents](https://platform.claude.com/docs/en/managed-agents/multiagent-orchestration#predefined-and-inline-agents).

Keep the following in mind:

* **Updating:** An update that keeps the `multiagent_20261001` type changes only what it sends:

  * A setting or field you leave out keeps its stored value.
  * A setting or field you send as `null` takes its default, and so does everything inside it, whatever you had stored.
  * A `predefined_agents` (java, php: `predefinedAgents`; csharp, go: `PredefinedAgents`) list you send replaces the stored list.
  * A setting you send with a different `type` replaces the stored setting, and the fields you leave out of it take their defaults.
  * Every object you send needs its `type`, and an enabled `advisor` (csharp, go: `Advisor`) needs its `model` (csharp, go: `Model`).

* **Turning it off:** Set `workflows` (csharp, go: `Workflows`) to `{"type": "disabled"}`. It stays off until an update turns it on again. Sending `null` turns it on, because its default is enabled. The same applies to `subagents` (csharp, go: `Subagents`).

* **Existing sessions:** A session copies the setting when it is created, so changing the agent later doesn’t change a session that already exists.

* **Agents you can list:** An agent that has `multiagent` (csharp, go: `Multiagent`) set can’t be listed as a subagent of another agent, or in the `predefined_agents` (java, php: `predefinedAgents`; csharp, go: `PredefinedAgents`) list of `workflows` (csharp, go: `Workflows`) in another agent. An agent can list itself in either list with `{"type": "self"}`, which reads back as its own `id` and `version`.

* **Tool names:** The `ant__` prefix is reserved. If your agent already has a custom tool whose name starts with `ant__`, an update fails with a 400 error until you send `tools` (csharp, go: `Tools`) without that name. A new session is refused with a 400 error too if its agent, or an agent in either list, has such a tool. Rename or remove the tool in the same update that turns dynamic workflows on. See [Custom tools](https://platform.claude.com/docs/en/managed-agents/tools#custom-tools).

* **Budget:** Set a [session budget](https://platform.claude.com/docs/en/managed-agents/budgets) when you create the session to cap the session’s spend, runs included; you can’t add one to an existing session. Runs pause when the session reaches the budget, and runs that the budget paused resume when you raise or remove it, unless an interrupt also paused them. See [Cost and budgets](https://platform.claude.com/docs/en/managed-agents/workflow-runs#cost-and-budgets).

### Tell the agent when to use a run

Turning dynamic workflows on gives the agent the ability to start workflow runs. The agent determines when to start one. To guide that choice, add an instruction such as the following to the agent’s system prompt. The contract-review agent in [Turn on dynamic workflows](https://platform.claude.com/docs/en/managed-agents/multiagent-orchestration#turn-on-dynamic-workflows) uses this system prompt:

```text wrap
You review contracts. When you're asked to review more than a few contracts, start a workflow run that reads them in parallel and combines the findings. Review one or two contracts yourself, without a run.
```

To adapt it, name the tasks in your agent’s domain that call for a run, and the small tasks the agent should do itself. You can also guide how a run does the work, as in these examples:

* **How to split the work:** “In a run, use one agent per contract. Then have a second agent review every contract, not only the ones where the first agent found something, and look for what the first agent missed. Anything that fails the review gets redone and reviewed again.”
* **What to do when an agent fails:** “One agent failing must not fail the run. If an agent fails to read a contract, list that contract as not covered. When the run ends, tell me which contracts weren’t covered.”
* **A time limit:** “Give the run a one-hour time limit.”
* **Plan first:** “Before you start a run, describe its phases and how many agents each one runs. Then wait for my go-ahead.” There’s no approval step before a run starts, so nothing enforces this.

Keep runs to the tasks that need them, because every agent in a run uses tokens.

Then [create a session](https://platform.claude.com/docs/en/managed-agents/sessions) with the agent, as you would with any agent, and describe the work in a `user.message`. You can also ask for a run in that message.

For a run’s events, interrupting a session with runs open, what changes while a run is open, and budgets and limits, see [Workflow runs](https://platform.claude.com/docs/en/managed-agents/workflow-runs).

## Give the session an advisor

An enabled `advisor` (csharp, go: `Advisor`) setting in the agent’s `multiagent` (csharp, go: `Multiagent`) block gives the session’s primary thread an **advisor:** a model it can consult mid-turn for strategic guidance, such as planning an approach, moving past an obstacle, or reviewing work before finishing. The setting is disabled by default. To enable it, set `advisor` (csharp, go: `Advisor`) to `{"type": "enabled", "model": "..."}`, which has exactly two fields, `type` and `model`:

<CodeGroup defaultLanguage="CLI">
  ```bash cURL
  curl -fsS https://api.anthropic.com/v1/agents \
    -H "x-api-key: $ANTHROPIC_API_KEY" \
    -H "anthropic-version: 2026-10-21" \
    -H "anthropic-beta: managed-agents-2026-04-01" \
    -H "content-type: application/json" \
    -d '{
      "name": "Backend engineer",
      "model": "claude-sonnet-5",
      "system": "You implement backend features end to end. Consult the advisor before major backend design decisions.",
      "multiagent": {
        "type": "multiagent_20261001",
        "advisor": {"type": "enabled", "model": "claude-opus-5-6"}
      }
    }'
  ```

  <CodeGroupItem>
    ```bash CLI
    ant apply backend-engineer.md
    ```

    <File filename="backend-engineer.md">
      ```markdown
      ---
      name: Backend engineer
      model: claude-sonnet-5
      multiagent:
        type: multiagent_20261001
        advisor:
          type: enabled
          model: claude-opus-5-6
      ---

      You implement backend features end to end. Consult the advisor before major backend design decisions.
      ```
    </File>
  </CodeGroupItem>

  ```python Python
  agent = client.beta.agents.create(
      name="Backend engineer",
      model="claude-sonnet-5",
      system="You implement backend features end to end. Consult the advisor before major backend design decisions.",
      multiagent={
          "type": "multiagent_20261001",
          "advisor": {"type": "enabled", "model": "claude-opus-5-6"},
      },
  )
  print(agent.id)
  ```

  ```typescript TypeScript
  const agent = await client.beta.agents.create({
    name: "Backend engineer",
    model: "claude-sonnet-5",
    system:
      "You implement backend features end to end. Consult the advisor before major backend design decisions.",
    multiagent: {
      type: "multiagent_20261001",
      advisor: { type: "enabled", model: "claude-opus-5-6" }
    }
  });
  console.log(agent.id);
  ```

  ```csharp C#
  var agent = await client.Beta.Agents.Create(new()
  {
      Name = "Backend engineer",
      Model = BetaManagedAgentsModel.ClaudeSonnet5,
      System = "You implement backend features end to end. Consult the advisor before major backend design decisions.",
      Multiagent = new BetaManagedAgentsMultiagent20261001Params
      {
          Advisor = new BetaManagedAgentsMultiagentAdvisorEnabledParams { Model = "claude-opus-5-6" },
      },
  });
  Console.WriteLine(agent.ID);
  ```

  ```go Go
  agent, err := client.Beta.Agents.New(ctx, anthropic.BetaAgentNewParams{
  	Name:   "Backend engineer",
  	Model:  anthropic.BetaManagedAgentsModelConfigParams{ID: anthropic.BetaManagedAgentsModelClaudeSonnet5},
  	System: anthropic.String("You implement backend features end to end. Consult the advisor before major backend design decisions."),
  	Multiagent: anthropic.BetaManagedAgentsMultiagentParamsUnion{
  		OfMultiagent20261001: &anthropic.BetaManagedAgentsMultiagent20261001Params{
  			Advisor: anthropic.BetaManagedAgentsMultiagentAdvisorParamsUnion{
  				OfEnabled: &anthropic.BetaManagedAgentsMultiagentAdvisorEnabledParams{
  					Model: "claude-opus-5-6",
  				},
  			},
  		},
  	},
  })
  if err != nil {
  	panic(err)
  }
  fmt.Println(agent.ID)
  ```

  ```java Java
  var agent = client.beta().agents().create(
      AgentCreateParams.builder()
          .name("Backend engineer")
          .model(BetaManagedAgentsModel.CLAUDE_SONNET_5)
          .system("You implement backend features end to end. Consult the advisor before major backend design decisions.")
          .multiagent(BetaManagedAgentsMultiagent20261001Params.builder()
              .advisor(BetaManagedAgentsMultiagentAdvisorEnabledParams.builder()
                  .model("claude-opus-5-6")
                  .build())
              .build())
          .build()
  );
  IO.println(agent.id());
  ```

  ```php PHP
  $agent = $client->beta->agents->create(
      name: 'Backend engineer',
      model: BetaManagedAgentsModel::CLAUDE_SONNET_5,
      system: 'You implement backend features end to end. Consult the advisor before major backend design decisions.',
      multiagent: [
          'type' => 'multiagent_20261001',
          'advisor' => ['type' => 'enabled', 'model' => 'claude-opus-5-6'],
      ],
  );
  echo $agent->id, PHP_EOL;
  ```

  ```ruby Ruby
  agent = client.beta.agents.create(
    name: "Backend engineer",
    model: Anthropic::Beta::BetaManagedAgentsModel::CLAUDE_SONNET_5,
    system_: "You implement backend features end to end. Consult the advisor before major backend design decisions.",
    multiagent: {
      type: "multiagent_20261001",
      advisor: {type: "enabled", model: "claude-opus-5-6"}
    }
  )
  puts agent.id
  ```

  ```rust Rust
  let system = "You implement backend features end to end. \
                Consult the advisor before major backend design decisions.";
  let advisor = BetaManagedAgentsMultiagentAdvisorParams::enabled("claude-opus-5-6");
  let params = AgentCreateParams::builder()
      .name("Backend engineer")
      .model(BetaManagedAgentsModel::ClaudeSonnet5)
      .system(system)
      .multiagent(BetaManagedAgentsMultiagent20261001Params::new().advisor(advisor))
      .build();
  let agent = client.beta().agents().create(params).await?;
  println!("{}", agent.id);
  ```

  ```hcl Terraform
  resource "anthropic_beta_agent" "backend_engineer" {
    name   = "Backend engineer"
    model  = { id = "claude-sonnet-5" }
    system = "You implement backend features end to end. Consult the advisor before major backend design decisions."
    multiagent = {
      multiagent_20261001 = {
        advisor = {
          enabled = {
            model = "claude-opus-5-6"
          }
        }
      }
    }
  }
  ```
</CodeGroup>

This example sets only `advisor` (csharp, go: `Advisor`). The other two settings, `subagents` (csharp, go: `Subagents`) and `workflows` (csharp, go: `Workflows`), keep their defaults, so both are enabled, and the agent can also delegate to inline agents and start workflow runs. For an agent that consults an advisor and does all the work itself, set both to `{"type": "disabled"}`.

You can’t list the advisor in the `predefined_agents` (java, php: `predefinedAgents`; csharp, go: `PredefinedAgents`) list of `subagents` (csharp, go: `Subagents`) or `workflows` (csharp, go: `Workflows`). An enabled `advisor` (csharp, go: `Advisor`) reserves the name `anthropic.advisor`. While it is enabled, neither list can hold an agent literally named `anthropic.advisor`: the request is rejected with a 400 validation error.

The advisor model must meet a minimum capability level, and the agent’s own model must not be more capable than its advisor; models of equal capability can pair. An invalid pairing is rejected with a 400 validation error when the agent is saved, and again when a session is created. The pairing is also checked when each consultation starts: if it’s no longer valid, that consultation fails and the session continues. Valid pairings follow the advisor tool’s [model compatibility](https://platform.claude.com/docs/en/agents-and-tools/tool-use/advisor-tool#model-compatibility) table.

The advisor is also available as a [server tool on the Messages API](https://platform.claude.com/docs/en/agents-and-tools/tool-use/advisor-tool). The Managed Agents surface differs in configuration and delivery: the `advisor` (csharp, go: `Advisor`) setting has no `max_uses`, `max_tokens`, or `caching` fields, and advice arrives through thread events rather than `advisor_tool_result` blocks.

### How consultations work

Each consultation runs as a platform-spawned thread named `anthropic.advisor` that terminates itself when the consultation completes, and the advice is delivered to the primary thread as an `agent.thread_message_received` event. A consultation emits the standard thread events, identified by the reserved name `anthropic.advisor` (the thread lifecycle events carry it as `agent_name` (java, php: `agentName`; csharp, go: `AgentName`), and the advice delivery carries it as `from_agent_name` (java, php: `fromAgentName`; csharp, go: `FromAgentName`)), typically in this order:

1. `session.thread_created`
2. `session.thread_status_running`
3. `agent.thread_message_received` (the advice)
4. `session.thread_status_idle` (`stop_reason: end_turn`)
5. `session.thread_status_terminated`

A consultation emits no `agent.tool_use` events, and no `agent.thread_message_sent` event appears on the session’s event stream. The platform composes the consultation input, so the agent doesn’t send it. If you list the advisor thread’s own events, the advice also appears there as an `agent.thread_message_sent` event. The advice delivery (event 3) is not guaranteed to arrive before the advisor thread’s idle and terminated events, so don’t treat those as a signal that the advice has already been delivered.

Whether your client can read the advice is the advisor model’s policy. It mirrors the [result variants](https://platform.claude.com/docs/en/agents-and-tools/tool-use/advisor-tool#result-variants) split on the Messages API advisor tool. An advisor model that returns plaintext results there delivers readable text here. One that returns redacted results delivers a `[{"type": "redacted"}]` placeholder on every client surface, while the agent still reads the full advice server-side. The preceding example uses the newest Opus model available to you as the advisor. It returns redacted results, so your client sees only the placeholder. To read the advice on the event stream, use an advisor that returns plaintext, such as Claude Opus 4.8. A model’s policy can change with no change to the API, so handle both `text` and `redacted` blocks. Some agent models pair only with redacted-result advisors; see the advisor tool’s [Model compatibility](https://platform.claude.com/docs/en/agents-and-tools/tool-use/advisor-tool#model-compatibility) section. Advisor thinking is never surfaced. Clients cannot send `redacted` blocks themselves; an event containing one is rejected with a 400 validation error.

A failed or interrupted consultation never fails the agent’s turn: the agent continues after a generic notice that the consultation failed. A session-level `user.interrupt` during a consultation terminates the advisor thread with no advice delivered; a `user.interrupt` with the advisor thread’s `session_thread_id` (java: `sessionThreadId`; php: `sessionThreadID`; csharp, go: `SessionThreadID`) abandons only that consultation.

### Advisor threads

The advisor is not a subagent. The agent’s `list_agents` tool doesn’t show it, and `send_to_agent`, which sends a subagent a follow-up message, can’t reach it. Only the session’s primary thread can consult it; subagents can’t.

Advisor threads are exempt from the 25-child-thread limit. They appear in the session’s [thread list](https://platform.claude.com/docs/en/managed-agents/session-threads). Their `agent` is the advisor form, `{"type": "advisor", "model": ...}`, with the model you configured, and their `parent_thread_id` is the primary thread.

Prompt caching on the advisor’s side is automatic; there is nothing to configure. Consultations are billed at the advisor model’s rates, and their tokens appear in the advisor thread’s usage and in the session’s usage totals. They also count against a [session budget](https://platform.claude.com/docs/en/managed-agents/budgets), at the advisor model’s list price. Each consultation sends the advisor the primary thread’s conversation so far, so consultations late in a long session use more input tokens.

### Removing the advisor

To remove the advisor, [update the agent](https://platform.claude.com/docs/en/managed-agents/agent-setup#update-an-agent) with `advisor` (csharp, go: `Advisor`) set to `{"type": "disabled"}`. On an agent that already has the `multiagent_20261001` type, a setting that the update leaves out keeps its stored value, so you don’t need to send `subagents` (csharp, go: `Subagents`) or `workflows` (csharp, go: `Workflows`) again. For the same reason, an update that leaves `advisor` (csharp, go: `Advisor`) out keeps the advisor. Before you change an existing agent’s `multiagent.type`, see [how to move an agent to this type](https://platform.claude.com/docs/en/managed-agents/multiagent-orchestration#move-from-the-coordinator-type).

## Move from the `coordinator` type

Like `multiagent_20261001`, the `coordinator` type lets an agent delegate to subagents that you list and consult an advisor model. With the `coordinator` type, the agent can’t start workflow runs or define subagents itself. The API accepts both types.

To move an agent to `multiagent_20261001`, [update the agent](https://platform.claude.com/docs/en/managed-agents/agent-setup#update-an-agent) with a `multiagent` block of that type:

1. Set `type` to `"multiagent_20261001"`.
2. List the agents that the agent can call in `subagents.predefined_agents`. The entries keep the form that they have now.
3. If the agent has an advisor, set `advisor` to `{"type": "enabled", "model": "..."}` with the advisor’s model.
4. Send the whole block in one update.

For example, this block gives an agent two subagents and an advisor:

```json
{
  "multiagent": {
    "type": "multiagent_20261001",
    "subagents": {
      "type": "enabled",
      "predefined_agents": [
        { "type": "agent", "id": "agent_01J8XkN5uT3vHpLqRfWdY2" },
        { "type": "agent", "id": "agent_01HqR2k7vXbZ9mNpL3wYcT" }
      ]
    },
    "advisor": { "type": "enabled", "model": "claude-opus-5-6" }
  }
}
```

That block leaves out `workflows` and `subagents.inline_agents`, so both take their default and are enabled. The moved agent can also start workflow runs and define subagents itself. To keep either one off, set it to `{"type": "disabled"}` in the same update. See [Turn on dynamic workflows](https://platform.claude.com/docs/en/managed-agents/multiagent-orchestration#turn-on-dynamic-workflows) and [Predefined and inline agents](https://platform.claude.com/docs/en/managed-agents/multiagent-orchestration#predefined-and-inline-agents).

If the agent has an advisor and no subagents, set `subagents` to `{"type": "disabled"}` to keep delegation off. A request that disables `subagents.inline_agents` and lists no agents fails with a 400 error.

The update replaces the whole `multiagent` block, so send the list of agents and the advisor again, as the example does. What you leave out takes its default:

* **`subagents.predefined_agents`:** The list is empty, so the agent loses the subagents that you listed.
* **`advisor`:** The advisor is disabled.

Once the agent has the `multiagent_20261001` type, a setting that a later update leaves out keeps its stored value.

The update doesn’t change sessions that already exist. To use the new block, create a session after the update.

## Availability

Multiagent orchestration is in beta on every model.

### API support

#### Claude API, [Claude Platform on AWS](https://platform.claude.com/docs/en/build-with-claude/claude-platform-on-aws), [Claude Models on Google Cloud (Anthropic managed)](https://platform.claude.com/docs/en/build-with-claude/claude-models-on-google-cloud/anthropic-managed)

| API | Status | Models |
| ----- | ----- | ----- |
| [Managed Agents](https://platform.claude.com/docs/en/managed-agents/overview) | Beta | [All models](https://platform.claude.com/docs/en/models/overview) |

#### [Amazon Bedrock](https://platform.claude.com/docs/en/build-with-claude/claude-in-amazon-bedrock)

| API | Status | Models |
| ----- | ----- | ----- |
| [Managed Agents](https://platform.claude.com/docs/en/managed-agents/overview) | Beta<sup>1</sup> | All models |

1. On Amazon Bedrock, the agent’s `multiagent` block takes only the `coordinator` type. The `multiagent_20261001` type and advisor models are not available.

### Required beta headers

[Beta headers overview](https://platform.claude.com/docs/en/api/beta-headers)

Beta headers allow you to access experimental features and new model capabilities before they become part of the standard API.

* `managed-agents-2026-04-01`

### Data handling

[Data handling overview](https://platform.claude.com/docs/en/manage-claude/api-and-data-retention#feature-eligibility)

| Item | Zero data retention | HIPAA |
| ----- | ----- | ----- |
| Status | Not eligible | Not eligible |
| Details | Not eligible for ZDR, except for self-hosted Managed Agents under Legacy ZDR. Sessions are stateful resources; transcripts persist until you delete them. [Learn more](https://platform.claude.com/docs/en/managed-agents/self-hosted-data-and-access#how-long-data-is-kept) | Not eligible for HIPAA. Applies to all Managed Agents sub-features. |

Applicable endpoints:

* `/v1/agents`
* `/v1/sessions`
* `/v1/environments`