---
title: Scheduled deployments
url: https://platform.claude.com/docs/en/managed-agents/scheduled-deployments
description: "Create and manage deployments with the Claude API: run an agent on a recurring cron schedule and inspect its run history."
featureMetadata:
  topic:
    title: Managed Agents
    url: https://platform.claude.com/docs/en/managed-agents/overview
  status: beta
  betaHeader: managed-agents-2026-04-01
  zdr:
    eligibility: not-eligible
    note: Not eligible for ZDR, except for self-hosted Managed Agents under Legacy ZDR. Sessions are stateful resources; transcripts persist until you delete them.
  supportedModels:
    - claude-fable-5-2
    - claude-mythos-5-2
    - claude-fable-5-1
    - claude-mythos-5-1
    - claude-fable-5
    - claude-mythos-5
    - claude-mythos-preview
    - claude-opus-5-6
    - claude-opus-5-5
    - claude-opus-5
    - claude-sonnet-5-6
    - claude-sonnet-5-5
    - claude-sonnet-5
    - claude-haiku-5-5
    - claude-haiku-4-5-20251001
    - claude-opus-4-8
    - claude-opus-4-7
    - claude-opus-4-6
    - claude-sonnet-4-6
    - claude-opus-4-5-20251101
  supportedPlatforms:
    Claude API: beta
    Claude Platform on AWS: beta
    Claude Models on Google Cloud (Anthropic managed): beta
---

A **scheduled deployment** allows an [agent](https://platform.claude.com/docs/en/managed-agents/agent-setup) to start [sessions](https://platform.claude.com/docs/en/managed-agents/sessions) autonomously, so the agent can complete tasks on a predictable cadence. You create and manage deployments with the Deployments API, part of the Claude API.

For the launch context and examples of what teams run on schedules, see [scheduled deployments and vaults in Claude Managed Agents](https://claude.com/blog/whats-new-in-claude-managed-agents) on the blog.

## Create a scheduled deployment

When creating a deployment, you pass the [session configurations](https://platform.claude.com/docs/en/managed-agents/sessions) required for execution, in addition to a `schedule` (csharp, go: `Schedule`).

* Deployments require [agent configuration](https://platform.claude.com/docs/en/managed-agents/agent-setup) and [environment configuration](https://platform.claude.com/docs/en/managed-agents/environments), and optionally accept [files](https://platform.claude.com/docs/en/managed-agents/files), [GitHub](https://platform.claude.com/docs/en/managed-agents/github), [memory stores](https://platform.claude.com/docs/en/managed-agents/memory), and [vaults](https://platform.claude.com/docs/en/managed-agents/vaults). A deployment that targets a [self-hosted environment](https://platform.claude.com/docs/en/managed-agents/self-hosted-sandboxes-memory) can attach memory stores; `file` and `github_repository` resources require a cloud environment. The Claude Console deployment form does not currently offer memory stores for self-hosted environments; attach them through the API or the SDK instead.
* Deployments also require at least one initial event, a `user.message` or `user.define_outcome`, that starts each session’s work. In a deployment file for `ant apply`, the text below the frontmatter becomes that `user.message`.
* In the `schedule` (csharp, go: `Schedule`), you define a cron `expression` (csharp, go: `Expression`) and a `timezone` (csharp, go: `Timezone`). Maximum granularity supported is at the minute level.

<Note>
  On [Claude Platform on AWS](https://platform.claude.com/docs/en/build-with-claude/claude-platform-on-aws), each run creates its session as an IAM role in your AWS account. When you create the agent, set `execution_identity` to `{"type": "aws_role", "role_arn": "arn:aws:iam::123456789012:role/example-role"}`. You can set the role only when you create the agent, and not in the Claude Console. If an agent has no role, create another agent with one. Creating a deployment for an agent without this field returns a 400 error.

  * **Trust policy:** Allow the `aws-external-anthropic.amazonaws.com` service principal to call `sts:AssumeRole` and `sts:SetSourceIdentity`.
  * **Role permissions:** Allow `aws-external-anthropic:CreateSession`, `sts:GetWebIdentityToken`, and `sts:TagGetWebIdentityToken`.
  * **Caller permissions:** The IAM principal that sets the role on the agent needs `iam:PassRole` on that role. The role must be in the same AWS account. No [managed policy](https://platform.claude.com/docs/en/api/claude-platform-on-aws-iam-actions#managed-policies) grants `iam:PassRole`.
</Note>

The following example creates a deployment:

<CodeGroup defaultLanguage="CLI">
  ```bash cURL
  curl --fail-with-body -sS "https://api.anthropic.com/v1/deployments?beta=true" \
    -H "x-api-key: $ANTHROPIC_API_KEY" \
    -H "anthropic-version: 2026-10-21" \
    -H "anthropic-beta: managed-agents-2026-04-01" \
    -H "content-type: application/json" \
    -d '{
      "name": "Weekly compliance scan",
      "agent": "'"$AGENT_ID"'",
      "environment_id": "'"$ENVIRONMENT_ID"'",
      "initial_events": [
        {"type": "user.message", "content": [{"type": "text", "text": "Run the weekly compliance scan."}]}
      ],
      "schedule": {
        "type": "cron",
        "expression": "0 20 * * 5",
        "timezone": "America/New_York"
      }
    }'
  ```

  <CodeGroupItem>
    ```bash CLI
    ant apply deployment.md
    ```

    <File filename="deployment.md">
      ```markdown
      ---
      name: Weekly compliance scan
      agent: agent_011CYm1BLqPXpQRk5khsSXrs
      environment_id: env_01595EKxaaTTGwwY3kyXdtbs
      schedule:
        type: cron
        expression: "0 20 * * 5"
        timezone: America/New_York
      ---

      Run the weekly compliance scan.
      ```
    </File>

    [`ant apply`](https://platform.claude.com/docs/en/cli-sdks-libraries/cli/apply) prints the new deployment’s ID and records it in `claude-lock.json`. To see the deployment object, run `ant beta:deployments retrieve`.
  </CodeGroupItem>

  ```python Python
  deployment = client.beta.deployments.create(
      name="Weekly compliance scan",
      agent=agent.id,
      environment_id=environment.id,
      initial_events=[
          {
              "type": "user.message",
              "content": [{"type": "text", "text": "Run the weekly compliance scan."}],
          },
      ],
      schedule={
          "type": "cron",
          "expression": "0 20 * * 5",
          "timezone": "America/New_York",
      },
  )
  ```

  ```typescript TypeScript
  const deployment = await client.beta.deployments.create({
    name: "Weekly compliance scan",
    agent: agent.id,
    environment_id: environment.id,
    initial_events: [
      {
        type: "user.message",
        content: [{ type: "text", text: "Run the weekly compliance scan." }]
      }
    ],
    schedule: {
      type: "cron",
      expression: "0 20 * * 5",
      timezone: "America/New_York"
    }
  });
  ```

  ```csharp C#
  var deployment = await client.Beta.Deployments.Create(new()
  {
      Name = "Weekly compliance scan",
      Agent = agent.ID,
      EnvironmentID = environment.ID,
      InitialEvents =
      [
          new BetaManagedAgentsUserMessageEventParams
          {
              Content = [new BetaManagedAgentsTextBlock { Text = "Run the weekly compliance scan." }],
          },
      ],
      Schedule = new BetaManagedAgentsScheduleParams
      {
          Expression = "0 20 * * 5",
          Timezone = "America/New_York",
      },
  });
  ```

  ```go Go
  deployment, err := client.Beta.Deployments.New(ctx, anthropic.BetaDeploymentNewParams{
  	Name:          "Weekly compliance scan",
  	Agent:         anthropic.BetaDeploymentNewParamsAgentUnion{OfString: anthropic.String(agent.ID)},
  	EnvironmentID: environment.ID,
  	InitialEvents: []anthropic.BetaManagedAgentsDeploymentInitialEventParamsUnion{{
  		OfUserMessage: &anthropic.BetaManagedAgentsUserMessageEventParams{
  			Content: []anthropic.BetaManagedAgentsUserMessageEventParamsContentUnion{{
  				OfText: &anthropic.BetaManagedAgentsTextBlockParam{
  					Text: "Run the weekly compliance scan.",
  				},
  			}},
  		},
  	}},
  	Schedule: anthropic.BetaManagedAgentsScheduleParams{
  		Expression: "0 20 * * 5",
  		Timezone:   "America/New_York",
  	},
  })
  if err != nil {
  	panic(err)
  }
  ```

  ```java Java
  var deployment = client.beta().deployments().create(
      DeploymentCreateParams.builder()
          .name("Weekly compliance scan")
          .agent(agent.id())
          .environmentId(environment.id())
          .addInitialEvent(
              BetaManagedAgentsUserMessageEventParams.builder()
                  .addTextContent("Run the weekly compliance scan.")
                  .build()
          )
          .schedule(
              BetaManagedAgentsScheduleParams.builder()
                  .expression("0 20 * * 5")
                  .timezone("America/New_York")
                  .build()
          )
          .build()
  );
  ```

  ```php PHP
  $deployment = $client->beta->deployments->create(
      name: 'Weekly compliance scan',
      agent: $agent->id,
      environmentID: $environment->id,
      initialEvents: [
          [
              'type' => 'user.message',
              'content' => [['type' => 'text', 'text' => 'Run the weekly compliance scan.']],
          ],
      ],
      schedule: [
          'type' => 'cron',
          'expression' => '0 20 * * 5',
          'timezone' => 'America/New_York',
      ],
  );
  ```

  ```ruby Ruby
  deployment = client.beta.deployments.create(
    name: "Weekly compliance scan",
    agent: agent.id,
    environment_id: environment.id,
    initial_events: [
      {
        type: "user.message",
        content: [{type: "text", text: "Run the weekly compliance scan."}]
      }
    ],
    schedule: {
      type: "cron",
      expression: "0 20 * * 5",
      timezone: "America/New_York"
    }
  )
  ```

  ```rust Rust
  let task = "Run the weekly compliance scan.";
  let event = BetaManagedAgentsDeploymentInitialEventParams::user_message(task);
  let schedule = BetaManagedAgentsCronScheduleParams::builder()
      .expression("0 20 * * 5")
      .timezone("America/New_York")
      .build();

  let params = DeploymentCreateParams::builder()
      .name("Weekly compliance scan")
      .agent(&agent.id)
      .environment_id(&environment.id)
      .add_initial_event(event)
      .schedule(schedule)
      .build();
  let deployment = client.beta().deployments().create(params).await?;
  ```

  ```hcl Terraform
  resource "anthropic_beta_deployment" "weekly_compliance_scan" {
    name = "Weekly compliance scan"
    agent = {
      agent = { id = "agent_011CYm1BLqPXpQRk5khsSXrs" }
      # or { id = anthropic_beta_agent.<name>.id, version = anthropic_beta_agent.<name>.version }
    }
    environment_id = "env_01595EKxaaTTGwwY3kyXdtbs" # or anthropic_beta_environment.<name>.id
    schedule = {
      cron = {
        expression = "0 20 * * 5"
        timezone   = "America/New_York"
      }
    }
    initial_events = [
      {
        user_message = {
          content = [
            { text = { text = "Run the weekly compliance scan." } },
          ]
        }
      },
    ]
  }
  ```
</CodeGroup>

The response includes a deployment object with a populated `schedule.upcoming_runs_at` with the next upcoming fire times, to confirm your schedule was set correctly.

```json
{
  "id": "depl_01xyz",
  "status": "active",
  "paused_reason": null,
  "schedule": {
    "type": "cron",
    "expression": "0 20 * * 5",
    "timezone": "America/New_York",
    "last_run_at": null,
    "upcoming_runs_at": [
      "2026-05-09T00:00:00Z",
      "2026-05-16T00:00:00Z",
      "2026-05-23T00:00:00Z"
    ]
  }
}
```

The upcoming run timestamps reflect the exact schedule configured. However, to distribute load, actual execution applies jitter of up to 15 percent of the interval between runs, with a minimum of 5 seconds and a maximum of 9 minutes.

A maximum of **1,000 scheduled deployments** is supported for each organization. Contact Anthropic support if you need more.

See the [Create Deployment](https://platform.claude.com/docs/en/api/beta/deployments/create) reference for full parameters and response schema.

### Cron and timezone semantics

* **Expression:** Standard POSIX cron (`minute hour day-of-month month day-of-week`). You can generate and validate these cron expressions in the [Claude Console](https://platform.claude.com/workspaces/default/agents/deployments).
* **Timezone:** IANA timezone identifier (for example, `"America/Los_Angeles"`).
* **DST:** Cron schedules use literal wall-clock matching, so `"0 20 * * *"` in `America/New_York` fires at 8:00 PM local time regardless of whether EST or EDT is in effect.

<Note>
  Wall-clock times that do not exist on a spring-forward day (such as 2 AM) are not triggered. Wall-clock times that occur twice on a fall-back day fire twice. Schedule outside the 1–3 AM local window, or use UTC, when missed or duplicate executions are unacceptable.
</Note>

### Set a budget on each run

Pass the optional `budget` (csharp, go: `Budget`) object when you create or update the deployment. It takes the same shape as a [session budget](https://platform.claude.com/docs/en/managed-agents/budgets). The deployment copies the cap onto each session it starts, so the budget bounds every run separately rather than acting as a cumulative ceiling across runs: a deployment with a `"2000"` cap can spend up to about $20 USD on every run.

A session started by the deployment behaves like any other budgeted session. It pauses with `budget_reached` when its own list cost [reaches the cap](https://platform.claude.com/docs/en/managed-agents/budgets#when-a-session-reaches-its-budget). Changing the deployment’s budget applies to runs started afterward. A session already running keeps the cap it started with, which you can [change through the session itself](https://platform.claude.com/docs/en/managed-agents/session-operations#updating-the-session-budget). You can remove a deployment’s budget with `"budget": null` (python: `budget=None`; typescript: `budget: null`; ruby: `budget: nil`; go: `Budget: param.NullStruct[anthropic.BetaManagedAgentsBudgetLimitParam]()`; java: `.budget(Optional.empty())`; csharp: `Budget = null`; php: `requestOptions: ['extraBodyParams' => ['budget' => null]]`; cli: `--budget null`; rust: `.budget(Nullable::Null)`). Unlike with a session, you can set one again later.

The following example sets a budget on an existing deployment:

<CodeGroup defaultLanguage="CLI">
  ```bash cURL
  curl --fail-with-body -sS "https://api.anthropic.com/v1/deployments/$DEPLOYMENT_ID?beta=true" \
    -H "x-api-key: $ANTHROPIC_API_KEY" \
    -H "anthropic-version: 2026-10-21" \
    -H "anthropic-beta: managed-agents-2026-04-01" \
    -H "content-type: application/json" \
    -d '{
      "budget": {
        "type": "limit",
        "max_list_cost": {"amount": "2000", "currency": "USD"}
      }
    }'
  ```

  <CodeGroupItem>
    ```bash CLI
    ant apply deployment.md
    ```

    <File filename="deployment.md">
      ```markdown
      ---
      name: Weekly compliance scan
      agent: agent_011CYm1BLqPXpQRk5khsSXrs
      environment_id: env_01595EKxaaTTGwwY3kyXdtbs
      schedule:
        type: cron
        expression: "0 20 * * 5"
        timezone: America/New_York
      budget:
        type: limit
        max_list_cost:
          amount: "2000"
          currency: USD
      ---

      Run the weekly compliance scan.
      ```
    </File>
  </CodeGroupItem>

  ```python Python
  updated_deployment = client.beta.deployments.update(
      deployment.id,
      budget={
          "type": "limit",
          "max_list_cost": {"amount": "2000", "currency": "USD"},
      },
  )
  print(updated_deployment.budget.max_list_cost.amount)  # 2000
  ```

  ```typescript TypeScript
  const updatedDeployment = await client.beta.deployments.update(deployment.id, {
    budget: {
      type: "limit",
      max_list_cost: { amount: "2000", currency: "USD" }
    }
  });
  console.log(updatedDeployment.budget?.max_list_cost.amount); // 2000
  ```

  ```csharp C#
  var updatedDeployment = await client.Beta.Deployments.Update(deployment.ID, new()
  {
      Budget = new()
      {
          MaxListCost = new() { Amount = "2000", Currency = BetaCurrency.Usd },
      },
  });
  Console.WriteLine(updatedDeployment.Budget?.MaxListCost.Amount);  // 2000
  ```

  ```go Go
  updatedDeployment, err := client.Beta.Deployments.Update(ctx, deployment.ID, anthropic.BetaDeploymentUpdateParams{
  	Budget: anthropic.BetaManagedAgentsBudgetLimitParam{
  		MaxListCost: anthropic.BetaMonetaryAmountParam{
  			Amount:   "2000",
  			Currency: anthropic.BetaCurrencyUsd,
  		},
  	},
  })
  if err != nil {
  	panic(err)
  }
  fmt.Println(updatedDeployment.Budget.MaxListCost.Amount) // 2000
  ```

  ```java Java
  var updatedDeployment = client.beta().deployments().update(
      deployment.id(),
      DeploymentUpdateParams.builder()
          .budget(BetaManagedAgentsBudgetLimit.builder()
              .maxListCost(BetaMonetaryAmount.builder()
                  .amount("2000")
                  .currency(BetaCurrency.USD)
                  .build())
              .build())
          .build()
  );
  IO.println(updatedDeployment.budget().orElseThrow().maxListCost().amount());  // 2000
  ```

  ```php PHP
  $updatedDeployment = $client->beta->deployments->update(
      $deployment->id,
      budget: [
          'type' => 'limit',
          'max_list_cost' => ['amount' => '2000', 'currency' => 'USD'],
      ],
  );
  echo "{$updatedDeployment->budget->maxListCost->amount}\n"; // 2000
  ```

  ```ruby Ruby
  updated_deployment = client.beta.deployments.update(
    deployment.id,
    budget: {
      type: "limit",
      max_list_cost: {amount: "2000", currency: "USD"}
    }
  )
  puts updated_deployment.budget.max_list_cost.amount # 2000
  ```

  ```rust Rust
  let max_list_cost = BetaMonetaryAmount::builder()
      .amount("2000")
      .currency(BetaCurrency::Usd)
      .build();
  let params = DeploymentUpdateParams::new(&deployment.id)
      .budget(BetaManagedAgentsBudget::limit(max_list_cost));
  let updated_deployment = client.beta().deployments().update(params).await?;

  if let Some(BetaManagedAgentsBudget::Limit(budget)) = updated_deployment.budget {
      println!("{}", budget.max_list_cost.amount); // 2000
  }
  ```
</CodeGroup>

### Run sessions with async tools

[Async tools](https://platform.claude.com/docs/en/managed-agents/async-tools) can add [runtime and token costs](https://platform.claude.com/docs/en/managed-agents/async-tools-run#cost-and-budgets) to each run. To run the deployment’s sessions with them, set `async_tools` (java, php: `asyncTools`; csharp, go: `AsyncTools`) to `{"type": "enabled"}` when you create or update the deployment. Each session copies the value when it starts, so a change applies from the next run. To turn them off, set `{"type": "disabled"}`. A request that sends `null` gets a 400 error.

The API [checks the agent’s models](https://platform.claude.com/docs/en/managed-agents/async-tools-errors#while-you-create-a-session) when you turn async tools on and when you change the agent while they’re on. If a model doesn’t support them, the request gets a 400 error.

## Deployment runs

Deployments can fail to trigger for a variety of reasons: for example, if the `environment` resource has been archived, or if session creation is rate-limited. Each attempt generates a **deployment run** record, allowing you to track successes and failures independent of the session lifecycle.

Successful deployments generate active sessions, and a successful deployment run contains the associated `session_id` (java: `sessionId`; php: `sessionID`; csharp, go: `SessionID`). To follow a session’s lifecycle, track the session events through the [event stream](https://platform.claude.com/docs/en/managed-agents/events-and-streaming) or [webhooks](https://platform.claude.com/docs/en/managed-agents/webhooks). Deployment lifecycle changes and the outcome of each scheduled run are also delivered as webhook events, listed in the **Deployment events** and **Deployment run events** tabs of [Supported event types](https://platform.claude.com/docs/en/managed-agents/webhooks#supported-event-types).

List all deployment runs for a deployment as follows:

<CodeGroup>
  ```bash cURL
  curl --fail-with-body -sS "https://api.anthropic.com/v1/deployment_runs?beta=true&deployment_id=$DEPLOYMENT_ID" \
    -H "x-api-key: $ANTHROPIC_API_KEY" \
    -H "anthropic-version: 2026-10-21" \
    -H "anthropic-beta: managed-agents-2026-04-01"
  ```

  ```bash CLI
  ant beta:deployment-runs list --deployment-id "$DEPLOYMENT_ID"
  ```

  ```python Python
  for run in client.beta.deployment_runs.list(
      deployment_id=deployment.id,
  ):
      print(run.created_at, run.session_id or run.error.type)
  ```

  ```typescript TypeScript
  for await (const run of client.beta.deploymentRuns.list({
    deployment_id: deployment.id
  })) {
    console.log(run.created_at, run.session_id ?? run.error?.type);
  }
  ```

  ```csharp C#
  var runs = await client.Beta.DeploymentRuns.List(
      new() { DeploymentID = deployment.ID }
  );
  await foreach (var run in runs.Paginate())
  {
      var outcome = run.SessionID ?? run.Error!.Type.Raw();
      Console.WriteLine($"{run.CreatedAt} {outcome}");
  }
  ```

  ```go Go
  runs := client.Beta.DeploymentRuns.ListAutoPaging(ctx, anthropic.BetaDeploymentRunListParams{
  	DeploymentID: anthropic.String(deployment.ID),
  })
  for runs.Next() {
  	run := runs.Current()
  	if run.SessionID != "" {
  		fmt.Println(run.CreatedAt.Format(time.RFC3339), run.SessionID)
  	} else {
  		fmt.Println(run.CreatedAt.Format(time.RFC3339), run.Error.Type)
  	}
  }
  if err := runs.Err(); err != nil {
  	panic(err)
  }
  ```

  ```java Java
  for (var run : client.beta().deploymentRuns().list(
          DeploymentRunListParams.builder()
              .deploymentId(deployment.id())
              .build()).autoPager()) {
      IO.println(run.createdAt() + " "
          + run.sessionId().orElseGet(() -> run.error().orElseThrow().type().asString()));
  }
  ```

  ```php PHP
  foreach ($client->beta->deploymentRuns->list(
      deploymentID: $deployment->id,
  )->pagingEachItem() as $run) {
      $outcome = $run->sessionID ?? $run->error->type;
      echo "{$run->createdAt->format(DATE_ATOM)} {$outcome}\n";
  }
  ```

  ```ruby Ruby
  client.beta.deployment_runs.list(
    deployment_id: deployment.id
  ).auto_paging_each do
    puts "#{it.created_at} #{it.session_id || it.error.type}"
  end
  ```

  ```rust Rust
  let params = DeploymentRunListParams::new().deployment_id(&deployment.id);
  let mut runs = client.beta().deployment_runs().list(params).auto_pager();
  while let Some(run) = runs.try_next().await? {
      if let Some(session_id) = run.session_id {
          println!("{} {session_id}", run.created_at);
      } else if let Some(error) = run.error {
          println!("{} {}", run.created_at, error.kind());
      }
  }
  ```
</CodeGroup>

You can additionally filter on deployment runs with errors:

<CodeGroup>
  ```bash cURL
  curl --fail-with-body -sS "https://api.anthropic.com/v1/deployment_runs?beta=true&deployment_id=$DEPLOYMENT_ID&has_error=true" \
    -H "x-api-key: $ANTHROPIC_API_KEY" \
    -H "anthropic-version: 2026-10-21" \
    -H "anthropic-beta: managed-agents-2026-04-01"
  ```

  ```bash CLI
  ant beta:deployment-runs list --deployment-id "$DEPLOYMENT_ID" --has-error
  ```

  ```python Python
  for run in client.beta.deployment_runs.list(
      deployment_id=deployment.id,
      has_error=True,
  ):
      print(run.created_at, run.error.type, run.error.message)
  ```

  ```typescript TypeScript
  for await (const run of client.beta.deploymentRuns.list({
    deployment_id: deployment.id,
    has_error: true
  })) {
    console.log(run.created_at, run.error?.type, run.error?.message);
  }
  ```

  ```csharp C#
  var failedRuns = await client.Beta.DeploymentRuns.List(
      new() { DeploymentID = deployment.ID, HasError = true }
  );
  await foreach (var failedRun in failedRuns.Paginate())
  {
      var error = failedRun.Error!;
      var errorType = error.Type.Raw();
      Console.WriteLine($"{failedRun.CreatedAt} {errorType} {error.Message}");
  }
  ```

  ```go Go
  failedRuns := client.Beta.DeploymentRuns.ListAutoPaging(ctx, anthropic.BetaDeploymentRunListParams{
  	DeploymentID: anthropic.String(deployment.ID),
  	HasError:     anthropic.Bool(true),
  })
  for failedRuns.Next() {
  	failedRun := failedRuns.Current()
  	fmt.Println(failedRun.CreatedAt.Format(time.RFC3339), failedRun.Error.Type, failedRun.Error.Message)
  }
  if err := failedRuns.Err(); err != nil {
  	panic(err)
  }
  ```

  ```java Java
  for (var run : client.beta().deploymentRuns().list(
          DeploymentRunListParams.builder()
              .deploymentId(deployment.id())
              .hasError(true)
              .build()).autoPager()) {
      var error = run.error().orElseThrow();
      IO.println(run.createdAt() + " " + error.type().asString() + " " + error.message());
  }
  ```

  ```php PHP
  foreach ($client->beta->deploymentRuns->list(
      deploymentID: $deployment->id,
      hasError: true,
  )->pagingEachItem() as $run) {
      echo "{$run->createdAt->format(DATE_ATOM)} {$run->error->type} {$run->error->message}\n";
  }
  ```

  ```ruby Ruby
  client.beta.deployment_runs.list(
    deployment_id: deployment.id,
    has_error: true
  ).auto_paging_each do
    puts "#{it.created_at} #{it.error.type} #{it.error.message}"
  end
  ```

  ```rust Rust
  let params = DeploymentRunListParams::new()
      .deployment_id(&deployment.id)
      .has_error(true);
  let mut runs = client.beta().deployment_runs().list(params).auto_pager();
  while let Some(run) = runs.try_next().await? {
      if let Some(error) = run.error {
          let message = error.message().unwrap_or_default();
          println!("{} {} {message}", run.created_at, error.kind());
      }
  }
  ```
</CodeGroup>

A failed run includes an `error` with a `type` describing why session creation was rejected (for example, `environment_archived_error`, `agent_archived_error`, or `session_rate_limited_error`). See the [List Deployment Runs](https://platform.claude.com/docs/en/api/beta/deployment_runs/list) reference for all filter parameters and the response schema.

```json
{
  "type": "deployment_run",
  "id": "drun_01abc124",
  "deployment_id": "depl_01xyz",
  "trigger_context": { "type": "schedule", "scheduled_at": "2026-05-09T00:00:00Z" },
  "session_id": null,
  "error": {
    "type": "environment_archived_error",
    "message": "environment `env_01abc` is archived"
  },
  "agent": { "type": "agent", "id": "agent_01ghi789", "version": 3 },
  "created_at": "2026-05-09T00:00:01Z"
}
```

To retrieve a single run by ID, call [`GET /v1/deployment_runs/{deployment_run_id}`](https://platform.claude.com/docs/en/api/beta/deployment_runs/retrieve). A [`deployment_run` webhook event](https://platform.claude.com/docs/en/managed-agents/webhooks#supported-event-types) carries the run ID as its `data.id`.

## Managing deployment lifecycle

Each lifecycle change emits a [webhook event](https://platform.claude.com/docs/en/managed-agents/webhooks#supported-event-types), so you can react to a paused, unpaused, or archived deployment without polling; see the **Deployment events** tab.

**Pause** suppresses scheduled triggers from that point on; sessions already running from a prior deployment run continue. Manual runs through the `run` endpoint are still allowed while paused. Pausing sets `paused_reason` to `{"type": "manual"}`; unpausing clears it.

<CodeGroup>
  ```bash cURL
  curl --fail-with-body -sS -X POST "https://api.anthropic.com/v1/deployments/$DEPLOYMENT_ID/pause?beta=true" \
    -H "x-api-key: $ANTHROPIC_API_KEY" \
    -H "anthropic-version: 2026-10-21" \
    -H "anthropic-beta: managed-agents-2026-04-01"
  ```

  ```bash CLI
  ant beta:deployments pause --deployment-id "$DEPLOYMENT_ID"
  ```

  ```python Python
  client.beta.deployments.pause(deployment.id)
  ```

  ```typescript TypeScript
  await client.beta.deployments.pause(deployment.id);
  ```

  ```csharp C#
  await client.Beta.Deployments.Pause(deployment.ID);
  ```

  ```go Go
  if _, err := client.Beta.Deployments.Pause(ctx, deployment.ID, anthropic.BetaDeploymentPauseParams{}); err != nil {
  	panic(err)
  }
  ```

  ```java Java
  client.beta().deployments().pause(deployment.id());
  ```

  ```php PHP
  $client->beta->deployments->pause($deployment->id);
  ```

  ```ruby Ruby
  client.beta.deployments.pause(deployment.id)
  ```

  ```rust Rust
  client.beta().deployments().pause(&deployment.id).await?;
  ```
</CodeGroup>

**Unpause** resumes the schedule from the next scheduled occurrence. Missed triggers are not backfilled.

<CodeGroup>
  ```bash cURL
  curl --fail-with-body -sS -X POST "https://api.anthropic.com/v1/deployments/$DEPLOYMENT_ID/unpause?beta=true" \
    -H "x-api-key: $ANTHROPIC_API_KEY" \
    -H "anthropic-version: 2026-10-21" \
    -H "anthropic-beta: managed-agents-2026-04-01"
  ```

  ```bash CLI
  ant beta:deployments unpause --deployment-id "$DEPLOYMENT_ID"
  ```

  ```python Python
  client.beta.deployments.unpause(deployment.id)
  ```

  ```typescript TypeScript
  await client.beta.deployments.unpause(deployment.id);
  ```

  ```csharp C#
  await client.Beta.Deployments.Unpause(deployment.ID);
  ```

  ```go Go
  if _, err := client.Beta.Deployments.Unpause(ctx, deployment.ID, anthropic.BetaDeploymentUnpauseParams{}); err != nil {
  	panic(err)
  }
  ```

  ```java Java
  client.beta().deployments().unpause(deployment.id());
  ```

  ```php PHP
  $client->beta->deployments->unpause($deployment->id);
  ```

  ```ruby Ruby
  client.beta.deployments.unpause(deployment.id)
  ```

  ```rust Rust
  client.beta().deployments().unpause(&deployment.id).await?;
  ```
</CodeGroup>

**Archive**, unlike **pause**, is terminal: the schedule ends and the deployment cannot be modified.

<CodeGroup>
  ```bash cURL
  curl --fail-with-body -sS -X POST "https://api.anthropic.com/v1/deployments/$DEPLOYMENT_ID/archive?beta=true" \
    -H "x-api-key: $ANTHROPIC_API_KEY" \
    -H "anthropic-version: 2026-10-21" \
    -H "anthropic-beta: managed-agents-2026-04-01"
  ```

  ```bash CLI
  ant beta:deployments archive --deployment-id "$DEPLOYMENT_ID"
  ```

  ```python Python
  client.beta.deployments.archive(deployment.id)
  ```

  ```typescript TypeScript
  await client.beta.deployments.archive(deployment.id);
  ```

  ```csharp C#
  await client.Beta.Deployments.Archive(deployment.ID);
  ```

  ```go Go
  if _, err := client.Beta.Deployments.Archive(ctx, deployment.ID, anthropic.BetaDeploymentArchiveParams{}); err != nil {
  	panic(err)
  }
  ```

  ```java Java
  client.beta().deployments().archive(deployment.id());
  ```

  ```php PHP
  $client->beta->deployments->archive($deployment->id);
  ```

  ```ruby Ruby
  client.beta.deployments.archive(deployment.id)
  ```

  ```rust Rust
  client.beta().deployments().archive(&deployment.id).await?;
  ```
</CodeGroup>

On [Claude Models on Google Cloud (Anthropic managed)](https://platform.claude.com/docs/en/build-with-claude/claude-models-on-google-cloud/anthropic-managed#claude-managed-agents), a deployment keeps running after you revoke its creator’s Google Cloud access. To stop it, pause or archive it.

### Failure behavior

Session creation rate-limit responses are recorded immediately as a `session_rate_limited_error` run without retry; the schedule attempts again at the next scheduled occurrence. Rate limits on underlying API calls within a session are handled by the session itself.

If a deployment’s agent is archived, the same operation archives the deployment. If the agent is deleted, the next scheduled trigger detects the missing agent and archives the deployment. Neither records a deployment run. If the agent references an archived subagent, the next trigger records a failed run with `error.type: "agent_archived_error"` and pauses the deployment. Other unrecoverable session-creation errors, such as an archived environment or vault, behave the same way: the trigger records a failed run and pauses the deployment. The deployment’s `paused_reason.error.type` mirrors the failed run’s `error.type`.

If the deployment’s agent version, its advisor, or an agent that it lists uses a [retired model](https://platform.claude.com/docs/en/about-claude/model-deprecations), the next scheduled trigger fails. It records a run with `error.type: "unknown_error"` and pauses the deployment.

To move a deployment off an archived subagent or a retiring or retired model, follow these steps:

1. For an archived subagent, [update the agent](https://platform.claude.com/docs/en/api/beta/agents/update) to remove or replace it. For a model, make the agent changes in [When a model is retired](https://platform.claude.com/docs/en/managed-agents/migration#when-a-model-is-retired).
2. Move the deployment to the agent’s latest version: [update the deployment](https://platform.claude.com/docs/en/api/beta/deployments/update) and pass the same agent ID again in `agent` (csharp, go: `Agent`). A deployment runs one version of its agent and keeps it even when the agent changes.
3. If the deployment is paused, unpause it, as [Managing deployment lifecycle](https://platform.claude.com/docs/en/managed-agents/scheduled-deployments#managing-deployment-lifecycle) describes.

If you use Claude Platform on AWS and the model is retired, complete steps 1 and 2. Until you do, the deployment stays active and each scheduled trigger records a `session_creation_rejected_error` run.

If the deployment [runs sessions with async tools](https://platform.claude.com/docs/en/managed-agents/scheduled-deployments#run-sessions-with-async-tools) and a run’s session can’t use them, the run fails with `session_creation_rejected_error`. The deployment doesn’t pause. If its runs keep failing this way, [update the deployment](https://platform.claude.com/docs/en/api/beta/deployments/update) to turn async tools off.

## Trigger a manual run

To run a deployment outside its schedule, call the [`run` endpoint](https://platform.claude.com/docs/en/api/beta/deployments/run). This creates a session immediately and writes a deployment run with `trigger_context.type: "manual"`. This allows you to test a deployment before committing to the schedule.

<CodeGroup>
  ```bash cURL
  curl --fail-with-body -sS -X POST "https://api.anthropic.com/v1/deployments/$DEPLOYMENT_ID/run?beta=true" \
    -H "x-api-key: $ANTHROPIC_API_KEY" \
    -H "anthropic-version: 2026-10-21" \
    -H "anthropic-beta: managed-agents-2026-04-01"
  ```

  ```bash CLI
  ant beta:deployments run --deployment-id "$DEPLOYMENT_ID"
  ```

  ```python Python
  run = client.beta.deployments.run(deployment.id)
  ```

  ```typescript TypeScript
  const run = await client.beta.deployments.run(deployment.id);
  ```

  ```csharp C#
  var manualRun = await client.Beta.Deployments.Run(deployment.ID);
  ```

  ```go Go
  manualRun, err := client.Beta.Deployments.Run(ctx, deployment.ID, anthropic.BetaDeploymentRunParams{})
  if err != nil {
  	panic(err)
  }
  ```

  ```java Java
  var run = client.beta().deployments().run(deployment.id());
  ```

  ```php PHP
  $run = $client->beta->deployments->run($deployment->id);
  ```

  ```ruby Ruby
  run = client.beta.deployments.run(deployment.id)
  ```

  ```rust Rust
  let run = client.beta().deployments().run(&deployment.id).await?;
  ```
</CodeGroup>

## Availability

Scheduled deployments are in beta on every model.

### API support

#### Claude API, [Claude Platform on AWS](https://platform.claude.com/docs/en/build-with-claude/claude-platform-on-aws), [Claude Models on Google Cloud (Anthropic managed)](https://platform.claude.com/docs/en/build-with-claude/claude-models-on-google-cloud/anthropic-managed)

| API | Status | Models |
| ----- | ----- | ----- |
| [Managed Agents](https://platform.claude.com/docs/en/managed-agents/overview) | Beta | [All models](https://platform.claude.com/docs/en/models/overview) |

### Required beta headers

[Beta headers overview](https://platform.claude.com/docs/en/api/beta-headers)

Beta headers allow you to access experimental features and new model capabilities before they become part of the standard API.

* `managed-agents-2026-04-01`

### Data handling

[Data handling overview](https://platform.claude.com/docs/en/manage-claude/api-and-data-retention#feature-eligibility)

| Item | Zero data retention | HIPAA |
| ----- | ----- | ----- |
| Status | Not eligible | Not eligible |
| Details | Not eligible for ZDR, except for self-hosted Managed Agents under Legacy ZDR. Sessions are stateful resources; transcripts persist until you delete them. [Learn more](https://platform.claude.com/docs/en/managed-agents/self-hosted-data-and-access#how-long-data-is-kept) | Not eligible for HIPAA. Applies to all Managed Agents sub-features. |

Applicable endpoints:

* `/v1/agents`
* `/v1/sessions`
* `/v1/environments`