---
title: Session threads
url: https://platform.claude.com/docs/en/managed-agents/session-threads
description: List, interrupt, and archive the threads of a multiagent session, read their events, and handle tool permissions across them.
featureMetadata:
  topic:
    title: Managed Agents
    url: https://platform.claude.com/docs/en/managed-agents/overview
  status: beta
  betaHeader: managed-agents-2026-04-01
  zdr:
    eligibility: not-eligible
    note: Not eligible for ZDR, except for self-hosted Managed Agents under Legacy ZDR. Sessions are stateful resources; transcripts persist until you delete them.
  supportedModels:
    - claude-fable-5-2
    - claude-mythos-5-2
    - claude-fable-5-1
    - claude-mythos-5-1
    - claude-fable-5
    - claude-mythos-5
    - claude-mythos-preview
    - claude-opus-5-6
    - claude-opus-5-5
    - claude-opus-5
    - claude-sonnet-5-6
    - claude-sonnet-5-5
    - claude-sonnet-5
    - claude-haiku-5-5
    - claude-haiku-4-5-20251001
    - claude-opus-4-8
    - claude-opus-4-7
    - claude-opus-4-6
    - claude-sonnet-4-6
    - claude-opus-4-5-20251101
  supportedPlatforms:
    Claude API: beta
    Amazon Bedrock: beta
    Claude Platform on AWS: beta
    Claude Models on Google Cloud (Anthropic managed): beta
---

In a [multiagent session](https://platform.claude.com/docs/en/managed-agents/multiagent-orchestration), each agent works in its own **session thread**. This page covers how to list, interrupt, and archive threads, the events they send, and how tool permissions work across them. A [workflow run](https://platform.claude.com/docs/en/managed-agents/workflow-runs) creates session threads too.

## Primary thread and session threads

The **session-level event stream** (`/v1/sessions/{session_id}/events/stream`) is considered the **primary thread**, containing a condensed view of all activity across all threads. You don’t see the full activity from [subagents](https://platform.claude.com/docs/en/managed-agents/multiagent-orchestration#delegate-to-subagents), but you do see the start and end of their work, and blocking events such as tool permission requests.

**Session threads** are where you examine a specific agent’s activity.

The session `status` (csharp, go: `Status`) is an aggregation of all agent activity; if at least one thread is `running`, then the overall session status is `running` as well. A [workflow run](https://platform.claude.com/docs/en/managed-agents/workflow-runs) that’s running can keep the session `running` too, even while none of its threads is working. When no thread is working and a thread waits on your client, the session is `idle`; see [Know when the work is done](https://platform.claude.com/docs/en/managed-agents/workflow-runs#know-when-the-work-is-done).

A [session budget](https://platform.claude.com/docs/en/managed-agents/budgets) is a single shared cap across all of a session’s threads. As the cap is reached, threads pause independently, and each thread’s cost is priced at the thread’s own served model.

<Note>
  A session can have at most 25 child threads at a time. Idle threads count until you archive them, and the primary thread doesn’t count. The primary thread’s agent can call multiple copies of a single subagent, creating multiple threads associated with one `agent`. [Advisor consultation threads](https://platform.claude.com/docs/en/managed-agents/multiagent-orchestration#give-the-session-an-advisor) are exempt from this limit. So are a [workflow run](https://platform.claude.com/docs/en/managed-agents/workflow-runs)’s threads.
</Note>

## List threads

List all threads associated with a session as follows:

<CodeGroup>
  ```bash cURL
  curl -fsS "https://api.anthropic.com/v1/sessions/$SESSION_ID/threads" \
    -H "x-api-key: $ANTHROPIC_API_KEY" \
    -H "anthropic-version: 2026-10-21" \
    -H "anthropic-beta: managed-agents-2026-04-01"
  ```

  ```bash CLI
  ant beta:sessions:threads list --session-id "$SESSION_ID"
  ```

  ```python Python
  for thread in client.beta.sessions.threads.list(session.id):
      agent = thread.agent
      label = agent.type if agent.type == "advisor" else agent.name
      print(f"[{label}] {thread.status}")
  ```

  ```typescript TypeScript
  for await (const thread of client.beta.sessions.threads.list(session.id)) {
    const label = thread.agent.type === "advisor" ? thread.agent.type : thread.agent.name;
    console.log(`[${label}] ${thread.status}`);
  }
  ```

  ```csharp C#
  await foreach (var sessionThread in (await client.Beta.Sessions.Threads.List(session.ID)).Paginate())
  {
      var label = sessionThread.Agent.Name ?? sessionThread.Agent.Type.Raw();
      Console.WriteLine($"[{label}] {sessionThread.Status.Raw()}");
  }
  ```

  ```go Go
  threads := client.Beta.Sessions.Threads.ListAutoPaging(ctx, session.ID, anthropic.BetaSessionThreadListParams{})
  for threads.Next() {
  	thread := threads.Current()
  	label := cmp.Or(thread.Agent.Name, thread.Agent.Type)
  	fmt.Printf("[%s] %s\n", label, thread.Status)
  }
  if err := threads.Err(); err != nil {
  	panic(err)
  }
  ```

  ```java Java
  for (var thread : client.beta().sessions().threads().list(session.id()).autoPager()) {
      var agent = thread.agent();
      var label = agent.isAgent() ? agent.asAgent().name() : agent.type().asString();
      IO.println("[" + label + "] " + thread.status());
  }
  ```

  ```php PHP
  foreach ($client->beta->sessions->threads->list($session->id)->pagingEachItem() as $thread) {
      $label = $thread->agent instanceof \Anthropic\Beta\Agents\BetaManagedAgentsAdvisor
          ? $thread->agent->type
          : $thread->agent->name;
      echo "[{$label}] {$thread->status}\n";
  }
  ```

  ```ruby Ruby
  client.beta.sessions.threads.list(session.id).auto_paging_each do |thread|
    agent = thread.agent
    label = agent.type == :advisor ? agent.type : agent.name
    puts "[#{label}] #{thread.status}"
  end
  ```

  ```rust Rust
  let mut threads = client
      .beta()
      .sessions()
      .threads()
      .list(&session.id)
      .auto_pager();
  while let Some(thread) = threads.try_next().await? {
      let label = thread.agent.name().unwrap_or(thread.agent.kind());
      println!("[{label}] {}", thread.status);
  }
  ```
</CodeGroup>

The full list includes the primary thread. `parent_thread_id` (java: `parentThreadId`; php: `parentThreadID`; csharp, go: `ParentThreadID`) is `null` (python, rust: `None`; ruby: `nil`; java: `Optional.empty()`; go: `""`) for the primary thread. Every other thread is a child thread. `workflow_run_id` (java: `workflowRunId`; php: `workflowRunID`; csharp, go: `WorkflowRunID`) is `null` (python, rust: `None`; ruby: `nil`; java: `Optional.empty()`; go: `""`) except on [a run’s threads](https://platform.claude.com/docs/en/managed-agents/workflow-runs#a-runs-threads).

To list only threads that have certain statuses, add `statuses[]` to the request, and repeat it to give more than one status, as in `?statuses[]=running&statuses[]=idle`. Leave it out to return threads of every status.

## Interrupt a session thread

Send `user.interrupt` with `session_thread_id` (java: `sessionThreadId`; php: `sessionThreadID`; csharp, go: `SessionThreadID`) to stop a specific thread. Omitting `session_thread_id` (java: `sessionThreadId`; php: `sessionThreadID`; csharp, go: `SessionThreadID`) interrupts every non-archived thread in the session, including the primary. In a session with dynamic workflows, an interrupt ends no run, and one that names a run’s thread stops nothing. An interrupt closes other child threads’ pending tool calls, but don’t rely on it to close a run thread’s. See [Interrupt a session with runs open](https://platform.claude.com/docs/en/managed-agents/workflow-runs#interrupt-a-session-with-runs-open).

<CodeGroup>
  ```bash cURL
  curl -fsS "https://api.anthropic.com/v1/sessions/$SESSION_ID/events?beta=true" \
    -H "x-api-key: $ANTHROPIC_API_KEY" \
    -H "anthropic-version: 2026-10-21" \
    -H "anthropic-beta: managed-agents-2026-04-01" \
    -H "content-type: application/json" \
    -d '{
      "events": [
        {"type": "user.interrupt", "session_thread_id": "'"$THREAD_ID"'"}
      ]
    }'
  ```

  ```bash CLI
  ant beta:sessions:events send \
    --session-id "$SESSION_ID" \
    --event "{type: user.interrupt, session_thread_id: $THREAD_ID}"
  ```

  ```python Python
  client.beta.sessions.events.send(
      session.id,
      events=[{"type": "user.interrupt", "session_thread_id": thread.id}],
  )
  ```

  ```typescript TypeScript
  await client.beta.sessions.events.send(session.id, {
    events: [{ type: "user.interrupt", session_thread_id: thread.id }]
  });
  ```

  ```csharp C#
  await client.Beta.Sessions.Events.Send(session.ID, new()
  {
      Events = [new BetaManagedAgentsUserInterruptEventParams { SessionThreadID = thread.ID }],
  });
  ```

  ```go Go
  if _, err := client.Beta.Sessions.Events.Send(ctx, session.ID, anthropic.BetaSessionEventSendParams{
  	Events: []anthropic.BetaManagedAgentsEventParamsUnion{{
  		OfUserInterrupt: &anthropic.BetaManagedAgentsUserInterruptEventParams{
  			SessionThreadID: anthropic.String(thread.ID),
  		},
  	}},
  }); err != nil {
  	panic(err)
  }
  ```

  ```java Java
  client.beta().sessions().events().send(
      session.id(),
      EventSendParams.builder()
          .addEvent(BetaManagedAgentsUserInterruptEventParams.builder()
              .sessionThreadId(thread.id())
              .build())
          .build());
  ```

  ```php PHP
  $client->beta->sessions->events->send(
      $session->id,
      events: [
          ['type' => 'user.interrupt', 'session_thread_id' => $thread->id],
      ],
  );
  ```

  ```ruby Ruby
  client.beta.sessions.events.send_(
    session.id,
    events: [{type: "user.interrupt", session_thread_id: thread.id}]
  )
  ```

  ```rust Rust
  let interrupt =
      BetaManagedAgentsUserInterruptEventParams::new().session_thread_id(&thread.id);
  let params = EventSendParams::builder()
      .session_id(&session.id)
      .add_event(interrupt)
      .build();
  client.beta().sessions().events().send(params).await?;
  ```
</CodeGroup>

Against a subagent’s thread blocked on `requires_action`, the interrupt closes each pending tool call with an error tool result (“Tool execution was interrupted before completion. Please retry.”) and re-emits `session.thread_status_idle` with `stop_reason: end_turn` directly; the model is not sampled. Against a child thread that’s idle with `end_turn` or `budget_reached`, the interrupt is a no-op. An interrupt that names a terminated thread returns a 400 error. An interrupted child doesn’t send the primary thread’s agent the report it sends when a turn ends. While that agent waits on the child, it doesn’t start another turn until something else reaches it, such as a `user.message` or another thread’s report.

## Archive a session thread

Optionally archive a session thread when it has completed its work. Archiving a thread frees its place under the 25-child-thread limit. The server archives a [workflow run](https://platform.claude.com/docs/en/managed-agents/workflow-runs)’s threads itself. You don’t need to archive them, and you can’t while the run is open.

<CodeGroup>
  ```bash cURL
  curl -fsS -X POST "https://api.anthropic.com/v1/sessions/$SESSION_ID/threads/$THREAD_ID/archive" \
    -H "x-api-key: $ANTHROPIC_API_KEY" \
    -H "anthropic-version: 2026-10-21" \
    -H "anthropic-beta: managed-agents-2026-04-01"
  ```

  ```bash CLI
  ant beta:sessions:threads archive \
    --session-id "$SESSION_ID" \
    --thread-id "$THREAD_ID"
  ```

  ```python Python
  archived = client.beta.sessions.threads.archive(thread.id, session_id=session.id)
  print(archived.status, archived.archived_at)
  ```

  ```typescript TypeScript
  const archived = await client.beta.sessions.threads.archive(thread.id, {
    session_id: session.id
  });
  console.log(archived.status, archived.archived_at);
  ```

  ```csharp C#
  var archived = await client.Beta.Sessions.Threads.Archive(thread.ID, new() { SessionID = session.ID });
  Console.WriteLine($"{archived.Status} {archived.ArchivedAt}");
  ```

  ```go Go
  archived, err := client.Beta.Sessions.Threads.Archive(ctx, thread.ID, anthropic.BetaSessionThreadArchiveParams{
  	SessionID: session.ID,
  })
  if err != nil {
  	panic(err)
  }
  fmt.Println(archived.Status, archived.ArchivedAt)
  ```

  ```java Java
  var archived = client.beta().sessions().threads().archive(
      thread.id(),
      ThreadArchiveParams.builder()
          .sessionId(session.id())
          .build());
  IO.println(archived.status() + " " + archived.archivedAt().orElseThrow());
  ```

  ```php PHP
  $archived = $client->beta->sessions->threads->archive($thread->id, sessionID: $session->id);
  echo "{$archived->status} {$archived->archivedAt->format(DATE_ATOM)}\n";
  ```

  ```ruby Ruby
  archived = client.beta.sessions.threads.archive(thread.id, session_id: session.id)
  puts "#{archived.status} #{archived.archived_at}"
  ```

  ```rust Rust
  let params = ThreadArchiveParams::builder()
      .session_id(&session.id)
      .thread_id(&thread.id)
      .build();
  let archived = client.beta().sessions().threads().archive(params).await?;
  println!("{} {:?}", archived.status, archived.archived_at);
  ```
</CodeGroup>

Archiving succeeds only if the thread is `idle`. A thread that waits on `requires_action` counts as idle, so you can archive it directly. To archive a running thread, interrupt it first:

<CodeGroup>
  ```bash cURL
  # Interrupt the thread, then archive it
  curl -fsS "https://api.anthropic.com/v1/sessions/$SESSION_ID/events?beta=true" \
    -H "x-api-key: $ANTHROPIC_API_KEY" \
    -H "anthropic-version: 2026-10-21" \
    -H "anthropic-beta: managed-agents-2026-04-01" \
    -H "content-type: application/json" \
    -d '{
      "events": [
        {"type": "user.interrupt", "session_thread_id": "'"$THREAD_ID"'"}
      ]
    }'

  curl -fsS -X POST "https://api.anthropic.com/v1/sessions/$SESSION_ID/threads/$THREAD_ID/archive" \
    -H "x-api-key: $ANTHROPIC_API_KEY" \
    -H "anthropic-version: 2026-10-21" \
    -H "anthropic-beta: managed-agents-2026-04-01"
  ```

  ```bash CLI
  ant beta:sessions:events send \
    --session-id "$SESSION_ID" \
    --event "{type: user.interrupt, session_thread_id: $THREAD_ID}"

  ant beta:sessions:threads archive \
    --session-id "$SESSION_ID" \
    --thread-id "$THREAD_ID"
  ```

  ```python Python
  client.beta.sessions.events.send(
      session.id,
      events=[{"type": "user.interrupt", "session_thread_id": thread.id}],
  )
  archived = client.beta.sessions.threads.archive(thread.id, session_id=session.id)
  print(archived.status, archived.archived_at)
  ```

  ```typescript TypeScript
  await client.beta.sessions.events.send(session.id, {
    events: [{ type: "user.interrupt", session_thread_id: thread.id }]
  });
  const archived = await client.beta.sessions.threads.archive(thread.id, {
    session_id: session.id
  });
  console.log(archived.status, archived.archived_at);
  ```

  ```csharp C#
  await client.Beta.Sessions.Events.Send(session.ID, new()
  {
      Events = [new BetaManagedAgentsUserInterruptEventParams { SessionThreadID = thread.ID }],
  });
  archived = await client.Beta.Sessions.Threads.Archive(thread.ID, new() { SessionID = session.ID });
  Console.WriteLine($"{archived.Status} {archived.ArchivedAt}");
  ```

  ```go Go
  if _, err := client.Beta.Sessions.Events.Send(ctx, session.ID, anthropic.BetaSessionEventSendParams{
  	Events: []anthropic.BetaManagedAgentsEventParamsUnion{{
  		OfUserInterrupt: &anthropic.BetaManagedAgentsUserInterruptEventParams{
  			SessionThreadID: anthropic.String(thread.ID),
  		},
  	}},
  }); err != nil {
  	panic(err)
  }

  archived, err := client.Beta.Sessions.Threads.Archive(ctx, thread.ID, anthropic.BetaSessionThreadArchiveParams{
  	SessionID: session.ID,
  })
  if err != nil {
  	panic(err)
  }
  fmt.Println(archived.Status, archived.ArchivedAt)
  ```

  ```java Java
  client.beta().sessions().events().send(
      session.id(),
      EventSendParams.builder()
          .addEvent(BetaManagedAgentsUserInterruptEventParams.builder()
              .sessionThreadId(thread.id())
              .build())
          .build());

  archived = client.beta().sessions().threads().archive(
      thread.id(),
      ThreadArchiveParams.builder()
          .sessionId(session.id())
          .build());
  IO.println(archived.status() + " " + archived.archivedAt().orElseThrow());
  ```

  ```php PHP
  $client->beta->sessions->events->send(
      $session->id,
      events: [['type' => 'user.interrupt', 'session_thread_id' => $thread->id]],
  );
  $archived = $client->beta->sessions->threads->archive($thread->id, sessionID: $session->id);
  echo "{$archived->status} {$archived->archivedAt->format(DATE_ATOM)}\n";
  ```

  ```ruby Ruby
  client.beta.sessions.events.send_(
    session.id,
    events: [{type: "user.interrupt", session_thread_id: thread.id}]
  )
  archived = client.beta.sessions.threads.archive(thread.id, session_id: session.id)
  puts "#{archived.status} #{archived.archived_at}"
  ```

  ```rust Rust
  let interrupt =
      BetaManagedAgentsUserInterruptEventParams::new().session_thread_id(&thread.id);
  let params = EventSendParams::builder()
      .session_id(&session.id)
      .add_event(interrupt)
      .build();
  client.beta().sessions().events().send(params).await?;

  let params = ThreadArchiveParams::builder()
      .session_id(&session.id)
      .thread_id(&thread.id)
      .build();
  let archived = client.beta().sessions().threads().archive(params).await?;
  println!("{} {:?}", archived.status, archived.archived_at);
  ```
</CodeGroup>

## Primary thread events

These events surface multiagent activity on the primary thread at `/v1/sessions/{session_id}/events/stream`. Message-direction events are named relative to the thread whose stream they appear on: `agent.thread_message_received` means a message arrived on this thread from another thread, and `agent.thread_message_sent` means this thread sent one. The task that the primary thread’s agent delegates, for example, arrives on the child’s own stream as an `agent.thread_message_received` event.

| Type | Description |
| ----- | ----- |
| `session.thread_created` | A thread was created. Includes `session_thread_id` (java: `sessionThreadId`; php: `sessionThreadID`; csharp, go: `SessionThreadID`) and `agent_name` (java, php: `agentName`; csharp, go: `AgentName`). |
| `session.thread_status_running` | A thread started activity. |
| `session.thread_status_idle` | The agent associated with the thread is awaiting input. Includes a `stop_reason` (java, php: `stopReason`; csharp, go: `StopReason`) indicating why the agent stopped. |
| `session.thread_status_terminated` | A thread terminated and accepts no further input, for example, because it was archived or encountered an unrecoverable error. An advisor thread also terminates when its consultation ends. |
| `agent.thread_message_received` | On the primary thread, a subagent sent the primary thread’s agent a report or question. Includes `from_session_thread_id` (java: `fromSessionThreadId`; php: `fromSessionThreadID`; csharp, go: `FromSessionThreadID`), `from_agent_name` (java, php: `fromAgentName`; csharp, go: `FromAgentName`), and `content` (csharp, go: `Content`). |
| `agent.thread_message_sent` | On the primary thread, the primary thread’s agent sent a subagent a task or follow-up message. Includes `to_session_thread_id` (java: `toSessionThreadId`; php: `toSessionThreadID`; csharp, go: `ToSessionThreadID`), `to_agent_name` (java, php: `toAgentName`; csharp, go: `ToAgentName`), and `content` (csharp, go: `Content`). |

Advisor consultations emit these same thread events under the reserved name `anthropic.advisor`. The name appears as `agent_name` (java, php: `agentName`; csharp, go: `AgentName`) on the thread lifecycle events and as `from_agent_name` (java, php: `fromAgentName`; csharp, go: `FromAgentName`) on the advice delivery. See [Give the session an advisor](https://platform.claude.com/docs/en/managed-agents/multiagent-orchestration#give-the-session-an-advisor) for the sequence.

A [workflow run](https://platform.claude.com/docs/en/managed-agents/workflow-runs)’s threads show on the primary stream as follows:

* **Lifecycle events:** Each run thread sends `session.thread_created`, with the run’s `workflow_run_id` (java: `workflowRunId`; php: `workflowRunID`; csharp, go: `WorkflowRunID`), and its `session.thread_status_running`, `session.thread_status_idle`, and `session.thread_status_terminated` events.
* **Message events:** A run thread’s prompt, an `agent.thread_message_received` event, stays on its own stream.
* **Run events:** `workflow_run.*` events also arrive on this stream; see [Run events](https://platform.claude.com/docs/en/managed-agents/workflow-runs#run-events).
* **Tool calls that wait on you:** The server cross-posts a run thread’s tool calls that need your client to this stream, as for any child thread. See [Tool permissions and custom tools](https://platform.claude.com/docs/en/managed-agents/session-threads#tool-permissions-and-custom-tools).

## Session thread events

Critical events are proxied to the primary thread. However, you might still want to investigate a specific agent’s reasoning and tool calls. To do so, stream or list the events from the associated session thread.

Each session thread has its own event stream at `/v1/sessions/{session_id}/threads/{thread_id}/stream`, and it accepts the same `event_deltas[]` parameter as the session-level stream, so you can preview a subagent’s text as the model generates it. A connection previews only the thread it’s reading: a child thread’s previews never appear on the session-level stream, so to watch a subagent live, open its own thread stream. See [Preview session thread events](https://platform.claude.com/docs/en/managed-agents/event-deltas#preview-session-thread-events) for opting in, accumulating, and reconciling previews.

In a workflow run, the server runs a workflow: a program that the primary thread’s agent writes. On each of the run’s threads, the first `agent.thread_message_received` is the prompt that the workflow wrote. Its `from_session_thread_id` (java: `fromSessionThreadId`; php: `fromSessionThreadID`; csharp, go: `FromSessionThreadID`) is the primary thread’s ID, and the API doesn’t set its `from_agent_name` (java, php: `fromAgentName`; csharp, go: `FromAgentName`). The API doesn’t guarantee the prompt’s text, so don’t parse it. The thread’s `session.thread_status_terminated` event, on the primary thread’s stream, tells you the thread is done. No event records the result it returned to the workflow.

A thread’s stream doesn’t replay earlier events. Right after `session.thread_created`, the event list of a run’s thread can be empty, because the server writes the thread’s first event after it. So open the thread’s stream first, then list the thread’s events, and skip each streamed event whose `id` (csharp, go: `ID`) the list returned.

<Tabs>
  <Tab title="Stream session thread events">
    <CodeGroup>
      ```bash cURL
      curl -fsSN "https://api.anthropic.com/v1/sessions/$SESSION_ID/threads/$THREAD_ID/stream?beta=true" \
        -H "x-api-key: $ANTHROPIC_API_KEY" \
        -H "anthropic-version: 2026-10-21" \
        -H "anthropic-beta: managed-agents-2026-04-01"
      ```

      ```bash CLI
      ant beta:sessions:threads:events stream \
        --session-id "$SESSION_ID" \
        --thread-id "$THREAD_ID"
      ```

      ```python Python
      with client.beta.sessions.threads.events.stream(
          thread.id,
          session_id=session.id,
      ) as stream:
          for event in stream:
              match event.type:
                  case "agent.message":
                      for block in event.content:
                          if block.type == "text":
                              print(block.text, end="")
                  case "session.thread_status_idle":
                      break
      ```

      ```typescript TypeScript
      const stream = await client.beta.sessions.threads.events.stream(thread.id, {
        session_id: session.id
      });

      loop: for await (const event of stream) {
        switch (event.type) {
          case "agent.message":
            for (const block of event.content) {
              if (block.type === "text") {
                process.stdout.write(block.text);
              }
            }
            break;
          case "session.thread_status_idle":
            break loop;
        }
      }
      ```

      ```csharp C#
      await foreach (var evt in client.Beta.Sessions.Threads.Events.StreamStreaming(thread.ID, new() { SessionID = session.ID }))
      {
          if (evt.Value is BetaManagedAgentsAgentMessageEvent message)
          {
              foreach (var block in message.Content)
              {
                  if (block.Value is BetaManagedAgentsTextBlock textBlock)
                  {
                      Console.Write(textBlock.Text);
                  }
              }
          }
          else if (evt.Value is BetaManagedAgentsSessionThreadStatusIdleEvent)
          {
              break;
          }
      }
      ```

      ```go Go
      	stream := client.Beta.Sessions.Threads.Events.StreamEvents(ctx, thread.ID, anthropic.BetaSessionThreadEventStreamParams{
      		SessionID: session.ID,
      	})
      	defer stream.Close()

      loop:
      	for stream.Next() {
      		event := stream.Current()
      		switch event.Type {
      		case "agent.message":
      			for _, block := range event.AsAgentMessage().Content {
      				if block.Type == "text" {
      					fmt.Print(block.Text)
      				}
      			}
      		case "session.thread_status_idle":
      			break loop
      		}
      	}
      	if err := stream.Err(); err != nil {
      		panic(err)
      	}
      ```

      ```java Java
      try (var streamResponse = client.beta().sessions().threads().events().streamStreaming(
          thread.id(),
          EventStreamParams.builder()
              .sessionId(session.id())
              .build()
      )) {
          loop:
          for (var event : streamResponse) {
              switch (event.type().value()) {
                  case AGENT_MESSAGE -> {
                      for (var block : event.asAgentMessage().content()) {
                          block.text().ifPresent(textBlock -> IO.print(textBlock.text()));
                      }
                  }
                  case SESSION_THREAD_STATUS_IDLE -> {
                      break loop;
                  }
              }
          }
      }
      ```

      ```php PHP
      $stream = $client->beta->sessions->threads->events->streamStream(
          $thread->id,
          sessionID: $session->id,
      );

      foreach ($stream as $event) {
          switch (true) {
              case $event instanceof \Anthropic\Beta\Sessions\Events\ManagedAgentsAgentMessageEvent:
                  foreach ($event->content as $block) {
                      if ($block instanceof \Anthropic\Beta\Sessions\Events\ManagedAgentsTextBlock) {
                          echo $block->text;
                      }
                  }
                  break;
              case $event instanceof \Anthropic\Beta\Sessions\Events\ManagedAgentsSessionThreadStatusIdleEvent:
                  break 2;
          }
      }
      ```

      ```ruby Ruby
      client.beta.sessions.threads.events.stream_events(thread.id, session_id: session.id).each do |event|
        case event
        when Anthropic::Beta::Sessions::BetaManagedAgentsAgentMessageEvent
          event.content.each do |block|
            print block.text if block.is_a?(Anthropic::Beta::Sessions::BetaManagedAgentsTextBlock)
          end
        when Anthropic::Beta::Sessions::BetaManagedAgentsSessionThreadStatusIdleEvent
          break
        end
      end
      ```

      ```rust Rust
      use anthropic::types::beta::sessions::{
          events::BetaManagedAgentsAgentMessageContentBlock as Block,
          threads::BetaManagedAgentsStreamSessionThreadEvents as Event,
      };

      let events = client.beta().sessions().threads().events();
      let params = EventStreamParams::builder()
          .session_id(&session.id)
          .thread_id(&thread.id)
          .build();
      let mut stream = events.stream(params).await?;
      while let Some(event) = stream.try_next().await? {
          match event {
              Event::AgentMessage(event) => {
                  for block in event.content {
                      if let Block::Text(block) = block {
                          print!("{}", block.text);
                      }
                  }
              }
              Event::SessionThreadStatusIdle(_) => break,
              _ => {}
          }
      }
      ```
    </CodeGroup>
  </Tab>

  <Tab title="List session thread events">
    List all past session thread events to pull a complete history.

    <CodeGroup>
      ```bash cURL
      curl -fsS "https://api.anthropic.com/v1/sessions/$SESSION_ID/threads/$THREAD_ID/events" \
        -H "x-api-key: $ANTHROPIC_API_KEY" \
        -H "anthropic-version: 2026-10-21" \
        -H "anthropic-beta: managed-agents-2026-04-01"
      ```

      ```bash CLI
      ant beta:sessions:threads:events list \
        --session-id "$SESSION_ID" \
        --thread-id "$THREAD_ID"
      ```

      ```python Python
      for event in client.beta.sessions.threads.events.list(
          thread.id,
          session_id=session.id,
      ):
          print(f"[{event.type}] {event.processed_at}")
      ```

      ```typescript TypeScript
      for await (const event of client.beta.sessions.threads.events.list(thread.id, {
        session_id: session.id
      })) {
        console.log(`[${event.type}] ${event.processed_at}`);
      }
      ```

      ```csharp C#
      var page = await client.Beta.Sessions.Threads.Events.List(thread.ID, new() { SessionID = session.ID });
      await foreach (var evt in page.Paginate())
      {
          Console.WriteLine($"[{evt.Type.Raw()}] {evt.ProcessedAt}");
      }
      ```

      ```go Go
      pager := client.Beta.Sessions.Threads.Events.ListAutoPaging(ctx, thread.ID, anthropic.BetaSessionThreadEventListParams{
      	SessionID: session.ID,
      })
      for pager.Next() {
      	event := pager.Current()
      	fmt.Printf("[%s] %s\n", event.Type, event.ProcessedAt)
      }
      if err := pager.Err(); err != nil {
      	panic(err)
      }
      ```

      ```java Java
      for (var event : client.beta().sessions().threads().events().list(
              thread.id(),
              EventListParams.builder()
                  .sessionId(session.id())
                  .build()
      ).autoPager()) {
          var processedAt = event.processedAt().map(OffsetDateTime::toString).orElse("pending");
          IO.println("[" + event.type().asString() + "] " + processedAt);
      }
      ```

      ```php PHP
      foreach (
          $client->beta->sessions->threads->events->list(
              $thread->id,
              sessionID: $session->id,
          )->pagingEachItem() as $event
      ) {
          echo "[{$event->type}] {$event->processedAt->format(DATE_RFC3339)}\n";
      }
      ```

      ```ruby Ruby
      client.beta.sessions.threads.events.list(
        thread.id,
        session_id: session.id
      ).auto_paging_each do |event|
        puts "[#{event.type}] #{event.processed_at}"
      end
      ```

      ```rust Rust
      let events = client.beta().sessions().threads().events();
      let params = EventListParams::builder()
          .session_id(&session.id)
          .thread_id(&thread.id)
          .build();
      let mut history = events.list(params).auto_pager();
      while let Some(event) = history.try_next().await? {
          println!("[{}] {:?}", event.kind(), event.processed_at());
      }
      ```
    </CodeGroup>
  </Tab>
</Tabs>

## Tool permissions and custom tools

If a subagent needs something from your client, such as [permission](https://platform.claude.com/docs/en/managed-agents/events-and-streaming#tool-confirmation) to run a tool call or the [result of a custom tool](https://platform.claude.com/docs/en/managed-agents/events-and-streaming#handling-custom-tool-calls), the event is cross-posted to the **primary thread** with `session_thread_id` identifying the originating session thread. A tool call needs your permission under `always_ask`, or under [`auto`](https://platform.claude.com/docs/en/managed-agents/permission-policies#let-the-server-evaluate-each-call-with-auto) when the server reaches no determination.

```json
{
  "type": "session.thread_status_idle",
  "id": "sevt_01ABC...",
  "session_thread_id": "sthr_01DEF...",
  "agent_name": "code-reviewer",
  "stop_reason": {
    "type": "requires_action",
    "event_ids": ["sevt_01XYZ..."]
  }
}
```

Post `user.tool_confirmation` (with `tool_use_id` (java: `toolUseId`; php: `toolUseID`; csharp, go: `ToolUseID`)) or `user.custom_tool_result` (with `custom_tool_use_id` (java: `customToolUseId`; php: `customToolUseID`; csharp, go: `CustomToolUseID`)); the server routes the response to the correct thread automatically. The response can appear on the primary thread and on the subagent’s thread with different `id` (csharp, go: `ID`) values. To match the two copies, compare `type` (csharp, go: `Type`) and `tool_use_id` (java: `toolUseId`; php: `toolUseID`; csharp, go: `ToolUseID`) (or `custom_tool_use_id` (java: `customToolUseId`; php: `customToolUseID`; csharp, go: `CustomToolUseID`)), not `id` (csharp, go: `ID`).

The session goes `idle` only when no thread is `running`, so `session.status_idle` can arrive long after a subagent’s call. You don’t have to wait for it: act on each call’s outcome as soon as the cross-posted `agent.custom_tool_use` event arrives. See [Act on the outcome of each call](https://platform.claude.com/docs/en/managed-agents/permission-policies#act-on-the-outcome-of-each-call).

Under `auto`, your `user.message` events can lead the server to allow a call it would otherwise deny. Nothing in a subagent’s thread counts as your intent. Your client posts no messages there, and the messages that the primary thread’s agent sends the subagent don’t count. When the server denies a call under `auto`, nothing is cross-posted: the event and the error tool result appear only on the subagent’s own [thread stream](https://platform.claude.com/docs/en/managed-agents/session-threads#session-thread-events), and the subagent keeps running.

The following example goes inside the event loop of the [tool confirmation handler](https://platform.claude.com/docs/en/managed-agents/events-and-streaming#tool-confirmation). Use it only in a session that has no custom tools and doesn’t run in a self-hosted sandbox. For each ID in `stop_reason.event_ids`, it sends a `user.tool_confirmation` that allows the call.

<CodeGroup exclude="shell:cURL, shell:CLI">
  <CodeGroupItem language="cURL">
    This workflow needs more logic than a single shell command. Use the [Anthropic SDK](https://platform.claude.com/docs/en/cli-sdks-libraries/overview) to run it.
  </CodeGroupItem>

  <CodeGroupItem language="CLI">
    This workflow needs more logic than a single shell command. Use the [Anthropic SDK](https://platform.claude.com/docs/en/cli-sdks-libraries/overview) to run it.
  </CodeGroupItem>

  ```python Python
  for event_id in stop.event_ids:
      client.beta.sessions.events.send(
          session.id,
          events=[
              {
                  "type": "user.tool_confirmation",
                  "tool_use_id": event_id,
                  "result": "allow",
              }
          ],
      )
  ```

  ```typescript TypeScript
  for (const eventId of stop.event_ids) {
    await client.beta.sessions.events.send(session.id, {
      events: [
        {
          type: "user.tool_confirmation",
          tool_use_id: eventId,
          result: "allow"
        }
      ]
    });
  }
  ```

  ```csharp C#
  foreach (var eventId in requiresAction.EventIds)
  {
      await client.Beta.Sessions.Events.Send(session.ID, new()
      {
          Events =
          [
              new BetaManagedAgentsUserToolConfirmationEventParams
              {
                  ToolUseID = eventId,
                  Result = BetaManagedAgentsUserToolConfirmationEventParamsResult.Allow,
              },
          ],
      });
  }
  ```

  ```go Go
  for _, eventID := range stopReason.EventIDs {
  	params := anthropic.BetaManagedAgentsUserToolConfirmationEventParams{
  		ToolUseID: eventID,
  		Result:    anthropic.BetaManagedAgentsUserToolConfirmationEventParamsResultAllow,
  	}
  	if _, err := client.Beta.Sessions.Events.Send(ctx, session.ID, anthropic.BetaSessionEventSendParams{
  		Events: []anthropic.BetaManagedAgentsEventParamsUnion{{OfUserToolConfirmation: &params}},
  	}); err != nil {
  		panic(err)
  	}
  }
  ```

  ```java Java
  for (var eventId : pendingToolUseIds) {
      client.beta().sessions().events().send(
          session.id(),
          EventSendParams.builder()
              .addEvent(BetaManagedAgentsUserToolConfirmationEventParams.builder()
                  .toolUseId(eventId)
                  .result(BetaManagedAgentsUserToolConfirmationEventParams.Result.ALLOW)
                  .build())
              .build()
      );
  }
  ```

  ```php PHP
  foreach ($event->stopReason->eventIDs as $eventId) {
      $client->beta->sessions->events->send($session->id, events: [[
          'type' => 'user.tool_confirmation',
          'tool_use_id' => $eventId,
          'result' => 'allow',
      ]]);
  }
  ```

  ```ruby Ruby
  event_ids.each do |event_id|
    client.beta.sessions.events.send_(session.id, events: [{
      type: "user.tool_confirmation",
      tool_use_id: event_id,
      result: "allow"
    }])
  end
  ```

  ```rust Rust
  for event_id in stop.event_ids {
      let allow = BetaManagedAgentsUserToolConfirmationResult::Allow;
      let confirmation =
          BetaManagedAgentsEventParams::user_tool_confirmation(event_id, allow);
      let params = EventSendParams::builder()
          .session_id(&session.id)
          .events([confirmation])
          .build();
      client.beta().sessions().events().send(params).await?;
  }
  ```
</CodeGroup>

The previous pattern answers the calls that an idle event lists. On the primary stream, a subagent’s `session.thread_status_idle` event can arrive before the `agent.tool_use`, `agent.mcp_tool_use`, or `agent.custom_tool_use` events that its `stop_reason.event_ids` lists. A `user.tool_confirmation` for a call whose event hasn’t arrived yet can return a 400 error. To avoid that, answer each call whose [`evaluated_permission` (java, php: `evaluatedPermission`; csharp, go: `EvaluatedPermission`) value](https://platform.claude.com/docs/en/managed-agents/permission-policies#see-how-each-call-was-evaluated) is `ask` when its own event arrives on the primary stream.

## Availability

Session threads are in beta on every model.

### API support

* **[Managed Agents](https://platform.claude.com/docs/en/managed-agents/overview)**: Always on.

#### Claude API, [Amazon Bedrock](https://platform.claude.com/docs/en/build-with-claude/claude-in-amazon-bedrock), [Claude Platform on AWS](https://platform.claude.com/docs/en/build-with-claude/claude-platform-on-aws), [Claude Models on Google Cloud (Anthropic managed)](https://platform.claude.com/docs/en/build-with-claude/claude-models-on-google-cloud/anthropic-managed)

| API | Status | Models |
| ----- | ----- | ----- |
| [Managed Agents](https://platform.claude.com/docs/en/managed-agents/overview) | Beta | [All models](https://platform.claude.com/docs/en/models/overview) |

### Required beta headers

[Beta headers overview](https://platform.claude.com/docs/en/api/beta-headers)

Beta headers allow you to access experimental features and new model capabilities before they become part of the standard API.

* `managed-agents-2026-04-01`

### Data handling

[Data handling overview](https://platform.claude.com/docs/en/manage-claude/api-and-data-retention#feature-eligibility)

| Item | Zero data retention | HIPAA |
| ----- | ----- | ----- |
| Status | Not eligible | Not eligible |
| Details | Not eligible for ZDR, except for self-hosted Managed Agents under Legacy ZDR. Sessions are stateful resources; transcripts persist until you delete them. [Learn more](https://platform.claude.com/docs/en/managed-agents/self-hosted-data-and-access#how-long-data-is-kept) | Not eligible for HIPAA. Applies to all Managed Agents sub-features. |

Applicable endpoints:

* `/v1/agents`
* `/v1/sessions`
* `/v1/environments`