---
title: Workflow runs
url: https://platform.claude.com/docs/en/managed-agents/workflow-runs
description: "Follow an agent's workflow runs: their states and events, when the work is done, requests while a run is open, budgets, and limits."
featureMetadata:
  topic:
    title: Managed Agents
    url: https://platform.claude.com/docs/en/managed-agents/overview
  status: beta
  betaHeader: managed-agents-2026-04-01
  zdr:
    eligibility: not-eligible
    note: Not eligible for ZDR, except for self-hosted Managed Agents under Legacy ZDR. Sessions are stateful resources; transcripts persist until you delete them.
  supportedModels:
    - claude-fable-5-2
    - claude-mythos-5-2
    - claude-fable-5-1
    - claude-mythos-5-1
    - claude-fable-5
    - claude-mythos-5
    - claude-mythos-preview
    - claude-opus-5-6
    - claude-opus-5-5
    - claude-opus-5
    - claude-sonnet-5-6
    - claude-sonnet-5-5
    - claude-sonnet-5
    - claude-haiku-5-5
    - claude-haiku-4-5-20251001
    - claude-opus-4-8
    - claude-opus-4-7
    - claude-opus-4-6
    - claude-sonnet-4-6
    - claude-opus-4-5-20251101
  supportedPlatforms:
    Claude API: beta
    Claude Platform on AWS: beta
    Claude Models on Google Cloud (Anthropic managed): beta
---

A **workflow** is a program that an agent writes to run many agents and combine what they return. A **workflow run** is the execution of one workflow. **[Dynamic workflows](https://platform.claude.com/docs/en/managed-agents/multiagent-orchestration#dynamic-workflows)** is the feature that lets an agent write workflows and start runs. You turn it on or off with the `workflows` (csharp, go: `Workflows`) setting in the agent’s `multiagent` (csharp, go: `Multiagent`) block.

The server runs a workflow in the background. Its agents work in [session threads](https://platform.claude.com/docs/en/managed-agents/session-threads) that the server creates as the workflow needs them. You follow runs on the session’s [event stream](https://platform.claude.com/docs/en/managed-agents/events-and-streaming). To stop a run, ask the agent to stop it (see [Interrupt a session with runs open](https://platform.claude.com/docs/en/managed-agents/workflow-runs#interrupt-a-session-with-runs-open)).

## How dynamic workflows work

The agent that the session runs writes each workflow for the work that you describe. A workflow is a program: it runs other agents, collects what each one returns, and combines the results. That way, the agent can take on a task that is too large for one conversation, such as a review of hundreds of documents. During a run, the agent can keep working or end its turn, and it can check on the run.

<Frame>
  ![Layers of a workflow run: the run, its two phases, and the agent threads in each. Results pass from one phase to the next.](https://platform.claude.com/docs/images/workflow-anatomy.svg)

  * Who does the work
    * Agent on the primary thread
    * Workflow run
      * The server runs the workflow in the background
      * Phases of the run
        * Phase: Read the contracts
          * Agent threads in this phase
            * Agent thread
            * Agent thread
            * Agent thread
          * Agents work at the same time
        * Phase: Reconcile the findings
          * Agent threads in this phase
            * Agent thread
          * An agent works with the results
          * The program chooses what runs here and can repeat a step
  * What happens, in order
    * The agent writes a workflow (a program) and starts a run
      * From the agent to the workflow run
    * The program passes the results on
      * From the first phase to the second phase
    * Inside the second phase, the program can repeat a step
    * When the run ends, the agent reads what the run did
      * From the workflow run to the agent
</Frame>

The diagram shows one example. Each workflow that the agent writes has its own phases and agents. A run has these layers:

* **Workflow run:** The server runs the workflow in the background, as one workflow run. A session can have several runs open at the same time.
* **Phases:** A workflow can divide its work into phases. A phase is a named stage of the run, such as “Read the contracts.” You follow a run’s progress by its phase events.
* **Agent threads:** In a phase, the program runs agents. Each agent works in its own [session thread](https://platform.claude.com/docs/en/managed-agents/session-threads), on a prompt that the program wrote. An agent in a run can be an inline agent, which the program defines itself. It can also be a [predefined agent](https://platform.claude.com/docs/en/managed-agents/multiagent-orchestration#predefined-and-inline-agents), which you list in the `predefined_agents` (java, php: `predefinedAgents`; csharp, go: `PredefinedAgents`) list of `workflows` (csharp, go: `Workflows`). For what each thread shows, see [A run’s threads](https://platform.claude.com/docs/en/managed-agents/workflow-runs#a-runs-threads).

The program can do the following:

* **Run agents at the same time:** The program can run many agents at the same time, which is called fanning out. In the diagram, three agents read contracts in the first phase.
* **Pass results from one agent to another:** Each agent returns its result to the program. The program can pass that result on to another agent. In the diagram, the agent in the second phase works with what the first three returned. A run’s agents also work with the same files, in the session’s sandbox.
* **Take the next step by itself:** An agent’s result goes to the program, not to the agent that the session runs. The program determines which agents run next, and it writes their prompts.
* **Repeat and choose:** Inside a phase, the program can repeat work and choose its next step from what an agent returned. For example, it can have a draft revised until a review passes or a set number of rounds is used up. In the diagram, the program can repeat a step inside the second phase.
* **Handle a failed agent:** When one of its agents fails, the server usually runs that agent once more, on a new thread, while the run’s other agents keep working. If it fails again, the program can handle the failure or let it end the run. If the program handles a failure, the run can still end `completed`, so tell the agent that the session runs to report what failed.

When the run ends, the agent that the session runs gets a turn to read what the run did. It can then answer you or start another run. [Run events](https://platform.claude.com/docs/en/managed-agents/workflow-runs#run-events) lists the cases where that turn comes later or doesn’t come.

You can guide how a run does the work, for example, how it splits the work and what it does when an agent fails. See [Tell the agent when to use a run](https://platform.claude.com/docs/en/managed-agents/multiagent-orchestration#tell-the-agent-when-to-use-a-run).

There’s no approval step before a run starts: the agent starts a run in the same turn that it writes the workflow. To review a plan first, tell the agent to describe the run and wait for your approval. As a run starts, `workflow_run.created` shows its name, description, and phases. If a run starts that you didn’t approve, ask the agent to stop it (see [Interrupt a session with runs open](https://platform.claude.com/docs/en/managed-agents/workflow-runs#interrupt-a-session-with-runs-open)).

## How a run moves through its states

<Frame>
  ![Workflow run states: running, idle, and ended, and what moves a run from one to another.](https://platform.claude.com/docs/images/workflow-run-states.svg)

  A run starts in Running when the agent starts it, or in Idle when the agent starts it after the budget is reached. A running run moves to Idle when the budget is reached, and an idle run moves back to Running when the budget is raised or removed. A running run moves to Ended when the workflow finishes, the agent stops it, it fails, its lifetime passes, or the session is archived. An idle run can end too, for example when the agent stops it or the session is archived.
</Frame>

A run starts as running or as idle. Reaching the budget, for example, pauses a running run, which makes it idle. Raising or removing the budget then makes it run again, unless an interrupt paused it too. A running run ends when its workflow completes, the agent stops it, it fails, its lifetime passes, or the session is archived. An idle run can end too, for example, when the agent stops it or the session is archived.

A run is **open** from its `workflow_run.created` event until its `workflow_run.status_ended` event, whether it’s running or idle. A run is idle while it’s paused, for example, at the session’s budget. A run has a [lifetime limit](https://platform.claude.com/docs/en/managed-agents/workflow-runs#limits), which the agent can set when it starts the run. Time that a run spends waiting on your client counts toward that lifetime. A pause doesn’t stop a run’s lifetime from passing, so a run that stays paused can end with `timeout_error`. The following events report a run’s start, its phases, and its end. A pause at the budget sends one too. A pause after an interrupt might send none. Every `workflow_run.*` event includes `workflow_run_id` (java: `workflowRunId`; php: `workflowRunID`; csharp, go: `WorkflowRunID`), which is `null` (python, rust: `None`; ruby: `nil`; java: `Optional.empty()`; go: `""`) only on a `workflow_run.error` when no run was created.

## Run events

Run events arrive on the session’s event stream, which is the primary thread’s stream, and listing the session’s events returns them too. Run events don’t [trigger webhooks](https://platform.claude.com/docs/en/managed-agents/webhooks). Status events from the run’s threads arrive on the same stream. Each names its thread in `session_thread_id` (java: `sessionThreadId`; php: `sessionThreadID`; csharp, go: `SessionThreadID`), and a run’s threads are the ones whose `session.thread_created` event had the run’s `workflow_run_id` (java: `workflowRunId`; php: `workflowRunID`; csharp, go: `WorkflowRunID`).

| Event | When it arrives | What to do |
| ----- | ----- | ----- |
| `workflow_run.created` | The agent started a run. Includes `workflow_run_id` (java: `workflowRunId`; php: `workflowRunID`; csharp, go: `WorkflowRunID`) (`wrun_…`), the run’s `name` (csharp, go: `Name`) and `description` (csharp, go: `Description`), and `phases` (csharp, go: `Phases`), the phases the workflow declares, each with an `id` (csharp, go: `ID`), a `name` (csharp, go: `Name`), and a `description` (csharp, go: `Description`). A `description` (csharp, go: `Description`) is `null` (python, rust: `None`; ruby: `nil`; java: `Optional.empty()`; go: `""`) when the workflow gives none. `phases` (csharp, go: `Phases`) is always present and can be empty. The run’s and phases’ `name` (csharp, go: `Name`) and `description` (csharp, go: `Description`) are text the model wrote, so they can repeat words from your request. A run’s `name` (csharp, go: `Name`) can also be one the server assigned. | Track the run as open. Show its `name` (csharp, go: `Name`), and progress against `phases` (csharp, go: `Phases`). |
| `workflow_run.status_running` | When the run starts its work, which can be a while after `created`, and each time it resumes after a pause at the budget. A resume after an interrupt might not send it. A run that starts idle might get `workflow_run.status_idle` first. | Show the run as running. |
| `workflow_run.status_idle` | The run paused, for example, at the session’s budget. The event doesn’t say why. A pause after an interrupt might not send it. | To continue, see [Cost and budgets](https://platform.claude.com/docs/en/managed-agents/workflow-runs#cost-and-budgets) or [Interrupt a session with runs open](https://platform.claude.com/docs/en/managed-agents/workflow-runs#interrupt-a-session-with-runs-open). |
| `workflow_run.phase_started`, `workflow_run.phase_ended` | The workflow entered or left a phase, or the run’s end closed a phase that was still open. The end event doesn’t say whether the phase’s work completed. Both include `workflow_run_phase_id` (java: `workflowRunPhaseId`; php: `workflowRunPhaseID`; csharp, go: `WorkflowRunPhaseID`). The end also has `phase_started_id` (java: `phaseStartedId`; php: `phaseStartedID`; csharp, go: `PhaseStartedID`), the `id` (csharp, go: `ID`) of the start event it closes. Neither has the phase’s name: look it up by `workflow_run_phase_id` (java: `workflowRunPhaseId`; php: `workflowRunPhaseID`; csharp, go: `WorkflowRunPhaseID`) in the `phases` (csharp, go: `Phases`) of `workflow_run.created`. | Update progress. Phases run one at a time, in the order of `phases` (csharp, go: `Phases`), each at most once, but the API doesn’t guarantee it. Match a phase’s end to its start by `phase_started_id` (java: `phaseStartedId`; php: `phaseStartedID`; csharp, go: `PhaseStartedID`). Handle more than one open phase, a phase that isn’t in `phases` (csharp, go: `Phases`), and a listed phase that never starts, even in a run that completes. Every phase that starts also ends, before the run’s `workflow_run.status_ended`. |
| `workflow_run.status_ended` | The run ended. Always the last of the run’s `workflow_run.*` events. Includes `result` (csharp, go: `Result`). | Read `result` (csharp, go: `Result`) (next table). The agent then gets a turn to read how the run ended. At the budget, or while the primary thread waits on your client, that turn comes later. After an interrupt, that turn might not come: send a `user.message`, or read `result` (csharp, go: `Result`) yourself. After an archive or termination, it doesn’t come. |
| `workflow_run.error` | The server reports an error of a run, or a start that it refused. A run that ends in `error` gets this event, with the same error, before its `workflow_run.status_ended`. Includes `error` (csharp, go: `Error`): a `type` (csharp, go: `Type`) and a `message` (csharp, go: `Message`) that is safe to log. `workflow_run_id` (java: `workflowRunId`; php: `workflowRunID`; csharp, go: `WorkflowRunID`) is `null` (python, rust: `None`; ruby: `nil`; java: `Optional.empty()`; go: `""`) when no run was created. | Log it, and don’t take it as the run’s end. If `workflow_run_id` (java: `workflowRunId`; php: `workflowRunID`; csharp, go: `WorkflowRunID`) is `null` (python, rust: `None`; ruby: `nil`; java: `Optional.empty()`; go: `""`), no run started. Otherwise keep tracking the run until its `workflow_run.status_ended`. |

With [async tools](https://platform.claude.com/docs/en/managed-agents/async-tools), the agent can read how a run ended while a call waits on your client.

| `result` | Meaning |
| ----- | ----- |
| `{"type": "completed"}` | The workflow finished running. The result doesn’t say whether the work passed. A run can end `completed` even though work on its threads failed, or a thread couldn’t be created. To find failed work, read the events of each of the [run’s threads](https://platform.claude.com/docs/en/managed-agents/workflow-runs#a-runs-threads). |
| `{"type": "stopped"}` | The agent stopped the run, or the session was archived. The event doesn’t say which. Don’t treat these as the only causes. |
| `error` with `timeout_error` | The run reached its [lifetime limit](https://platform.claude.com/docs/en/managed-agents/workflow-runs#limits), which the agent can set. |
| `error` with `program_error` | The workflow failed. Its code failed, or it broke a rule for workflows, other than a limit. Or one of the run’s threads failed, or couldn’t be created, and the workflow let that end the run. |
| `error` with `thread_limit_error` | The run went over its [limit on the agents that a workflow starts](https://platform.claude.com/docs/en/managed-agents/workflow-runs#limits). |
| `error` with `unknown_error` | The server couldn’t continue the run, or the run went over one of the server’s other limits on workflows. |

An error result looks like `{"type": "error", "error": {"type": "timeout_error", "message": "..."}}`, where `message` is safe to log. Treat an unrecognized `result.type` as a run that ended some other way, and an unrecognized `error.type` as an error. When something the session depends on fails, such as the model, an MCP server, credentials, or billing, the failing thread’s stream gets a `session.error`. That doesn’t end a run by itself. But if it makes one of the run’s threads fail, and the workflow lets that end the run, the run ends with `program_error`.

For example, you ask the [contract-review agent](https://platform.claude.com/docs/en/managed-agents/multiagent-orchestration#turn-on-dynamic-workflows) which of 300 contracts have a change-of-control clause, and the agent starts a run:

1. `workflow_run.created` names the run “Find change-of-control clauses” and lists the phases “Read the contracts” and “Reconcile the findings” in `phases` (csharp, go: `Phases`). Then `workflow_run.status_running` follows.
2. Phase events mark each phase, and each thread the run creates sends `session.thread_created` with the run’s `workflow_run_id` (java: `workflowRunId`; php: `workflowRunID`; csharp, go: `WorkflowRunID`).
3. `workflow_run.status_ended` arrives with `result: {"type": "completed"}`.
4. The agent answers, “41 of the 300 contracts have one,” and `session.status_idle` arrives with `end_turn`.

The run’s first event lists its phases:

```json
{
  "type": "workflow_run.created",
  "id": "sevt_01abc...",
  "workflow_run_id": "wrun_01J8XkN5uT3vHpLqRfWdY2",
  "name": "Find change-of-control clauses",
  "description": "Reads each contract and lists those that have the clause.",
  "phases": [
    {
      "id": "wrph_01Kd3a1f3",
      "name": "Read the contracts",
      "description": "Reads each contract for the clause."
    },
    { "id": "wrph_01Kd3b7c9", "name": "Reconcile the findings", "description": null }
  ],
  "processed_at": "2026-10-09T14:01:45Z"
}
```

Each phase event names its phase by `workflow_run_phase_id`. That is an `id` in `phases`, but the API doesn’t guarantee it:

```json
{
  "type": "workflow_run.phase_started",
  "id": "sevt_01def...",
  "workflow_run_id": "wrun_01J8XkN5uT3vHpLqRfWdY2",
  "workflow_run_phase_id": "wrph_01Kd3a1f3",
  "processed_at": "2026-10-09T14:01:46Z"
}
```

The run’s last event reports how it ended:

```json
{
  "type": "workflow_run.status_ended",
  "id": "sevt_01ghi...",
  "workflow_run_id": "wrun_01J8XkN5uT3vHpLqRfWdY2",
  "result": { "type": "completed" },
  "processed_at": "2026-10-09T14:09:12Z"
}
```

## A run’s threads

Each agent in a run works in its own [session thread](https://platform.claude.com/docs/en/managed-agents/session-threads), which the server creates as the workflow needs it. You can list, read, and stream a run’s threads like any child thread, and answer their tool calls from the primary stream. To stop them, ask the agent to stop the run (see [Interrupt a session with runs open](https://platform.claude.com/docs/en/managed-agents/workflow-runs#interrupt-a-session-with-runs-open)).

* **Grouping:** A run’s thread has the run’s `workflow_run_id` (java: `workflowRunId`; php: `workflowRunID`; csharp, go: `WorkflowRunID`), as does the `session.thread_created` event that announces it. Other threads, and the `session.thread_created` events that announce them, have `workflow_run_id` (java: `workflowRunId`; php: `workflowRunID`; csharp, go: `WorkflowRunID`) set to `null` (python, rust: `None`; ruby: `nil`; java: `Optional.empty()`; go: `""`).
* **Agent:** `agent` (csharp, go: `Agent`) shows the agent the thread runs. For an agent you listed in the [`predefined_agents` (java, php: `predefinedAgents`; csharp, go: `PredefinedAgents`) list of `workflows` (csharp, go: `Workflows`)](https://platform.claude.com/docs/en/managed-agents/multiagent-orchestration#turn-on-dynamic-workflows) in `multiagent` (csharp, go: `Multiagent`), `agent` (csharp, go: `Agent`) has that agent’s `id` (csharp, go: `ID`) and `version` (csharp, go: `Version`). The thread of a subagent you listed shows them too. For an agent the workflow defines (an inline agent), `agent` (csharp, go: `Agent`) has `type` `inline` and no `id` (csharp, go: `ID`) or `version` (csharp, go: `Version`). It has the system prompt the workflow wrote, not the session agent’s. It also has the name and description the workflow gave it. The server assigns a name if the workflow gave none. It uses the model of the session agent, the agent the session runs. Its tools, MCP servers, and skills are a subset of the session agent’s. It gets all of them, but the API doesn’t guarantee that. Its tools keep their permission policies.
* **What the threads share:** A run’s threads work in the session’s sandbox, so every thread works with the same files. That includes the files of a memory store the session mounts. An agent the workflow defines uses its MCP servers with the credentials the session resolves for them. Each thread has its own conversation history.
* **Events:** A run thread’s `session.thread_created`, `session.thread_status_running`, `session.thread_status_idle`, and `session.thread_status_terminated` events also arrive on the primary stream (see [Run events](https://platform.claude.com/docs/en/managed-agents/workflow-runs#run-events)). Its message events stay on its own stream. The server sends its thread webhooks as for any child thread. For what the thread’s own stream records, see [Session thread events](https://platform.claude.com/docs/en/managed-agents/session-threads#session-thread-events).
* **Phases:** No event or field says which phase a thread works in, and threads of one run can have the same `agent_name` (java, php: `agentName`; csharp, go: `AgentName`). Follow a run’s progress by its phase events, and tell its threads apart by `session_thread_id` (java: `sessionThreadId`; php: `sessionThreadID`; csharp, go: `SessionThreadID`).
* **Archiving:** The server archives each thread no later than the end of its run. It can archive one sooner, once the thread returns its result or the run finishes with it. If the thread is still running or waiting on your client at that point, the server stops it first. An archived thread stays in the thread list, with status `terminated`. You don’t need to archive a run’s threads yourself.
* **Tools:** A run can create more than one thread for the same piece of work, so make the tools your agents call safe to call twice.

<Tip>
  You can ask the agent for the workflow that it wrote for your request. Wait until the run has ended and the session is `idle`. Then send a `user.message` that asks the agent to print that workflow word for word, and not to start another run.

  ```text wrap
  Print the workflow that you started the run with, word for word, in one code block. Do not start another run.
  ```
</Tip>

## Know when the work is done

While a run is running, expect the session to stay `running`, even while none of its threads is working. It goes `idle` with `requires_action` when no thread is working and a thread waits on your client. An idle by itself doesn’t mean that the work is done. The work is done when both are true:

1. Every run you’ve seen created has its `workflow_run.status_ended`.
2. After that, a `session.status_idle` arrives with `stop_reason` (java, php: `stopReason`; csharp, go: `StopReason`) `end_turn`, and your own request, such as an interrupt, didn’t cause it. After you interrupt, count only an idle that comes after your next `user.message` or `user.define_outcome`.

* **Paused runs:** A paused run doesn’t keep the session `running`, so the session can go idle while the run is still open. At the budget, for example, the session goes idle with `budget_reached`. The work isn’t done until the run ends.
* **Another run:** The agent can start a new run when it reads a result, so check again.
* **Outcomes:** If you [defined an outcome](https://platform.claude.com/docs/en/managed-agents/define-outcomes), no evaluation starts while a run is open, whether it’s running or idle. The turn in which the agent reads the run’s result can start one.
* **`retries_exhausted`:** The agent’s turn failed on an error: retries ran out, or the error can’t be retried, such as a billing failure. A run might still be running when this idle comes. If a run ended and the agent hasn’t read its result yet, the server starts a new turn with no input from you. The session goes `running` again, so wait for the next idle. If the session stays idle, read the `session.error` that came before it and fix the cause. Then send a `user.message`, or read each run’s `result` (csharp, go: `Result`) yourself.

## Follow a run

This sample follows a session from your message to the agent’s answer. It opens the stream and sends the message. Then it does the following:

* **Tracks each run** from its `workflow_run.created` to its `workflow_run.status_ended`, and prints each phase as it starts.

* **Answers custom tool calls** when each `agent.custom_tool_use` arrives. A run’s thread can wait on your client while the session stays `running`. The sample runs only allowed calls. For an `ask` call, it sends your decision first and runs the tool only if you approved the call. If your agent’s built-in or MCP tools [ask for confirmation](https://platform.claude.com/docs/en/managed-agents/events-and-streaming#tool-confirmation), add a branch that answers each `agent.tool_use` or `agent.mcp_tool_use` whose `evaluated_permission` (java, php: `evaluatedPermission`; csharp, go: `EvaluatedPermission`) is `ask`. The sample has none because a branch that allows every call would make `always_ask` behave like `always_allow`.

* **Stops** when the [work is done](https://platform.claude.com/docs/en/managed-agents/workflow-runs#know-when-the-work-is-done): no run is open, and the session goes idle with `end_turn`. It also stops in these cases:

  * The session terminates.
  * The session goes idle with any stop reason other than `end_turn` or `requires_action`, such as `budget_reached`, `retries_exhausted`, or `refusal`. The sample prints the reason and stops, so handle those in your own code. It stops on `retries_exhausted` even when the server is about to start a new turn by itself.

* **Keeps waiting** on `requires_action`, and on `end_turn` while a run is open.

This sample handles one call at a time, so other calls wait while someone approves one. If the call closes in that time, such as after an interrupt or when the server archives its thread, the sample still runs the tool.

<CodeGroup exclude="shell">
  <CodeGroupItem language="cURL">
    This workflow needs more logic than a single shell command. Use the [Anthropic SDK](https://platform.claude.com/docs/en/cli-sdks-libraries/overview) to run it.
  </CodeGroupItem>

  <CodeGroupItem language="CLI">
    This workflow needs more logic than a single shell command. Use the [Anthropic SDK](https://platform.claude.com/docs/en/cli-sdks-libraries/overview) to run it.
  </CodeGroupItem>

  ```python Python
  open_runs: dict[str, str] = {}  # workflow_run_id -> run name
  phase_names: dict[tuple[str, str], str] = {}  # (run ID, phase ID) -> phase name

  # Open the stream before sending.
  with client.beta.sessions.events.stream(session_id) as stream:
      client.beta.sessions.events.send(
          session_id,
          events=[
              {
                  "type": "user.message",
                  "content": [
                      {
                          "type": "text",
                          "text": "Which contracts in /contracts have a change-of-control clause?",
                      },
                  ],
              },
          ],
      )

      for event in stream:
          match event.type:
              case "workflow_run.created":
                  open_runs[event.workflow_run_id] = event.name
                  for phase in event.phases:
                      phase_names[event.workflow_run_id, phase.id] = phase.name
                  print(f"Run started: {event.name}")
              case "workflow_run.phase_started":
                  phase_id = event.workflow_run_phase_id
                  key = (event.workflow_run_id, phase_id)
                  print(f"  Phase: {phase_names.get(key, phase_id)}")
              case "workflow_run.status_ended":
                  name = open_runs.pop(event.workflow_run_id, event.workflow_run_id)
                  print(f"Run ended: {name} ({event.result.type})")
              case "agent.custom_tool_use":
                  # Answer on arrival.
                  try:
                      match event.evaluated_permission:
                          case "allow":
                              allowed = True
                          case "ask":
                              allowed = approved_by_user(event.name, event.input)
                              client.beta.sessions.events.send(
                                  session_id,
                                  events=[
                                      {
                                          "type": "user.tool_confirmation",
                                          "tool_use_id": event.id,
                                          "result": "allow" if allowed else "deny",
                                      },
                                  ],
                              )
                          case _:
                              allowed = False
                      # Run only allowed calls.
                      if allowed:
                          result = call_tool(event.name, event.input)
                          client.beta.sessions.events.send(
                              session_id,
                              events=[
                                  {
                                      "type": "user.custom_tool_result",
                                      "custom_tool_use_id": event.id,
                                      "content": [{"type": "text", "text": result}],
                                  },
                              ],
                          )
                  except anthropic.BadRequestError as error:
                      # A late result can be refused.
                      print(f"  Answer to {event.name} refused: {error.message}")
              case "session.status_idle":
                  stop_reason = event.stop_reason
                  match stop_reason.type:
                      case "end_turn":
                          if not open_runs:
                              break
                      # requires_action: keep reading.
                      case "requires_action":
                          pass
                      # Any other stop reason: print it and stop.
                      case _:
                          print(f"Session idle: {stop_reason.type}")
                          break
              case "session.status_terminated":
                  break
  ```

  ```typescript TypeScript
  const openRuns = new Map<string, string>(); // workflow_run_id -> run name
  const phaseNames = new Map<string, string>(); // "run ID:phase ID" -> phase name

  // Open the stream before sending.
  const stream = await client.beta.sessions.events.stream(sessionId);
  await client.beta.sessions.events.send(sessionId, {
    events: [
      {
        type: "user.message",
        content: [
          {
            type: "text",
            text: "Which contracts in /contracts have a change-of-control clause?"
          }
        ]
      }
    ]
  });

  events: for await (const event of stream) {
    switch (event.type) {
      case "workflow_run.created":
        openRuns.set(event.workflow_run_id, event.name);
        for (const phase of event.phases) {
          phaseNames.set(`${event.workflow_run_id}:${phase.id}`, phase.name);
        }
        console.log(`Run started: ${event.name}`);
        break;
      case "workflow_run.phase_started": {
        const phaseId = event.workflow_run_phase_id;
        const phaseName = phaseNames.get(`${event.workflow_run_id}:${phaseId}`);
        console.log(`  Phase: ${phaseName ?? phaseId}`);
        break;
      }
      case "workflow_run.status_ended": {
        const name = openRuns.get(event.workflow_run_id) ?? event.workflow_run_id;
        openRuns.delete(event.workflow_run_id);
        console.log(`Run ended: ${name} (${event.result.type})`);
        break;
      }
      case "agent.custom_tool_use": {
        // Answer on arrival.
        try {
          let allowed = false;
          switch (event.evaluated_permission) {
            case "allow":
              allowed = true;
              break;
            case "ask":
              allowed = await approvedByUser(event.name, event.input);
              await client.beta.sessions.events.send(sessionId, {
                events: [
                  {
                    type: "user.tool_confirmation",
                    tool_use_id: event.id,
                    result: allowed ? "allow" : "deny"
                  }
                ]
              });
              break;
          }
          // Run only allowed calls.
          if (allowed) {
            const result = await callTool(event.name, event.input);
            await client.beta.sessions.events.send(sessionId, {
              events: [
                {
                  type: "user.custom_tool_result",
                  custom_tool_use_id: event.id,
                  content: [{ type: "text", text: result }]
                }
              ]
            });
          }
        } catch (error) {
          // A late result can be refused.
          if (!(error instanceof Anthropic.BadRequestError)) {
            throw error;
          }
          console.log(`  Answer to ${event.name} refused: ${error.message}`);
        }
        break;
      }
      case "session.status_idle":
        switch (event.stop_reason.type) {
          case "end_turn":
            if (openRuns.size === 0) {
              break events;
            }
            break;
          // requires_action: keep reading.
          case "requires_action":
            break;
          // Any other stop reason: print it and stop.
          default:
            console.log(`Session idle: ${event.stop_reason.type}`);
            break events;
        }
        break;
      case "session.status_terminated":
        break events;
    }
  }
  ```

  ```csharp C#
  var openRuns = new Dictionary<string, string>(); // workflow_run_id -> run name
  var phaseNames = new Dictionary<(string, string), string>(); // (run ID, phase ID) -> phase name

  // Open the stream before sending. The raw-response call opens the stream now.
  // The plain call would wait for the first read.
  using var stream = await client.Beta.Sessions.Events.WithRawResponse.StreamStreaming(sessionId);
  await client.Beta.Sessions.Events.Send(sessionId, new()
  {
      Events =
      [
          new BetaManagedAgentsUserMessageEventParams
          {
              Content =
              [
                  new BetaManagedAgentsTextBlock
                  {
                      Text = "Which contracts in /contracts have a change-of-control clause?",
                  },
              ],
          },
      ],
  });

  await foreach (var streamEvent in stream.Enumerate())
  {
      if (streamEvent.Value is BetaManagedAgentsWorkflowRunCreatedEvent created)
      {
          openRuns[created.WorkflowRunID] = created.Name;
          foreach (var listed in created.Phases)
          {
              phaseNames[(created.WorkflowRunID, listed.ID)] = listed.Name;
          }
          Console.WriteLine($"Run started: {created.Name}");
      }
      else if (streamEvent.Value is BetaManagedAgentsWorkflowRunPhaseStartedEvent phase)
      {
          var phaseId = phase.WorkflowRunPhaseID;
          var key = (phase.WorkflowRunID, phaseId);
          Console.WriteLine($"  Phase: {phaseNames.GetValueOrDefault(key, phaseId)}");
      }
      else if (streamEvent.Value is BetaManagedAgentsWorkflowRunStatusEndedEvent ended)
      {
          var name = openRuns.GetValueOrDefault(ended.WorkflowRunID, ended.WorkflowRunID);
          openRuns.Remove(ended.WorkflowRunID);
          var outcome = ended.Result.Value switch
          {
              BetaManagedAgentsWorkflowRunResultCompleted => "completed",
              BetaManagedAgentsWorkflowRunResultStopped => "stopped",
              BetaManagedAgentsWorkflowRunResultError => "error",
              _ => "ended",
          };
          Console.WriteLine($"Run ended: {name} ({outcome})");
      }
      else if (streamEvent.Value is BetaManagedAgentsAgentCustomToolUseEvent toolUse)
      {
          // Answer on arrival.
          try
          {
              var allowed = false;
              switch (toolUse.EvaluatedPermission?.Value())
              {
                  case BetaManagedAgentsAgentEvaluatedPermission.Allow:
                      allowed = true;
                      break;
                  case BetaManagedAgentsAgentEvaluatedPermission.Ask:
                      allowed = await ApprovedByUser(toolUse.Name, toolUse.Input);
                      await client.Beta.Sessions.Events.Send(sessionId, new()
                      {
                          Events =
                          [
                              new BetaManagedAgentsUserToolConfirmationEventParams
                              {
                                  ToolUseID = toolUse.ID,
                                  Result = allowed
                                      ? BetaManagedAgentsUserToolConfirmationEventParamsResult.Allow
                                      : BetaManagedAgentsUserToolConfirmationEventParamsResult.Deny,
                              },
                          ],
                      });
                      break;
              }
              // Run only allowed calls.
              if (allowed)
              {
                  var result = await CallTool(toolUse.Name, toolUse.Input);
                  await client.Beta.Sessions.Events.Send(sessionId, new()
                  {
                      Events =
                      [
                          new BetaManagedAgentsUserCustomToolResultEventParams
                          {
                              CustomToolUseID = toolUse.ID,
                              Content = [new BetaManagedAgentsTextBlock { Text = result }],
                          },
                      ],
                  });
              }
          }
          catch (AnthropicBadRequestException error)
          {
              // A late result can be refused.
              Console.WriteLine($"  Answer to {toolUse.Name} refused: {error.Message}");
          }
      }
      else if (streamEvent.Value is BetaManagedAgentsSessionStatusIdleEvent idle)
      {
          var finished = idle.StopReason?.Value is BetaManagedAgentsSessionEndTurn;
          if (openRuns.Count == 0 && finished)
          {
              break;
          }
          // requires_action: keep reading.
          // Any other stop reason: print it and stop.
          if (!finished && idle.StopReason?.Value is not BetaManagedAgentsSessionRequiresAction)
          {
              var reason = idle.StopReason?.Type.Raw();
              Console.WriteLine($"Session idle: {reason}");
              break;
          }
      }
      else if (streamEvent.Value is BetaManagedAgentsSessionStatusTerminatedEvent)
      {
          break;
      }
  }
  ```

  ```go Go
  	openRuns := map[string]string{}      // workflow_run_id -> run name
  	phaseNames := map[[2]string]string{} // {run ID, phase ID} -> phase name

  	// Open the stream before sending.
  	stream := client.Beta.Sessions.Events.StreamEvents(ctx, sessionID, anthropic.BetaSessionEventStreamParams{})
  	defer stream.Close()

  	if _, err := client.Beta.Sessions.Events.Send(ctx, sessionID, anthropic.BetaSessionEventSendParams{
  		Events: []anthropic.BetaManagedAgentsEventParamsUnion{{
  			OfUserMessage: &anthropic.BetaManagedAgentsUserMessageEventParams{
  				Content: []anthropic.BetaManagedAgentsUserMessageEventParamsContentUnion{{
  					OfText: &anthropic.BetaManagedAgentsTextBlockParam{
  						Text: "Which contracts in /contracts have a change-of-control clause?",
  					},
  				}},
  			},
  		}},
  	}); err != nil {
  		panic(err)
  	}

  events:
  	for stream.Next() {
  		switch event := stream.Current().AsAny().(type) {
  		case anthropic.BetaManagedAgentsWorkflowRunCreatedEvent:
  			openRuns[event.WorkflowRunID] = event.Name
  			for _, phase := range event.Phases {
  				phaseNames[[2]string{event.WorkflowRunID, phase.ID}] = phase.Name
  			}
  			fmt.Printf("Run started: %s\n", event.Name)
  		case anthropic.BetaManagedAgentsWorkflowRunPhaseStartedEvent:
  			phaseName, ok := phaseNames[[2]string{event.WorkflowRunID, event.WorkflowRunPhaseID}]
  			if !ok {
  				phaseName = event.WorkflowRunPhaseID
  			}
  			fmt.Printf("  Phase: %s\n", phaseName)
  		case anthropic.BetaManagedAgentsWorkflowRunStatusEndedEvent:
  			name, ok := openRuns[event.WorkflowRunID]
  			if !ok {
  				name = event.WorkflowRunID
  			}
  			delete(openRuns, event.WorkflowRunID)
  			fmt.Printf("Run ended: %s (%s)\n", name, event.Result.Type)
  		case anthropic.BetaManagedAgentsAgentCustomToolUseEvent:
  			// Answer on arrival.
  			var err error
  			allowed := false
  			switch event.EvaluatedPermission {
  			case anthropic.BetaManagedAgentsAgentEvaluatedPermissionAllow:
  				allowed = true
  			case anthropic.BetaManagedAgentsAgentEvaluatedPermissionAsk:
  				allowed = approvedByUser(event.Name, event.Input)
  				decision := anthropic.BetaManagedAgentsUserToolConfirmationEventParamsResultDeny
  				if allowed {
  					decision = anthropic.BetaManagedAgentsUserToolConfirmationEventParamsResultAllow
  				}
  				_, err = client.Beta.Sessions.Events.Send(ctx, sessionID, anthropic.BetaSessionEventSendParams{
  					Events: []anthropic.BetaManagedAgentsEventParamsUnion{{
  						OfUserToolConfirmation: &anthropic.BetaManagedAgentsUserToolConfirmationEventParams{
  							ToolUseID: event.ID,
  							Result:    decision,
  						},
  					}},
  				})
  			}
  			// Run only allowed calls.
  			if allowed && err == nil {
  				result := callTool(event.Name, event.Input)
  				_, err = client.Beta.Sessions.Events.Send(ctx, sessionID, anthropic.BetaSessionEventSendParams{
  					Events: []anthropic.BetaManagedAgentsEventParamsUnion{{
  						OfUserCustomToolResult: &anthropic.BetaManagedAgentsUserCustomToolResultEventParams{
  							CustomToolUseID: event.ID,
  							Content: []anthropic.BetaManagedAgentsUserCustomToolResultEventParamsContentUnion{{
  								OfText: &anthropic.BetaManagedAgentsTextBlockParam{
  									Text: result,
  								},
  							}},
  						},
  					}},
  				})
  			}
  			if err != nil {
  				// A late result can be refused.
  				var apiErr *anthropic.Error
  				if !errors.As(err, &apiErr) || apiErr.StatusCode != http.StatusBadRequest {
  					panic(err)
  				}
  				fmt.Printf("  Answer to %s refused: %v\n", event.Name, err)
  			}
  		case anthropic.BetaManagedAgentsSessionStatusIdleEvent:
  			switch event.StopReason.AsAny().(type) {
  			case anthropic.BetaManagedAgentsSessionEndTurn:
  				if len(openRuns) == 0 {
  					break events
  				}
  			// requires_action: keep reading.
  			case anthropic.BetaManagedAgentsSessionRequiresAction:
  			// Any other stop reason: print it and stop.
  			default:
  				fmt.Printf("Session idle: %s\n", event.StopReason.Type)
  				break events
  			}
  		case anthropic.BetaManagedAgentsSessionStatusTerminatedEvent:
  			break events
  		}
  	}
  	if err := stream.Err(); err != nil {
  		panic(err)
  	}
  ```

  ```java Java
  var openRuns = new HashMap<String, String>(); // workflow_run_id -> run name
  var phaseNames = new HashMap<String, String>(); // "run ID:phase ID" -> phase name

  // Open the stream before sending.
  try (var stream = client.beta().sessions().events().streamStreaming(sessionId)) {
      client.beta().sessions().events().send(
          sessionId,
          EventSendParams.builder()
              .addEvent(BetaManagedAgentsUserMessageEventParams.builder()
                  .addTextContent("Which contracts in /contracts have a change-of-control clause?")
                  .build())
              .build()
      );

      events:
      for (var event : stream) {
          switch (event.type().value()) {
              case WORKFLOW_RUN_CREATED -> {
                  var created = event.asWorkflowRunCreated();
                  openRuns.put(created.workflowRunId(), created.name());
                  created.phases().forEach(phase ->
                      phaseNames.put(created.workflowRunId() + ":" + phase.id(), phase.name()));
                  IO.println("Run started: " + created.name());
              }
              case WORKFLOW_RUN_PHASE_STARTED -> {
                  var started = event.asWorkflowRunPhaseStarted();
                  var phaseId = started.workflowRunPhaseId();
                  var key = started.workflowRunId() + ":" + phaseId;
                  IO.println("  Phase: " + phaseNames.getOrDefault(key, phaseId));
              }
              case WORKFLOW_RUN_STATUS_ENDED -> {
                  var ended = event.asWorkflowRunStatusEnded();
                  var name = openRuns.getOrDefault(ended.workflowRunId(), ended.workflowRunId());
                  openRuns.remove(ended.workflowRunId());
                  var result = ended.result();
                  var outcome = switch (result.type().value()) {
                      case COMPLETED -> "completed";
                      case STOPPED -> "stopped";
                      case ERROR -> "error";
                      default -> "ended";
                  };
                  IO.println("Run ended: " + name + " (" + outcome + ")");
              }
              case AGENT_CUSTOM_TOOL_USE -> {
                  // Answer on arrival.
                  var toolUse = event.asAgentCustomToolUse();
                  var permission = toolUse.evaluatedPermission().orElse(null);
                  if (permission == null) {
                      continue;
                  }
                  try {
                      var allowed = false;
                      switch (permission.value()) {
                          case ALLOW -> allowed = true;
                          case ASK -> {
                              allowed = approvedByUser(toolUse.name(), toolUse.input());
                              client.beta().sessions().events().send(
                                  sessionId,
                                  EventSendParams.builder()
                                      .addEvent(BetaManagedAgentsUserToolConfirmationEventParams.builder()
                                          .toolUseId(toolUse.id())
                                          .result(allowed
                                              ? BetaManagedAgentsUserToolConfirmationEventParams.Result.ALLOW
                                              : BetaManagedAgentsUserToolConfirmationEventParams.Result.DENY)
                                          .build())
                                      .build());
                          }
                          default -> {}
                      }
                      // Run only allowed calls.
                      if (allowed) {
                          var result = callTool(toolUse.name(), toolUse.input());
                          client.beta().sessions().events().send(
                              sessionId,
                              EventSendParams.builder()
                                  .addEvent(BetaManagedAgentsUserCustomToolResultEventParams.builder()
                                      .customToolUseId(toolUse.id())
                                      .addTextContent(result)
                                      .build())
                                  .build());
                      }
                  } catch (BadRequestException e) {
                      // A late result can be refused.
                      IO.println("  Answer to " + toolUse.name() + " refused: " + e.getMessage());
                  }
              }
              case SESSION_STATUS_IDLE -> {
                  var stopReason = event.asSessionStatusIdle().stopReason();
                  switch (stopReason.type().value()) {
                      case END_TURN -> {
                          if (openRuns.isEmpty()) {
                              break events;
                          }
                      }
                      // requires_action: keep reading.
                      case REQUIRES_ACTION -> {}
                      // Any other stop reason: print it and stop.
                      default -> {
                          IO.println("Session idle: " + stopReason.type().asString());
                          break events;
                      }
                  }
              }
              case SESSION_STATUS_TERMINATED -> {
                  break events;
              }
              default -> {}
          }
      }
  }
  ```

  ```php PHP
  $openRuns = []; // workflow_run_id => run name
  $phaseNames = []; // run ID => [phase ID => phase name]

  // Open the stream before sending.
  $stream = $client->beta->sessions->events->streamStream($sessionId);
  $client->beta->sessions->events->send(
      $sessionId,
      events: [
          [
              'type' => 'user.message',
              'content' => [
                  ['type' => 'text', 'text' => 'Which contracts in /contracts have a change-of-control clause?'],
              ],
          ],
      ],
  );

  foreach ($stream as $event) {
      switch (true) {
          case $event instanceof \Anthropic\Beta\Sessions\Events\ManagedAgentsWorkflowRunCreatedEvent:
              $openRuns[$event->workflowRunID] = $event->name;
              foreach ($event->phases as $phase) {
                  $phaseNames[$event->workflowRunID][$phase->id] = $phase->name;
              }
              echo "Run started: {$event->name}", PHP_EOL;
              break;
          case $event instanceof \Anthropic\Beta\Sessions\Events\ManagedAgentsWorkflowRunPhaseStartedEvent:
              $phaseId = $event->workflowRunPhaseID;
              echo '  Phase: ', $phaseNames[$event->workflowRunID][$phaseId] ?? $phaseId, PHP_EOL;
              break;
          case $event instanceof \Anthropic\Beta\Sessions\Events\ManagedAgentsWorkflowRunStatusEndedEvent:
              $name = $openRuns[$event->workflowRunID] ?? $event->workflowRunID;
              unset($openRuns[$event->workflowRunID]);
              echo "Run ended: {$name} ({$event->result->type})", PHP_EOL;
              break;
          case $event instanceof \Anthropic\Beta\Sessions\Events\ManagedAgentsAgentCustomToolUseEvent:
              // Answer on arrival.
              try {
                  $allowed = false;
                  switch ($event->evaluatedPermission ?? null) {
                      case 'allow':
                          $allowed = true;
                          break;
                      case 'ask':
                          $allowed = approvedByUser($event->name, $event->input);
                          $client->beta->sessions->events->send(
                              $sessionId,
                              events: [
                                  [
                                      'type' => 'user.tool_confirmation',
                                      'tool_use_id' => $event->id,
                                      'result' => $allowed ? 'allow' : 'deny',
                                  ],
                              ],
                          );
                          break;
                  }
                  // Run only allowed calls.
                  if ($allowed) {
                      $result = callTool($event->name, $event->input);
                      $client->beta->sessions->events->send(
                          $sessionId,
                          events: [
                              [
                                  'type' => 'user.custom_tool_result',
                                  'custom_tool_use_id' => $event->id,
                                  'content' => [['type' => 'text', 'text' => $result]],
                              ],
                          ],
                      );
                  }
              } catch (\Anthropic\Core\Exceptions\BadRequestException $error) {
                  // A late result can be refused.
                  echo "  Answer to {$event->name} refused: {$error->getMessage()}", PHP_EOL;
              }
              break;
          case $event instanceof \Anthropic\Beta\Sessions\Events\ManagedAgentsSessionStatusIdleEvent:
              switch ($event->stopReason->type) {
                  case 'end_turn':
                      if (!$openRuns) {
                          break 3; // Break foreach loop
                      }
                      break;
                  // requires_action: keep reading.
                  case 'requires_action':
                      break;
                  // Any other stop reason: print it and stop.
                  default:
                      echo "Session idle: {$event->stopReason->type}", PHP_EOL;
                      break 3; // Break foreach loop
              }
              break;
          case $event instanceof \Anthropic\Beta\Sessions\Events\ManagedAgentsSessionStatusTerminatedEvent:
              break 2; // Break foreach loop
      }
  }
  $stream->close();
  ```

  ```ruby Ruby
  open_runs = {} # workflow_run_id => run name
  phase_names = {} # [run ID, phase ID] => phase name

  # Open the stream before sending.
  stream = client.beta.sessions.events.stream_events(session_id)

  client.beta.sessions.events.send_(
    session_id,
    events: [{
      type: "user.message",
      content: [{ type: "text", text: "Which contracts in /contracts have a change-of-control clause?" }]
    }]
  )

  stream.each do |event|
    case event
    when Anthropic::Beta::Sessions::BetaManagedAgentsWorkflowRunCreatedEvent
      open_runs[event.workflow_run_id] = event.name
      event.phases.each { |phase| phase_names[[event.workflow_run_id, phase.id]] = phase.name }
      puts "Run started: #{event.name}"
    when Anthropic::Beta::Sessions::BetaManagedAgentsWorkflowRunPhaseStartedEvent
      phase_id = event.workflow_run_phase_id
      puts "  Phase: #{phase_names.fetch([event.workflow_run_id, phase_id], phase_id)}"
    when Anthropic::Beta::Sessions::BetaManagedAgentsWorkflowRunStatusEndedEvent
      name = open_runs.delete(event.workflow_run_id) || event.workflow_run_id
      puts "Run ended: #{name} (#{event.result.type})"
    when Anthropic::Beta::Sessions::BetaManagedAgentsAgentCustomToolUseEvent
      # Answer on arrival.
      begin
        allowed = false
        case event.evaluated_permission
        when :allow
          allowed = true
        when :ask
          allowed = approved_by_user.call(event.name, event.input)
          client.beta.sessions.events.send_(
            session_id,
            events: [{
              type: "user.tool_confirmation",
              tool_use_id: event.id,
              result: allowed ? "allow" : "deny"
            }]
          )
        end
        # Run only allowed calls.
        if allowed
          result = call_tool.call(event.name, event.input)
          client.beta.sessions.events.send_(
            session_id,
            events: [{
              type: "user.custom_tool_result",
              custom_tool_use_id: event.id,
              content: [{ type: "text", text: result }]
            }]
          )
        end
      rescue Anthropic::Errors::BadRequestError => error
        # A late result can be refused.
        puts "  Answer to #{event.name} refused: #{error.message}"
      end
    when Anthropic::Beta::Sessions::BetaManagedAgentsSessionStatusIdleEvent
      stop_reason = event.stop_reason
      case stop_reason.type
      when :end_turn
        break if open_runs.empty?
      when :requires_action
        # requires_action: keep reading.
      else
        # Any other stop reason: print it and stop.
        puts "Session idle: #{stop_reason.type}"
        break
      end
    when Anthropic::Beta::Sessions::BetaManagedAgentsSessionStatusTerminatedEvent
      break
    end
  end
  ```

  ```rust Rust
  use std::{collections::HashMap, env};

  use anthropic::{
      ApiErrorKind, CallError, Client,
      types::beta::sessions::events::{
          BetaManagedAgentsAgentEvaluatedPermission as Permission, BetaManagedAgentsEventParams,
          BetaManagedAgentsSessionStatusIdleEventStopReason as StopReason,
          BetaManagedAgentsStreamSessionEvents as Event,
          BetaManagedAgentsUserToolConfirmationResult as Confirmation, EventSendParams,
      },
  };

  fn call_tool(name: &str, _input: &serde_json::Value) -> String {
      format!("<{name} result>")
  }

  fn approved_by_user(_name: &str, _input: &serde_json::Value) -> bool {
      false // ask your user here
  }

  #[tokio::main]
  async fn main() -> anyhow::Result<()> {
      let client = Client::from_env()?;
      let session_id = env::var("SESSION_ID")?;

      let mut open_runs = HashMap::new(); // workflow_run_id -> run name
      let mut phase_names = HashMap::new(); // (run ID, phase ID) -> phase name

      // Open the stream first, then send the user message
      let events = client.beta().sessions().events();
      let mut stream = events.stream(&session_id).await?;

      let send = |event| {
          let params = EventSendParams::builder()
              .session_id(&session_id)
              .events([event])
              .build();
          events.send(params)
      };
      let question = "Which contracts in /contracts have a change-of-control clause?";
      send(BetaManagedAgentsEventParams::user_message(question)).await?;

      while let Some(event) = stream.try_next().await? {
          match event {
              Event::WorkflowRunCreated(run) => {
                  println!("Run started: {}", run.name);
                  for phase in run.phases {
                      phase_names.insert((run.workflow_run_id.clone(), phase.id), phase.name);
                  }
                  open_runs.insert(run.workflow_run_id, run.name);
              }
              Event::WorkflowRunPhaseStarted(phase) => {
                  let key = (phase.workflow_run_id, phase.workflow_run_phase_id);
                  println!("  Phase: {}", phase_names.get(&key).unwrap_or(&key.1));
              }
              Event::WorkflowRunStatusEnded(run) => {
                  let name = open_runs
                      .remove(&run.workflow_run_id)
                      .unwrap_or(run.workflow_run_id);
                  println!("Run ended: {name} ({})", run.result.kind());
              }
              Event::AgentCustomToolUse(call) => {
                  // Answer on arrival.
                  let answered = async {
                      let allowed = match call.evaluated_permission {
                          Some(Permission::Allow) => true,
                          Some(Permission::Ask) => {
                              let approved = approved_by_user(&call.name, &call.input);
                              let answer = if approved {
                                  Confirmation::Allow
                              } else {
                                  Confirmation::Deny
                              };
                              let confirmation = BetaManagedAgentsEventParams::user_tool_confirmation(
                                  &call.id, answer,
                              );
                              send(confirmation).await?;
                              approved
                          }
                          _ => false,
                      };
                      // Run only allowed calls.
                      if allowed {
                          let output = call_tool(&call.name, &call.input);
                          let result =
                              BetaManagedAgentsEventParams::user_custom_tool_result(call.id, output);
                          send(result).await?;
                      }
                      Ok::<_, CallError>(())
                  };
                  match answered.await {
                      Ok(()) => {}
                      // A late result can be refused.
                      Err(CallError::Api(error)) if error.kind() == ApiErrorKind::BadRequest => {
                          println!("  Answer to {} refused: {error}", call.name);
                      }
                      Err(error) => return Err(error.into()),
                  }
              }
              Event::SessionStatusIdle(idle) => match idle.stop_reason {
                  // Done when every run has ended and the agent has finished its turn
                  StopReason::EndTurn(_) if open_runs.is_empty() => break,
                  // An idle with requires_action waits on your client, so keep reading.
                  StopReason::EndTurn(_) | StopReason::RequiresAction(_) => {}
                  // On any other stop reason, print it and stop.
                  other => {
                      println!("Session idle: {}", other.kind());
                      break;
                  }
              },
              Event::SessionStatusTerminated(_) => break,
              _ => {}
          }
      }

      Ok(())
  }
  ```
</CodeGroup>

## Interrupt a session with runs open

Send [`user.interrupt`](https://platform.claude.com/docs/en/managed-agents/events-and-streaming#interrupt-the-agent) with no `session_thread_id` (java: `sessionThreadId`; php: `sessionThreadID`; csharp, go: `SessionThreadID`), or with the primary thread’s ID. It stops the agent’s turn. It ends no run. The session’s runs might pause or keep running, and their events might not show which. A paused run’s lifetime keeps passing, so the run can end with `timeout_error` while it’s paused.

* **Waiting tool calls:** After the interrupt, a run thread’s tool call might still wait on your client. Answer each one. To cancel a call that asks for confirmation, deny it. To cancel an allowed custom tool call, send a result with `is_error` (java, php: `isError`; csharp, go: `IsError`) set to `true` and text in `content` (csharp, go: `Content`) that says why. While the session is `idle` with `requires_action`, a `user.message` returns 400, so answer the calls first. A session with async tools can accept it: see [Send a message while calls are open](https://platform.claude.com/docs/en/managed-agents/async-tools-manage#send-a-message-while-calls-are-open).
* **Stopping the runs:** Send a `user.message` asking the agent to stop its runs. A stopped run ends with `result` (csharp, go: `Result`) `{"type": "stopped"}`. While the session is `idle` with `budget_reached`, a `user.message` returns 400 until you raise or remove the budget. Raising or removing it also resumes the runs that the budget paused, unless the interrupt also paused them.
* **Continuing the runs:** Send a `user.message` asking the agent to continue its runs. After an interrupt, the runs might wait for this message. If the session is `idle` with `budget_reached`, raise or remove the budget first.
* **Run results:** A run that ends after the interrupt still sends `workflow_run.status_ended`.

## While a run is open

| Request | While a run is open | What to do |
| ----- | ----- | ----- |
| Archive or delete the session | Might return 400 while a run is open, whatever the session’s status. The error’s `error.details.error_code` can be `"workflow_run_open"`. Might also succeed. | Ask the agent to stop its runs, or wait until each run has ended. A paused run ends by itself only when its lifetime passes. Then send the request once the session is `idle`. An archive that succeeds ends each open run with `{"type": "stopped"}`. After an archive, a run’s `workflow_run.status_ended`, and the `workflow_run.phase_ended` of a phase that was still open, don’t arrive on the stream. List the session’s events to read them. After a delete that succeeds, no `workflow_run` event reports the end of the session’s runs. |
| Archive one of a run’s threads | Returns 400 with `error.details.error_code: "workflow_run_open"` while the run is open, running or idle, unless the server has already archived the thread. | Nothing. The server archives a run’s threads. |
| Update the session’s `agent` (csharp, go: `Agent`) | Returns 400 with `error.details.error_code: "workflow_run_open"` while any run is open, even a paused one. Updating the underlying agent is still accepted, and the session keeps its own copy. A request that also sends other fields, such as `budget` (csharp, go: `Budget`), is rejected whole. | Wait until every run has its `workflow_run.status_ended`, or ask the agent to stop its runs. |
| Answer a tool call or tool confirmation from a run’s thread | Allowed. It arrives on the primary stream, and its `session_thread_id` (java: `sessionThreadId`; php: `sessionThreadID`; csharp, go: `SessionThreadID`) names the thread. | Answer as soon as the event arrives, passing the event’s `id` (csharp, go: `ID`) as `tool_use_id` (java: `toolUseId`; php: `toolUseID`; csharp, go: `ToolUseID`) or `custom_tool_use_id` (java: `customToolUseId`; php: `customToolUseID`; csharp, go: `CustomToolUseID`). Don’t wait for `session.status_idle`: the session can stay `running` while the run’s other threads work. Once the server has archived the thread, a tool result for one of its calls has no effect, and it can return 400. When a tool result returns 400, find the call’s thread in the thread list. If its status is `terminated`, the result came too late, so drop it. Send each tool result in a request of its own, because the server refuses a whole request when it refuses one of its events. A tool confirmation that comes too late returns 200, which doesn’t mean that the tool ran. |

### Rebuild run state after you reconnect

Rebuild each run’s state from the session’s events. The stream doesn’t replay what you missed: a new connection delivers only events emitted after it opened. So list the events with a `types` (curl: `types[]`; cli: `--type`; csharp, go: `Types`) filter, one entry for each event type, as in [List past events](https://platform.claude.com/docs/en/managed-agents/events-and-streaming#list-past-events). Pass each response’s `next_page` (ruby: `next_page_`; java, php: `nextPage`; csharp, go: `NextPage`) as `page` (cli: `--page`; csharp, go: `Page`) until `next_page` (ruby: `next_page_`; java, php: `nextPage`; csharp, go: `NextPage`) is `null` (python, rust: `None`; ruby: `nil`; java: `Optional.empty()`; go: `""`) or missing. `workflow_run.created`, `workflow_run.status_running`, `workflow_run.status_idle`, and `workflow_run.status_ended` give each run’s state, except that a run paused after an interrupt might still show as running. `workflow_run.phase_started` and `workflow_run.phase_ended` rebuild progress. A run with no status event yet hasn’t started running. No endpoint lists runs.

## Cost and budgets

A run’s model requests count toward the [session’s budget](https://platform.claude.com/docs/en/managed-agents/budgets). A run has no price of its own. The tokens its agents use are billed like the session’s other tokens, at each model’s rates. For all of a session’s charges, see [Claude Managed Agents pricing](https://platform.claude.com/docs/en/about-claude/pricing#claude-managed-agents-pricing).

* **One run’s usage:** List the session’s threads and add up the token counts in `usage` (csharp, go: `Usage`) of the threads with the run’s `workflow_run_id` (java: `workflowRunId`; php: `workflowRunID`; csharp, go: `WorkflowRunID`). The list includes archived threads, whose status is `terminated`, so a finished run’s threads are counted. Pass each response’s `next_page` (ruby: `next_page_`; java, php: `nextPage`; csharp, go: `NextPage`) as `page` (cli: `--page`; csharp, go: `Page`) until `next_page` (ruby: `next_page_`; java, php: `nextPage`; csharp, go: `NextPage`) is `null` (python, rust: `None`; ruby: `nil`; java: `Optional.empty()`; go: `""`) or missing, and skip a thread with no `usage` (csharp, go: `Usage`). If you add up the threads’ `list_cost` (java, php: `listCost`; csharp, go: `ListCost`) instead, the total leaves out session runtime, and each figure is rounded separately.
* **At the budget:** Every open run pauses, and the session reports `idle` with `budget_reached`, or `requires_action` if a tool call is also waiting. Each thread completes the model request it already started, so a run can pass the budget by one request for each working thread. Raising or removing the budget resumes the runs it paused, unless an interrupt also paused them. If the session’s usage includes a model with no list price, only removing the budget does; see [Models without a list price](https://platform.claude.com/docs/en/managed-agents/budgets#models-without-a-list-price). A paused run’s lifetime keeps passing, so the run can end with `timeout_error` while it’s paused.

## Limits

| Limit | Value | At the limit |
| ----- | ----- | ----- |
| Threads working at once in one run | 64 | The run creates no more until one finishes. The API doesn’t guarantee this number. |
| Agents a workflow starts over the run’s whole life | 1,000 | When the workflow asks for more, the server doesn’t start another agent, and the run ends with `thread_limit_error`. The server can run a failed agent again on a new thread, so a run might have more than 1,000 threads. |
| Run lifetime | 24 hours by default, or the lifetime the agent sets | The run ends with `timeout_error`. No event says what lifetime the agent set. |
| Runs open at once in a session | 10 by default | The server refuses to start another run. The agent’s tool call gets an error, and you get a `workflow_run.error` whose `error.type` is `max_workflow_runs_error`. Idle runs count toward the limit. |

The server shortens a run’s or phase’s `name` (csharp, go: `Name`) to 64 characters and its `description` (csharp, go: `Description`) to 256. The server has other limits on workflows, and rules for them, that aren’t listed here. What you see depends on when the server finds the problem:

| What occurs | What you see |
| ----- | ----- |
| The workflow is over one of the other limits when the agent starts the run | The server refuses the start. You get a `workflow_run.error`, and no run. |
| The run goes over one of the other limits later | You get a `workflow_run.error`, and then the run can end with `unknown_error`. |
| The server finds after the start that the workflow breaks a rule for workflows, other than a limit | You get a `workflow_run.error`, and the run can then end with `program_error`. |

A session can start any number of runs over its life.

* **Starting runs:** Only the agent on the session’s primary thread starts runs. An agent working in a run’s thread can’t start a run of its own, so runs don’t nest.
* **Ending runs:** No event you send ends a run; archiving the session can.
* **A run’s threads:** You can’t [stop a thread by its ID](https://platform.claude.com/docs/en/managed-agents/session-threads#interrupt-a-session-thread), or archive one while its run is open.
* **Thread limit:** A run’s threads are exempt from the session’s [child-thread limit](https://platform.claude.com/docs/en/managed-agents/session-threads#primary-thread-and-session-threads).
* **Visibility:** You don’t see the workflow’s code, but you can ask the agent for the workflow, as the tip in [A run’s threads](https://platform.claude.com/docs/en/managed-agents/workflow-runs#a-runs-threads) describes. You also don’t see the tool calls the agent makes to start and manage runs, or the result each thread returns to the workflow.

### Rate limits

A run’s work counts toward rate limits that your organization already has.

| What | Counts toward | What to do |
| ----- | ----- | ----- |
| Your client’s requests to retrieve or list the session, its threads, and their events | The read limit for [Managed Agents endpoints](https://platform.claude.com/docs/en/managed-agents/reference#rate-limits) | Follow a run on the session’s event stream instead of polling. |
| Model requests from a run’s threads | Your [Messages API rate limits](https://platform.claude.com/docs/en/api/rate-limits) for the model each thread uses, along with your other traffic | Leave room for a run in those limits, or [request higher limits](https://platform.claude.com/docs/en/api/rate-limits#requesting-higher-limits). |

A thread’s own stream can get a `session.error` when one of its model requests is rate limited or the model is overloaded. The error’s type is `model_rate_limited_error` or `model_overloaded_error`:

* If its `retry_status.type` is `retrying`, the server is retrying the request, and the thread is still working.
* If it’s `exhausted`, the thread has failed. If the workflow lets that failure end the run, the run ends with `program_error`, which doesn’t name the cause. Read the failed threads’ events to find it.

The server also limits how much all of your organization’s sessions do each minute. A thread that meets this limit stops, with a `session.error` on its own stream whose message names a rate limit. Wait a minute before you ask the agent to continue. With async tools, the server instead retries a tool call that meets this limit. See [how scripts run with async tools](https://platform.claude.com/docs/en/managed-agents/async-tools-rules#how-scripts-run).

## Availability

Dynamic workflows are in beta on every model.

### API support

#### Claude API, [Claude Platform on AWS](https://platform.claude.com/docs/en/build-with-claude/claude-platform-on-aws), [Claude Models on Google Cloud (Anthropic managed)](https://platform.claude.com/docs/en/build-with-claude/claude-models-on-google-cloud/anthropic-managed)

| API | Status | Models |
| ----- | ----- | ----- |
| [Managed Agents](https://platform.claude.com/docs/en/managed-agents/overview) | Beta | [All models](https://platform.claude.com/docs/en/models/overview) |

### Required beta headers

[Beta headers overview](https://platform.claude.com/docs/en/api/beta-headers)

Beta headers allow you to access experimental features and new model capabilities before they become part of the standard API.

* `managed-agents-2026-04-01`

### Data handling

[Data handling overview](https://platform.claude.com/docs/en/manage-claude/api-and-data-retention#feature-eligibility)

| Item | Zero data retention | HIPAA |
| ----- | ----- | ----- |
| Status | Not eligible | Not eligible |
| Details | Not eligible for ZDR, except for self-hosted Managed Agents under Legacy ZDR. Sessions are stateful resources; transcripts persist until you delete them. [Learn more](https://platform.claude.com/docs/en/managed-agents/self-hosted-data-and-access#how-long-data-is-kept) | Not eligible for HIPAA. Applies to all Managed Agents sub-features. |

Applicable endpoints:

* `/v1/agents`
* `/v1/sessions`
* `/v1/environments`
