---
title: Data and access in self-hosted Claude Managed Agents
url: https://platform.claude.com/docs/en/managed-agents/self-hosted-data-and-access
description: What self-hosted Claude Managed Agents sends outside your network, where its log, traces, and metrics go, how long data is kept, who can reach the server, and how to keep tenants apart.
---

<Note>
  To request access to self-hosted Claude Managed Agents, contact your Anthropic account team. If you belong to a Claude Console organization that already has access, [sign in to the Claude Console](https://platform.claude.com) and switch to that organization. Then reload this page.
</Note>

With [self-hosted Claude Managed Agents](https://platform.claude.com/docs/en/managed-agents/self-hosted), you run the server, its database, and the sandboxes. Programs called workers take work from the server and run the agent’s shell and file tools in those sandboxes. This page answers the questions of a security review.

The server’s inference provider is the service that answers its model calls. The server connects directly to Anthropic only when that provider is the Claude API. With Microsoft Foundry as the provider, the server connects to Microsoft Foundry, and Anthropic still operates the model and processes the calls.

## What leaves your network

### Every connection that the server makes

The server connects only to these destinations:

* Your inference provider
* The server’s database
* The services that issue the server’s credential for model calls, if it gets that credential from a service
* A cloud provider’s service for listing models, if your inference provider lists its models on a separate service
* The MCP servers that you allow
* The token endpoints that refresh `mcp_oauth` vault credentials, if their hosts are in `mcp.allowed_hostnames`
* The OAuth authorization servers that you list for [workload authorization grants](https://platform.claude.com/docs/en/managed-agents/self-hosted/workload-authorization-grants)
* The token endpoints that those servers name, on hosts in `mcp.allowed_hostnames`
* The Git hosts that you allow, for the repositories that sessions use
* An OpenTelemetry collector, if you configure one
* The identity providers that you list for single sign-on, if you configure any
* A secret manager or a key management service, if you configure one
* The services that issue the server’s credential for that secret manager or key management service
* Any other service that you configure the server to call

To check the server’s traffic, note which hosts your deployment uses for these destinations, then look for any other host in your egress proxy or firewall log.

The default inference provider is the Claude API, and you can [configure another inference provider](https://platform.claude.com/docs/en/managed-agents/self-hosted/inference-provider).

Where the inference provider offers the web search and web fetch tools, it runs them. The server makes no connection of its own for them. Both are off until you [turn on the web tools in the server’s settings](https://platform.claude.com/docs/en/managed-agents/self-hosted/web-tools#turn-on-web-tools).

### What workers can reach

The list of destinations covers only the server. The [egress gateway](https://platform.claude.com/docs/en/managed-agents/self-hosted/agent-identity#environment-variable-credentials), if you run it, connects to the hosts that you list for it, and sends them the credential values that you store for them. Workers are separate. A worker has whatever network access you allow the container, VM, or other sandbox that it runs in. Every command that an agent runs through the worker has the same network access.

### What the server sends to its inference provider

Each model call carries the conversation so far, including prompts, tool inputs, and tool results.

When the Claude API is the inference provider, each model call also carries up to three headers. They hold IDs that your server generated:

| Header | What it holds |
| ----- | ----- |
| `anthropic-managed-agents-session-id` | The ID of the session that the call serves |
| `anthropic-managed-agents-agent-id` | The ID of that session’s agent |
| `anthropic-managed-agents-environment-id` | The ID of that session’s environment |

An ID holds no name and no content, but it does encode the time when your server created it. With these headers, Anthropic can attribute usage to a session, an agent, or an environment. No setting turns them off. If `ANTHROPIC_BASE_URL` names a proxy or a gateway, the headers go there. Under any other inference provider, the server never sends them.

When the Claude API is the inference provider, the server also checks with the Claude API that its credential for model calls is valid. It checks at startup and then every 60 seconds, unless you change `health.check_interval`. These checks run no inference, and carry none of the three headers.

### Fields that name the server software

Every model call and every request to list models has a `User-Agent` header that names the server software and its version. The header itself doesn’t identify your deployment. On calls to the Claude API, the server’s credential identifies your organization. For Microsoft Foundry calls, see [Account identifiers on Claude in Microsoft Foundry](https://platform.claude.com/docs/en/manage-claude/microsoft-foundry-data-handling#account-identifiers).

Where the `User-Agent` header reaches Anthropic, such as on calls to the Claude API and to Microsoft Foundry, Anthropic can use it to count usage of self-hosted Managed Agents.

Model calls can also carry the label `cma-server`, in the request body as `metadata.user_id`. The label is the same on every server, so the label itself doesn’t identify your deployment, your users, or your sessions. Where a call reaches Anthropic, Anthropic can use the label to count usage of self-hosted Managed Agents, even if a proxy removed the `User-Agent` header.

Whether a call carries `metadata.user_id` depends on where it goes:

* **The server sends `metadata.user_id` on these calls:** calls to the Claude API, to Microsoft Foundry, and to a model gateway that accepts the same requests as the Claude API.
* **The server never sends `metadata.user_id` on these calls:** calls to Amazon Bedrock, to Claude Models on Google Cloud (Google managed), and to a model gateway that takes another request format.

Where the server sends the field, you can set [`inference.metadata.user_id`](https://platform.claude.com/docs/en/managed-agents/self-hosted/configuration-reference#inference-provider) to send an identifier that you choose instead of the label.

If a model gateway or proxy passes a call on to another provider, `metadata.user_id` can go with it. On the calls that carry `metadata.user_id`, a proxy or gateway of your own must accept it in the request body. If it rejects the field, every model call fails.

## Where the log, traces, and metrics go

The server writes its log to standard error. When you run the server under Docker, Kubernetes, or a service manager, that system collects the log from standard error. If you set `OTEL_LOGS_EXPORTER` to `otlp`, the server also sends its log lines, which can identify people, to your OpenTelemetry collector.

The server records no traces or metrics until you turn them on with the standard OpenTelemetry environment variables. It sends them only where those variables point. A Prometheus endpoint can also expose metrics. See [Where the server listens](https://platform.claude.com/docs/en/managed-agents/self-hosted-data-and-access#where-the-server-listens).

## How long data is kept

Your log pipeline, your collector, and your tracing backend determine how long the log, traces, and metrics are kept. The server keeps no log files and stores no traces or metrics.

The server stores everything else, such as agents, sessions, and session history, in your database. If you set up no database, which is the default, the server holds that data in memory, and a restart erases it. If you configure a secret manager, the server keeps the secret of each new [vault credential](https://platform.claude.com/docs/en/managed-agents/vaults) there instead of in the database. Secrets that it stored earlier stay in the database.

If you turn on the [Files API](https://platform.claude.com/docs/en/managed-agents/self-hosted/files), the server keeps each file’s contents in your file store, which is a bucket or a directory. The database holds the file’s name, size, and owner.

The server also keeps a record of each model reply, by default for 45 days, even after you delete the session. An administrator can use it to find the session and the people behind a reply. The record holds no conversation content. It holds IDs and, with single sign-on, people’s identifiers, which can be email addresses.

Setting `store.model_request_retention_days` to `0` stops the records, and it permanently deletes them from your database, usually within 2 hours of the last restart. Backups keep their copies. Without the records, the server can’t find the session behind a reply. An earlier release fails to start with the setting, so [upgrade every server](https://platform.claude.com/docs/en/managed-agents/self-hosted/upgrade) to the latest release first. Then, set it and [restart your servers](https://platform.claude.com/docs/en/managed-agents/self-hosted/configuration-reference#apply-a-change-to-the-settings-file).

Sessions and their history stay in your database until you delete them. The server doesn’t delete a session because of its age, archived or not. Deleting a session through the API removes the session and its history from your database, though the server keeps the session’s ID. The server can refuse the delete while a session is running. The delete doesn’t reach copies elsewhere, such as database backups, exported logs and traces, or what the agent wrote to a [memory store](https://platform.claude.com/docs/en/managed-agents/memory). On Kubernetes, the session’s `/workspace` volume can stay after the delete, as [Free a session’s volume](https://platform.claude.com/docs/en/managed-agents/self-hosted/kubernetes#free-a-sessions-volume) describes.

On Docker Compose, each session’s `/workspace` files stay in a volume on the Docker host until [the stack removes that volume](https://platform.claude.com/docs/en/managed-agents/self-hosted/sandbox-files#how-long-files-last). A stopped stack removes no volumes. Everyone in the host’s `docker` group can read the files, including clones of private repositories.

### Terms for model calls

For what the server sends to the model and what the model returns, the terms and retention settings depend on your inference provider:

* **The Claude API:** The data retention agreement and settings that your organization has with Anthropic apply. If your organization has a [legacy zero data retention (Legacy ZDR)](https://platform.claude.com/docs/en/manage-claude/api-and-data-retention#zero-data-retention-zdr-scope) arrangement, it covers these Claude API calls in the same way as other calls to the [Messages API](https://platform.claude.com/docs/en/build-with-claude/working-with-messages). For Anthropic’s standard retention, see the [commercial data retention policy](https://privacy.claude.com/en/articles/7996866-how-long-do-you-store-my-organization-s-data).
* **[Claude Models on Google Cloud (Google managed)](https://platform.claude.com/docs/en/build-with-claude/claude-models-on-google-cloud/google-managed) or Amazon Bedrock:** Your organization’s agreement with that cloud provider applies, including the agreement’s data retention terms.
* **Microsoft Foundry:** Under both of Foundry’s [hosting options](https://platform.claude.com/docs/en/build-with-claude/claude-in-microsoft-foundry#hosting-options), Anthropic’s [data use terms](https://www.anthropic.com/legal) apply to these calls, and Microsoft’s terms also apply to your use of Foundry. For the documents, retention settings, Legacy ZDR, and contacts, see [Data handling on Claude in Microsoft Foundry](https://platform.claude.com/docs/en/manage-claude/microsoft-foundry-data-handling).
* **A [model gateway](https://platform.claude.com/docs/en/managed-agents/self-hosted/inference-provider#model-gateway):** The terms depend on the provider that your gateway sends the calls to. See that provider’s item in this list. For a provider that isn’t listed, see [API and data retention](https://platform.claude.com/docs/en/manage-claude/api-and-data-retention), which says who the data processor is on each platform.

Some models have their own data retention requirement, which applies wherever they’re offered. For those models and what the requirement means for Legacy ZDR, see the [Model-specific data retention requirements](https://platform.claude.com/docs/en/manage-claude/api-and-data-retention#model-specific-data-retention-requirements) section of Anthropic’s data retention guide.

### Who stores session transcripts

With self-hosted Managed Agents, you store each session’s transcript (its history) yourself. Model calls carry the conversation to your inference provider. For what’s retained from those calls, and when Legacy ZDR covers them, see the [Terms for model calls](https://platform.claude.com/docs/en/managed-agents/self-hosted-data-and-access#terms-for-model-calls) section.

When Anthropic runs Claude Managed Agents, it stores transcripts until you delete them. This includes [self-hosted sandboxes](https://platform.claude.com/docs/en/managed-agents/self-hosted-sandboxes), where you host only the sandboxes and Anthropic runs the rest. Legacy ZDR doesn’t cover these transcripts (see [What Legacy ZDR does not cover](https://platform.claude.com/docs/en/manage-claude/api-and-data-retention#what-zdr-does-not-cover)).

### Grants and access tokens

A [workload authorization grant](https://platform.claude.com/docs/en/managed-agents/self-hosted/workload-authorization-grants) identifies the agent, not a user. It carries the agent’s ID, a tenant ID, and a workspace ID. In the setup that the pages on grants describe, the tenant and workspace IDs are always `default`. The grant also carries any scope and authorization server tenant (`aud_tenant`) set on a `wag` vault credential.

An MCP server can write an access token into an answer, such as a tool result, and your Managed Agents server doesn’t always remove it. A token left in an answer joins the session history. It then reaches your inference provider, workers, your database, its backups, and anyone who can read the session.

## Who can reach the server

Anthropic has no remote access to the server or its log. Your applications and workers connect to the server. The server never connects to a worker.

### Credentials that the server accepts

Anthropic issues none of the credentials that the server accepts, and it holds none of them. Every credential that the server accepts is one of these:

* One that you set or created
* One that your identity provider issued
* One that the server generated itself, such as the token it hands a worker with each piece of work

### Where the server listens

The server accepts API requests on one address and port. The server opens two more listeners, each only if you turn it on.

| Listener | On by default | Default address | What it asks for |
| ----- | ----- | ----- | ----- |
| API requests | Yes | `127.0.0.1:8400`, which only the same machine can reach. To change the address and port, set `server.addr`. | See [Credentials that the server accepts](https://platform.claude.com/docs/en/managed-agents/self-hosted-data-and-access#credentials-that-the-server-accepts). |
| The [console on your server](https://platform.claude.com/docs/en/managed-agents/self-hosted/console), a webpage | Yes. To stop serving it, see [Turn off the console](https://platform.claude.com/docs/en/managed-agents/self-hosted/console#turn-off-the-console). | The same address and port as API requests | Nothing to load the page, for anyone who can reach it. To do anything in the console, a person signs in through your identity provider. |
| The Prometheus metrics endpoint | No | `localhost:9464`, which only the same machine can reach | No credential |
| The server’s listener for the [egress gateway](https://platform.claude.com/docs/en/managed-agents/self-hosted/agent-identity#environment-variable-credentials) | No | Port 8410 on every interface | The gateway’s key |

More detail on the last two listeners:

* **The Prometheus metrics endpoint:** It asks for no credential, so who can reach it depends on where it listens. If you set `OTEL_METRICS_EXPORTER` to `prometheus` and set no address, it listens on the default address. If you turn it on through the server Helm chart, it listens on port 9464 of every server pod. Anything with a route to a pod’s address can then reach it, unless a NetworkPolicy blocks that traffic.
* **The listener for the egress gateway:** The egress gateway is an optional proxy between your sandboxes and the internet. The server listens for the gateway on a separate port. This listener speaks plain HTTP, and its answers carry stored credential values. The Compose stack and the server Helm chart let only the gateway reach it. If you run the server any other way, do the same.

The Docker Compose stack publishes port 8400 on the Docker host’s loopback address, `127.0.0.1`. Run Docker Engine 28.3.3 or later. Under some earlier releases, machines on the host’s local network can reach a port that is published on loopback. To publish the port on another address, set `CMA_PUBLISH_ADDRESS` in `.env`.

## Multitenancy

Each deployment serves one tenant at one trust level. Environments in one deployment don’t keep trust levels apart. The server API key reaches every environment. Every caller with a role can run sessions in every environment, with whatever network and files that environment’s workers can reach.

| To keep apart | Do this |
| ----- | ----- |
| Tenants | Give each tenant its own deployment, with its own database, server API key, and workers. |
| Workloads at different trust levels | Give each trust level its own deployment, set up as for a tenant. Examples are trusted and untrusted code, or workers that reach systems that only some callers may use. |
| Callers in a deployment | Turn on [single sign-on](https://platform.claude.com/docs/en/managed-agents/self-hosted/configure#single-sign-on), map groups to the `developer` or `user` role, and keep the server API key for administrators. [What each role can do](https://platform.claude.com/docs/en/managed-agents/self-hosted/configure#what-each-role-can-do) shows what those callers see. |

### Secret managers, single sign-on, and model gateways

If your deployments use one of these services, also keep them apart there:

* **Secret manager:** Keep the deployments’ secrets apart, as in the [secret manager limits](https://platform.claude.com/docs/en/managed-agents/self-hosted/agent-identity#limits).
* **Single sign-on:** Give each deployment `audiences` entries that no other deployment lists, so that it refuses the other deployments’ tokens. In each trust level’s deployment, give a role only to the callers allowed at that level, and set no `default_role`.
* **[Model gateway](https://platform.claude.com/docs/en/managed-agents/self-hosted/inference-provider#model-gateway):** To tell the deployments apart, give each one its own value for a header such as `x-tenant-id` under `inference.headers`.

### What roles don’t limit

Roles limit only the requests that a caller makes with their own token. Code that an agent runs can call the server with any credential that its sandbox holds. An [environment key](https://platform.claude.com/docs/en/managed-agents/self-hosted#the-three-credentials) can read events and post tool results in every session in its environment. So run each session in a sandbox of its own, and keep the environment key out of that sandbox. The stacks in [Get started with self-hosted Claude Managed Agents](https://platform.claude.com/docs/en/managed-agents/self-hosted/quickstart) and [Deploy on Kubernetes](https://platform.claude.com/docs/en/managed-agents/self-hosted/kubernetes) do this.