---
title: Self-hosted Claude Managed Agents
url: https://platform.claude.com/docs/en/managed-agents/self-hosted
description: Host the Claude Managed Agents service and its sandboxes on your own infrastructure. Learn who hosts each part, when to choose this option, and where to start.
---

<Note>
  To request access to self-hosted Claude Managed Agents, contact your Anthropic account team. If you belong to a Claude Console organization that already has access, [sign in to the Claude Console](https://platform.claude.com) and switch to that organization. Then reload this page.
</Note>

Self-hosted Claude Managed Agents is Managed Agents on your own infrastructure, which can be a cloud account or an on-premise data center. You host the service and the sandboxes. The model runs at Anthropic or at a provider that you choose.

Managed Agents has two parts that you can host:

* **Sandboxes:** The containers, VMs, or other isolated workspaces where an agent’s tools run commands and work on files. See [Self-hosted sandboxes](https://platform.claude.com/docs/en/managed-agents/self-hosted-sandboxes).
* **The service:** The API, the agent loop, and the storage for agents, sessions, and session history.

Self-hosted sandboxes move the first part to you. Self-hosted Managed Agents extends that: you host the service too. Each option’s name says what you host:

| Option | Sandboxes | Service | Model |
| ----- | ----- | ----- | ----- |
| Cloud sandboxes (default) | Anthropic | Anthropic | Anthropic |
| [Self-hosted sandboxes](https://platform.claude.com/docs/en/managed-agents/self-hosted-sandboxes) | You | Anthropic | Anthropic |
| Self-hosted Managed Agents | You | You | Anthropic, or a provider that you choose |

On these pages, the hosted service is the service as Anthropic runs it. Your server is the service as you run it, with its own database. Both have the same API, so the SDK and the `ant` CLI work with your server, and the rest of the Managed Agents documentation applies. [Differences from the hosted service](https://platform.claude.com/docs/en/managed-agents/self-hosted/differences) lists the main exceptions.

<Note title="New to Claude Managed Agents?">
  Claude Managed Agents runs Claude as an autonomous agent: you define an agent, start a session, and exchange events with the agent while it works. [Core concepts](https://platform.claude.com/docs/en/managed-agents/overview#core-concepts) explains agents, environments, sessions, and events. You don’t need to use the hosted service first.
</Note>

## When to choose self-hosted Managed Agents

Choose self-hosted Managed Agents when you need one of the following:

* **Storage on your infrastructure:** You must store agents, sessions, and session history yourself.
* **Your choice of inference provider:** Model calls must go to Amazon Bedrock, Claude Models on Google Cloud (Google managed), Microsoft Foundry, or your own model gateway. See [Inference provider](https://platform.claude.com/docs/en/managed-agents/self-hosted/inference-provider).

If you only need tools to run on your infrastructure, use self-hosted sandboxes, where Anthropic runs the service. See [Choosing an agent environment](https://platform.claude.com/docs/en/managed-agents/choosing-an-environment).

With self-hosted Managed Agents, you run and secure a server, its database, and your sandboxes, and you install each release yourself. Some features exist only on the hosted service, so check [Differences from the hosted service](https://platform.claude.com/docs/en/managed-agents/self-hosted/differences) before you decide.

## What runs where

One or more servers, their database, and your sandboxes make one deployment.

```mermaid
flowchart LR
  accTitle: Components of self-hosted Managed Agents
  accDescr: Your applications, the server, its database, and your workers run inside your network. Applications call the server. Workers poll the server for work. The server stores its data in the database. The server sends each model call to the inference provider you configure, which is the Claude API by default.
  subgraph network [Your network]
    apps[Your applications] -->|Managed Agents API| server[Server]
    workers[Your workers] -->|poll for work| server
    server --> db[(Database)]
  end
  server -->|model calls| inference[Inference provider]
```

* **Server (`cma-server`):** Serves the API, runs the agent loop, and stores agents, sessions, and each session’s history. It calls your inference provider whenever the agent needs the model. The server never runs an agent’s shell or file tools.
* **Database:** PostgreSQL 16 or later. Without a database, the server keeps its data in memory, and a restart erases it.
* **Workers:** Programs that take work from the server and run the agent’s shell and file tools in your sandboxes. A worker is an `ant beta:worker` command or an SDK worker.
* **Your applications:** Your own code and scripts, which reach the server with the SDK or the `ant` CLI.
* **Console on your server:** A webpage at the server’s address, where people sign in through your identity provider to create agents and run sessions. See [Use the console on your server](https://platform.claude.com/docs/en/managed-agents/self-hosted/console).
* **Admin CLI (`cma-server-admin`):** Creates environments and their environment keys. It runs on Linux (x86-64 and Arm) and macOS on Apple silicon.

## Your security responsibilities

<Warning>
  The agent’s `bash` tool is a real shell with the worker process’s permissions and network access. The worker doesn’t isolate that shell. Isolation comes from what the worker runs in. The Docker Compose stack and the `cma-sandboxes` Helm chart start each session’s worker in a container or pod of its own. If you start a worker yourself, run it in a disposable container or VM that holds nothing you need to protect.
</Warning>

The self-hosted sandboxes [Security model](https://platform.claude.com/docs/en/managed-agents/self-hosted-sandboxes-security) applies here, with two differences. What that page assigns to Anthropic is your responsibility, including securing the server, hosting memory stores, and detecting unusual usage. That page also suggests a separate workspace and environment for each trust boundary. Here, each trust level needs its own deployment, as [Multitenancy](https://platform.claude.com/docs/en/managed-agents/self-hosted-data-and-access#multitenancy) explains.

With dynamic workflows, agents write scripts that run in your server’s own process, outside any sandbox. Workflows are on by default, so review [how workflows run on your server](https://platform.claude.com/docs/en/managed-agents/self-hosted/dynamic-workflows#how-it-works).

## The three credentials

| Credential | Who holds it | What it authenticates |
| ----- | ----- | ----- |
| **Server API key** | Your applications, the `ant` CLI, and the admin CLI | Requests to your server. Setup generates this key. It plays the role that a Claude API key plays with the hosted service. |
| **Inference credential** | The server | The server’s model calls to your inference provider. For example, it can be a Claude API key, your cloud provider’s credential, or the token that your model gateway accepts. Applications and workers don’t need it. |
| **Environment key** | Your workers that poll the server | One environment’s work queue and that environment’s sessions. |

## What leaves your network

For each model call, the server sends the conversation so far, including tool inputs and tool results, to your inference provider. By default, that is the Claude API. A call to the Claude API also carries the IDs of its session and of that session’s agent and environment. [Data and access in self-hosted Claude Managed Agents](https://platform.claude.com/docs/en/managed-agents/self-hosted-data-and-access) lists every connection that the server makes. It also says where the logs go and who can reach the server.

## Where to start

To request access to the download, contact your Anthropic account team. If your organization already has access, follow the note at the top of this page. Then follow [Get started with self-hosted Claude Managed Agents](https://platform.claude.com/docs/en/managed-agents/self-hosted/quickstart) to start a server and run a first session.

Each release’s archive includes an operator guide for that version, `operator-guide.md`. Have Claude read that file, so that Claude can help you configure and run your server and write code that connects to it.

## License

The server software is licensed under the [Software License Agreement: Claude Managed Agents Server](https://www.anthropic.com/legal/self-hosted-managed-agents-license).