---
title: Review and monitor agent sessions
url: https://platform.claude.com/docs/en/managed-agents/secure-deployment-monitoring
description: Optionally review each session's events with an offline job. Watch webhooks for sessions that need attention, and see what Managed Agents keeps and for how long.
featureMetadata:
  topic:
    title: Managed Agents
    url: https://platform.claude.com/docs/en/managed-agents/overview
  status: beta
  betaHeader: managed-agents-2026-04-01
  zdr:
    eligibility: not-eligible
    note: Not eligible for ZDR, except for self-hosted Managed Agents under Legacy ZDR. Sessions are stateful resources; transcripts persist until you delete them.
  supportedModels:
    - claude-fable-5-2
    - claude-mythos-5-2
    - claude-fable-5-1
    - claude-mythos-5-1
    - claude-fable-5
    - claude-mythos-5
    - claude-mythos-preview
    - claude-opus-5-6
    - claude-opus-5-5
    - claude-opus-5
    - claude-sonnet-5-6
    - claude-sonnet-5-5
    - claude-sonnet-5
    - claude-haiku-5-5
    - claude-haiku-4-5-20251001
    - claude-opus-4-8
    - claude-opus-4-7
    - claude-opus-4-6
    - claude-sonnet-4-6
    - claude-opus-4-5-20251101
  supportedPlatforms:
    Claude API: beta
    Amazon Bedrock: beta
    Claude Platform on AWS: beta
    Claude Models on Google Cloud (Anthropic managed): beta
---

Optionally review each session’s events with an offline job. Watch webhooks for sessions that need attention, and delete sessions you no longer need. To limit what an agent can do before it runs, see [Secure your Managed Agents deployment](https://platform.claude.com/docs/en/managed-agents/secure-deployment).

## Optionally have an offline reviewer read every transcript

An offline reviewer is a job you run, separate from the sessions it reviews, that reads each session’s events after they are written. Long sessions have too many events for a person to read, so the job has Claude read them. The review flags behavior beyond what you granted the agent. For a review prompt, setup steps, and working code, see the [security review recipe](https://platform.claude.com/cookbook/managed-agents-cma-agent-security-review) in the Claude Cookbook.

## Monitor sessions and review retention

Subscribe to the webhooks that tell you when a session needs attention, and delete sessions you no longer need. Verify the signature on each delivery. See [Verify the signature](https://platform.claude.com/docs/en/managed-agents/webhooks#verify-the-signature).

| What to watch | Where to see it |
| ----- | ----- |
| Sessions that go idle, for example to wait for approval | The `session.status_idled` webhook. It fires each time a session goes idle, for any reason |
| Sessions that reach a budget or terminate | The `session.budget_reached` and `session.status_terminated` webhooks |
| Scheduled runs that fail to start a session | The `deployment_run.failed` and `deployment.paused` webhooks |
| MCP OAuth credentials that cannot refresh | The `vault_credential.refresh_failed` webhook |
| Tool calls the server denied or paused | `evaluated_permission` (java, php: `evaluatedPermission`; csharp, go: `EvaluatedPermission`) on `agent.tool_use`, `agent.mcp_tool_use`, and `agent.custom_tool_use` events. In a multiagent session, also list each thread’s events |
| What an agent did in a session | The Claude Console session viewer |
| Behavior beyond what you granted the agent | An optional offline review job you run that reads each session’s events. See [Optionally have an offline reviewer read every transcript](https://platform.claude.com/docs/en/managed-agents/secure-deployment-monitoring#optionally-have-an-offline-reviewer-read-every-transcript) |

To see why a session went idle, list its events with `types` (curl: `types[]`; cli: `--type`; csharp, go: `Types`) set to `session.status_idle`, `order` (cli: `--order`; csharp, go: `Order`) set to `desc`, and `limit` (cli: `--max-items`; csharp, go: `Limit`) set to `1`. The event is named `session.status_idle`, and the webhook is named `session.status_idled`. If `stop_reason.type` is `requires_action`, the session is waiting on you, and `stop_reason.event_ids` lists the events it is waiting on. To answer them, see [Answer tool calls that pause the session](https://platform.claude.com/docs/en/managed-agents/events-and-streaming#answer-tool-calls-that-pause-the-session).

In a self-hosted sandbox, an `agent.tool_use` event can be waiting for your sandbox to return the tool’s result. With workflow runs open or in a session with [async tools](https://platform.claude.com/docs/en/managed-agents/async-tools), a tool call can wait for your answer while the session stays `running`. Answer each call when its event arrives. See [While a run is open](https://platform.claude.com/docs/en/managed-agents/workflow-runs#while-a-run-is-open).

You can miss a webhook delivery, so also list your sessions on a schedule and check the idle ones. With async tools, also check `running` sessions for calls that wait for your answer. To find those calls, see [how to reconnect with async tools](https://platform.claude.com/docs/en/managed-agents/async-tools-manage#reconnect-to-a-session).

See [Subscribe to webhooks](https://platform.claude.com/docs/en/managed-agents/webhooks) and [Inspect sessions and track usage](https://platform.claude.com/docs/en/managed-agents/session-observability#inspect-a-session-in-the-console).

This list shows what Managed Agents keeps, and for how long:

* **Session history:** Kept until you delete the session. Archiving a session keeps its history. To keep a session’s events, copy them to your own logs with the events API before you delete it. A `running` session cannot be deleted. See [Deleting a session](https://platform.claude.com/docs/en/managed-agents/session-operations#deleting-a-session).
* **Sandbox state:** Kept for 30 days after the sandbox is created.
* **Files a session produces:** Deleted with the session. Download the files you want to keep first.
* **Files you uploaded, memory stores, and vaults:** Not deleted with the session. Delete them separately.

With a self-hosted sandbox, the copies of tool inputs and outputs on your own infrastructure are yours to retain or delete.

Managed Agents is not currently eligible for Zero Data Retention or HIPAA Business Associate Agreement (BAA) coverage. See [API and data retention](https://platform.claude.com/docs/en/manage-claude/api-and-data-retention#feature-eligibility).