---
title: Secure your Managed Agents deployment
url: https://platform.claude.com/docs/en/managed-agents/secure-deployment
description: The settings that limit what your agents can reach and do, and that protect your Claude API credentials, most important first.
featureMetadata:
  topic:
    title: Managed Agents
    url: https://platform.claude.com/docs/en/managed-agents/overview
  status: beta
  betaHeader: managed-agents-2026-04-01
  zdr:
    eligibility: not-eligible
    note: Not eligible for ZDR, except for self-hosted Managed Agents under Legacy ZDR. Sessions are stateful resources; transcripts persist until you delete them.
  supportedModels:
    - claude-fable-5-2
    - claude-mythos-5-2
    - claude-fable-5-1
    - claude-mythos-5-1
    - claude-fable-5
    - claude-mythos-5
    - claude-mythos-preview
    - claude-opus-5-6
    - claude-opus-5-5
    - claude-opus-5
    - claude-sonnet-5-6
    - claude-sonnet-5-5
    - claude-sonnet-5
    - claude-haiku-5-5
    - claude-haiku-4-5-20251001
    - claude-opus-4-8
    - claude-opus-4-7
    - claude-opus-4-6
    - claude-sonnet-4-6
    - claude-opus-4-5-20251101
  supportedPlatforms:
    Claude API: beta
    Amazon Bedrock: beta
    Claude Platform on AWS: beta
    Claude Models on Google Cloud (Anthropic managed): beta
---

This guide lists the settings that limit what an agent on Claude Managed Agents can reach and do, and the settings that protect your Claude API credentials. The most important come first. Each section links to the page that covers the setting in full.

| Section | Setting or decision | Recommended |
| ----- | ----- | ----- |
| [Choose where the agent runs](https://platform.claude.com/docs/en/managed-agents/secure-deployment#choose-where-the-agent-runs) | Cloud or self-hosted sandbox | Cloud, unless tools must run on infrastructure you control |
| [Limit the network](https://platform.claude.com/docs/en/managed-agents/secure-deployment#limit-the-network) | Environment `networking.type` | `limited`, with only the hosts the agent needs |
| [Keep credentials in vaults](https://platform.claude.com/docs/en/managed-agents/secure-deployment#keep-credentials-in-vaults) | `injection_location` (java, php: `injectionLocation`; csharp, go: `InjectionLocation`) and `networking` (csharp, go: `Networking`) on each environment variable credential | Request headers only, and `limited` networking with only the hosts the key is for |
| [Keep credentials in vaults](https://platform.claude.com/docs/en/managed-agents/secure-deployment#keep-credentials-in-vaults) | How your application authenticates to the Claude API | Where you can, a Workload Identity Federation rule enabled in one workspace only, otherwise an API key scoped to one workspace |
| [Restrict web search and web fetch](https://platform.claude.com/docs/en/managed-agents/secure-deployment#restrict-web-search-and-web-fetch) | `allowed_domains` (java, php: `allowedDomains`; csharp, go: `AllowedDomains`) on each web tool | An allowlist on each tool. On `web_fetch`, list only the sites the agent needs. On `web_search`, list the sites you want results from |
| [Approve risky actions](https://platform.claude.com/docs/en/managed-agents/secure-deployment#approve-risky-actions) | `permission_policy` (java, php: `permissionPolicy`; csharp, go: `PermissionPolicy`) on each tool | `auto` on most tools, as that section’s table shows. `always_ask` instead on a tool if you cannot undo its changes outside the sandbox or if relayed end-user text alone should not make it run |
| [Give the agent the smallest tool set](https://platform.claude.com/docs/en/managed-agents/secure-deployment#give-the-agent-the-smallest-tool-set) | `default_config.enabled` (java, php: `defaultConfig.enabled`; csharp, go: `DefaultConfig.Enabled`) on the agent toolset | `false`, then enable the tools the agent needs |
| [Keep untrusted input away from powerful tools](https://platform.claude.com/docs/en/managed-agents/secure-deployment#keep-untrusted-input-away-from-powerful-tools) | Which tools and credentials an agent holds when it reads untrusted input | No agent that reads untrusted input has a tool on `always_allow` that writes files, runs commands, or changes records |
| [Set limits and a way to stop](https://platform.claude.com/docs/en/managed-agents/secure-deployment#set-limits-and-a-way-to-stop) | `budget` (csharp, go: `Budget`) on each session and deployment | A cap sized to what you expect a run to cost |
| [Limit the IP addresses your requests can come from](https://platform.claude.com/docs/en/managed-agents/secure-deployment#limit-the-ip-addresses-your-requests-can-come-from) | Your organization’s IP allowlist, which an organization admin sets up | Optional. Consider it if you use the [first-party Claude API](https://platform.claude.com/docs/en/api/overview#claude-api-vs-cloud-platforms) and your organization’s requests come from fixed public IP addresses that you control. Addresses you miss can be locked out |
| [Optionally have an offline reviewer read every transcript](https://platform.claude.com/docs/en/managed-agents/secure-deployment-monitoring#optionally-have-an-offline-reviewer-read-every-transcript) | An offline review job you run that reads each session’s events | Optional. A review of each session that went idle or terminated, on a schedule |
| [Monitor sessions and review retention](https://platform.claude.com/docs/en/managed-agents/secure-deployment-monitoring#monitor-sessions-and-review-retention) | Webhooks and session deletion | An alert when a session goes idle, reaches its budget, or terminates, and a check of why it went idle. Store the events you want to keep in your own logs, and delete sessions you no longer need |

[Security risks and sandbox boundaries](https://platform.claude.com/docs/en/managed-agents/secure-deployment-risks) explains why these settings matter and what they do not protect against. To review and monitor sessions, see [Review and monitor agent sessions](https://platform.claude.com/docs/en/managed-agents/secure-deployment-monitoring).

On Amazon Bedrock, some of these settings are not available or have other defaults, so check [what differs on Amazon Bedrock](https://platform.claude.com/docs/en/managed-agents/amazon-bedrock#what-differs-from-the-other-guides) first. For what you secure there, see AWS’s [Security and IAM roles for Claude Managed Agents](https://docs.aws.amazon.com/bedrock/latest/userguide/claude-managed-agents-bedrock-security.html).

If you use Claude Models on Google Cloud (Anthropic managed), read [Access through Google Cloud IAM](https://platform.claude.com/docs/en/managed-agents/secure-deployment#access-through-google-cloud-iam) before you rely on workspaces to limit access.

The [Claude API skill](https://platform.claude.com/docs/en/agents-and-tools/agent-skills/claude-api-skill) that ships with Claude Code has a `managed-agents-secure` command that checks an agent, its environments, and its vaults against this guide:

Let Claude Code check your agent against this guide

```text
/claude-api managed-agents-secure
```

The command changes nothing, and its report lists each setting to change with its recommended value and the questions only you can answer. Before you run it, update Claude Code and set up the `ant` CLI for the agent’s workspace, as the [CLI quickstart](https://platform.claude.com/docs/en/cli-sdks-libraries/cli/quickstart) shows.

## Choose where the agent runs

Where the agent’s tools run determines who secures the sandbox: Anthropic, with a cloud environment, or you, with a self-hosted sandbox. To choose between them and learn what reaches Anthropic with each, see [Choosing an agent environment](https://platform.claude.com/docs/en/managed-agents/choosing-an-environment).

If you use a [self-hosted sandbox](https://platform.claude.com/docs/en/managed-agents/self-hosted-sandboxes), keep these four points in mind:

* **Network:** [Limit the network](https://platform.claude.com/docs/en/managed-agents/secure-deployment#limit-the-network) applies to cloud environments. For a self-hosted sandbox, set the equivalent limits on its traffic in your own firewall. Your firewall does not limit the MCP servers an agent declares, so review them, and any that your application sets for a session.
* **Web tools:** The web tools run on Anthropic’s servers, so your firewall does not limit them. Limit them with their domain lists. See [Restrict web search and web fetch](https://platform.claude.com/docs/en/managed-agents/secure-deployment#restrict-web-search-and-web-fetch).
* **Credentials:** Environment variable credentials are not available with self-hosted sandboxes.
* **Isolation and hardening:** You are responsible for both. See the [Security model](https://platform.claude.com/docs/en/managed-agents/self-hosted-sandboxes-security).

Neither option changes the compliance coverage of Managed Agents or how long it keeps session history. See [Monitor sessions and review retention](https://platform.claude.com/docs/en/managed-agents/secure-deployment-monitoring#monitor-sessions-and-review-retention).

## Limit the network

Use `limited` networking and list only the hosts the agent needs in `allowed_hosts` (java, php: `allowedHosts`; csharp, go: `AllowedHosts`). An environment create request that omits `networking` (csharp, go: `Networking`) might get `unrestricted`, so set `networking` (csharp, go: `Networking`) in every create request. See [Risks of unrestricted networking](https://platform.claude.com/docs/en/managed-agents/environments#risks-of-unrestricted-networking).

Files, memory stores, and GitHub repositories that you attach stay available to the agent regardless of `allowed_hosts` (java, php: `allowedHosts`; csharp, go: `AllowedHosts`).

The examples on this page use a support agent. It reads a customer’s ticket, looks up the order, reads your help center, and drafts a reply. Your application runs the order lookup, which needs no host, so this environment allows one host, the help center, for `web_fetch`:

<CodeGroup defaultLanguage="CLI">
  ```bash cURL
  curl -fsS https://api.anthropic.com/v1/environments \
    -H "x-api-key: $ANTHROPIC_API_KEY" \
    -H "anthropic-version: 2026-10-21" \
    -H "anthropic-beta: managed-agents-2026-04-01" \
    -H "content-type: application/json" \
    -d '{
      "name": "support-agent",
      "config": {
        "type": "cloud",
        "networking": {
          "type": "limited",
          "allowed_hosts": ["help.example.com"]
        }
      }
    }'
  ```

  <CodeGroupItem>
    ```bash CLI
    ant apply environment.yaml
    ```

    <File filename="environment.yaml">
      ```yaml
      # yaml-language-server: $schema=https://platform.claude.com/schemas/ant/beta/environment.json
      name: support-agent
      config:
        type: cloud
        networking:
          type: limited
          allowed_hosts:
            - help.example.com
      ```
    </File>
  </CodeGroupItem>

  ```python Python
  environment = client.beta.environments.create(
      name="support-agent",
      config={
          "type": "cloud",
          "networking": {
              "type": "limited",
              "allowed_hosts": ["help.example.com"],
          },
      },
  )
  ```

  ```typescript TypeScript
  const environment = await client.beta.environments.create({
    name: "support-agent",
    config: {
      type: "cloud",
      networking: {
        type: "limited",
        allowed_hosts: ["help.example.com"]
      }
    }
  });
  ```

  ```csharp C#
  using Anthropic.Models.Beta.Environments;

  var environment = await client.Beta.Environments.Create(new()
  {
      Name = "support-agent",
      Config = new BetaCloudConfigParams
      {
          Networking = new BetaLimitedNetworkParams
          {
              AllowedHosts = ["help.example.com"],
          },
      },
  });
  ```

  ```go Go
  environment, err := client.Beta.Environments.New(ctx, anthropic.BetaEnvironmentNewParams{
  	Name: "support-agent",
  	Config: anthropic.BetaEnvironmentNewParamsConfigUnion{
  		OfCloud: &anthropic.BetaCloudConfigParams{
  			Networking: anthropic.BetaCloudConfigParamsNetworkingUnion{
  				OfLimited: &anthropic.BetaLimitedNetworkParams{
  					AllowedHosts: []string{"help.example.com"},
  				},
  			},
  		},
  	},
  })
  if err != nil {
  	panic(err)
  }
  ```

  ```java Java
  import com.anthropic.models.beta.environments.*;
  import java.util.List;

  var environment = client.beta().environments().create(EnvironmentCreateParams.builder()
      .name("support-agent")
      .config(BetaCloudConfigParams.builder()
          .networking(BetaLimitedNetworkParams.builder()
              .allowedHosts(List.of("help.example.com"))
              .build())
          .build())
      .build());
  ```

  ```php PHP
  $environment = $client->beta->environments->create(
      name: 'support-agent',
      config: [
          'type' => 'cloud',
          'networking' => [
              'type' => 'limited',
              'allowed_hosts' => ['help.example.com'],
          ],
      ],
  );
  ```

  ```ruby Ruby
  environment = client.beta.environments.create(
    name: "support-agent",
    config: {
      type: "cloud",
      networking: {
        type: "limited",
        allowed_hosts: ["help.example.com"]
      }
    }
  )
  ```

  ```rust Rust
  use anthropic::{
      Client,
      types::beta::environments::{
          BetaCloudConfigParams, BetaLimitedNetworkParams, EnvironmentCreateParams,
      },
  };

  #[tokio::main]
  async fn main() -> anthropic::Result<()> {
      let client = Client::from_env()?;

      let networking = BetaLimitedNetworkParams::new().allowed_hosts(["help.example.com"]);
      let config = BetaCloudConfigParams::new().networking(networking);
      let params = EnvironmentCreateParams::new("support-agent").config(config);
      let environment = client.beta().environments().create(params).await?;
      Ok(())
  }
  ```
</CodeGroup>

A `limited` environment has three networking settings:

| Setting | What it opens to code in the sandbox | Recommended |
| ----- | ----- | ----- |
| `allowed_hosts` (java, php: `allowedHosts`; csharp, go: `AllowedHosts`) | The hosts you list, for any request, except [Go’s module services](https://platform.claude.com/docs/en/managed-agents/environments#go-modules) | Only the hosts the agent needs, including the host of each MCP server you operate or trust |
| `allow_package_managers` (java, php: `allowPackageManagers`; csharp, go: `AllowPackageManagers`) | The [package manager hosts](https://platform.claude.com/docs/en/managed-agents/environments#package-manager-hosts). They include every repository and path on `github.com`, `gitlab.com`, and `bitbucket.org`, where anyone can publish content and where code in the sandbox can upload files | `false`, unless the environment’s `packages` (csharp, go: `Packages`) setting lists packages, which requires `true`. If the agent installs packages while it runs, list only the registry hosts it needs in `allowed_hosts` (java, php: `allowedHosts`; csharp, go: `AllowedHosts`) instead |
| `allow_mcp_servers` (java: `allowMcpServers`; php: `allowMCPServers`; csharp: `AllowMcpServers`; go: `AllowMCPServers`) | No host. Managed Agents connects to MCP servers from Anthropic’s servers | `false`, with the host of each MCP server you operate or trust listed in `allowed_hosts` (java, php: `allowedHosts`; csharp, go: `AllowedHosts`) |

The `allow_package_managers` (java, php: `allowPackageManagers`; csharp, go: `AllowPackageManagers`) and `allow_mcp_servers` (java: `allowMcpServers`; php: `allowMCPServers`; csharp: `AllowMcpServers`; go: `AllowMCPServers`) settings add no hosts for web search and web fetch.

Leave `allow_mcp_servers` (java: `allowMcpServers`; php: `allowMCPServers`; csharp: `AllowMcpServers`; go: `AllowMCPServers`) off, which is the default, and list the host of each MCP server you operate or trust in `allowed_hosts` (java, php: `allowedHosts`; csharp, go: `AllowedHosts`). Each host you list is also open to code in the sandbox. With `allow_mcp_servers` (java: `allowMcpServers`; php: `allowMCPServers`; csharp: `AllowMcpServers`; go: `AllowMCPServers`) off, a check at session creation rejects the request if an MCP server’s host is not listed. See [Provide authentication at session creation](https://platform.claude.com/docs/en/managed-agents/mcp-connector#provide-authentication-at-session-creation). The same check runs when a session update changes `mcp_servers` (java, php: `mcpServers`; csharp: `McpServers`; go: `MCPServers`).

<Warning>
  A prompt injection could use any host that the sandbox can reach to copy files out of it.
</Warning>

The environment grants network access by host, not by operation. The sandbox can send uploads, such as `git push` and package publishing, to an allowed host. It can use any credential that a command supplies, even one that someone hid in text the agent reads. See [Risks of allowed hosts](https://platform.claude.com/docs/en/managed-agents/environments#risks-of-allowed-hosts).

When you choose hosts for `allowed_hosts` (java, php: `allowedHosts`; csharp, go: `AllowedHosts`), follow these two rules:

* List only hosts you operate or trust.
* Avoid `*.` wildcards and shared-hosting domains where anyone can publish content.

If the agent keeps `bash`, set the `bash` tool’s [permission policy](https://platform.claude.com/docs/en/managed-agents/permission-policies) as [Approve risky actions](https://platform.claude.com/docs/en/managed-agents/secure-deployment#approve-risky-actions) describes.

<Note>
  After you tighten an environment, start new sessions and stop the ones that were already running. A session that is already running can keep the old limits until it ends. See [Set limits and a way to stop](https://platform.claude.com/docs/en/managed-agents/secure-deployment#set-limits-and-a-way-to-stop).
</Note>

See [Networking in Cloud environment setup](https://platform.claude.com/docs/en/managed-agents/environments#networking) for every networking setting.

## Keep credentials in vaults

Store every secret in a vault. For each environment variable credential, set the injection location to request headers only and list only the hosts the secret is for. Code in the sandbox sees a placeholder instead of the secret. Managed Agents swaps in the real secret only in outgoing HTTPS requests to the hosts the credential allows. So the secret stays out of direct reach of the model, unless a service sends it back, such as an endpoint that echoes request headers. If the credential’s `networking` (csharp, go: `Networking`) is `unrestricted`, Managed Agents swaps in the real secret in requests to any host the environment lets the sandbox reach. To use a vault, pass its ID in `vault_ids` (java: `vaultIds`; php: `vaultIDs`; csharp: `VaultIds`; go: `VaultIDs`) when you create the session or deployment.

| Setting | Set it to | Why | What it does not do |
| ----- | ----- | ----- | ----- |
| `injection_location` (java, php: `injectionLocation`; csharp, go: `InjectionLocation`) | `{"header": true, "body": false}`, after you check that the service reads the key from a header | Request bodies are often built from content the agent reads, so a key in a body is more exposed. Name both fields: a create request that omits the object enables both locations, and an update changes only the fields you send | Code can still use the key on every host the credential allows. A service that expects the key in the body receives the placeholder and rejects the request |
| `networking` (csharp, go: `Networking`) on the credential | `limited`, with the exact hosts the key is for | Responses reach the sandbox unredacted, so avoid wildcards, shared-hosting domains, and hosts that echo request headers | It does not open the host. The environment must also allow it |
| The key’s permissions, at the service that issued the key | Only the permissions the agent needs | The agent can do anything the key allows | Not applicable |
| A mounted repository’s GitHub token | A [fine-grained token](https://platform.claude.com/docs/en/managed-agents/github#token-permissions) with the minimum permissions | Code in the sandbox can fetch from and push to the mounted repository with it for the whole session. Grant write access only if the agent must push | Not applicable |

The support agent needs no vault credential, because your application holds the API key for your order API. If your agent does hold a vault credential, see [Add a credential](https://platform.claude.com/docs/en/managed-agents/vaults#add-a-credential) for the request in every language.

Keep keys out of system prompts, agent definitions, and messages. Do not give the agent a Claude API key or Claude API access token. Even when one is in a vault, code in the sandbox can use it to call the Claude API directly. It can do anything that credential allows, such as starting or deleting sessions, or using web search and web fetch. The agent’s tool settings, approvals, and budget do not apply to those calls. In a `limited` environment, code can make these calls only if `allowed_hosts` (java, php: `allowedHosts`; csharp, go: `AllowedHosts`) lets the sandbox reach `api.anthropic.com`.

Fetch third-party tokens yourself and store them in the vault. A token that code in the sandbox fetches with a stored secret comes back unredacted.

Keep vaults for workloads with different trust levels in separate [workspaces](https://platform.claude.com/docs/en/manage-claude/workspaces), because whoever can start sessions in a workspace can reference its vaults. Limit each workload to one workspace: where you can, a [Workload Identity Federation](https://platform.claude.com/docs/en/manage-claude/workload-identity-federation) rule enabled only in it, otherwise an API key scoped to it. Workload Identity Federation gives your application short-lived Claude API access tokens, so there is no long-lived Claude API key to leak.

See [Authenticate with vaults](https://platform.claude.com/docs/en/managed-agents/vaults) for MCP credentials and rotation.

## Restrict web search and web fetch

Set `allowed_domains` (java, php: `allowedDomains`; csharp, go: `AllowedDomains`) on `web_fetch` to the sites the agent needs. Any URL the agent fetches can carry data to the site it points to, so this list is a security control. On `web_search`, set `allowed_domains` (java, php: `allowedDomains`; csharp, go: `AllowedDomains`) to the sites you want results from, so that results come only from sites you trust to be accurate. The list does not stop the search query from reaching the search provider. Search results include text from pages, so the list also limits which sites’ text reaches the agent. Set `allowed_domains` (java, php: `allowedDomains`; csharp, go: `AllowedDomains`) on both tools for every type of environment.

A `blocked_domains` (java, php: `blockedDomains`; csharp, go: `BlockedDomains`) list blocks the hosts you list and their subdomains, and no other host. The same content can still reach the agent from web archives, caches, mirrors, or related domains you did not list. Do not rely on `blocked_domains` (java, php: `blockedDomains`; csharp, go: `BlockedDomains`) for security. Use `allowed_domains` (java, php: `allowedDomains`; csharp, go: `AllowedDomains`) and name the hosts you trust.

An administrator can turn off web search or web fetch, or restrict their domains, on the [**Capabilities**](https://platform.claude.com/settings/capabilities) page of the Claude Console. These settings also apply in a session. With a tool turned off, its calls return an error result to the agent, and the session continues. With domain restrictions set, a search result or a fetched URL must pass both the organization’s restrictions and the tool’s own domain lists. See [Restrict web search and web fetch domains](https://platform.claude.com/docs/en/managed-agents/tools-web-restrictions).

In a `limited` environment, the `allowed_hosts` (java, php: `allowedHosts`; csharp, go: `AllowedHosts`) list from [Limit the network](https://platform.claude.com/docs/en/managed-agents/secure-deployment#limit-the-network) also limits the web tools. An `unrestricted` environment or a self-hosted sandbox does not limit the web tools.

| In a `limited` environment | Result |
| ----- | ----- |
| An `allowed_domains` entry on an enabled web tool is outside `allowed_hosts` | Creating a session fails with a 400 error, and so does a session update that adds such an entry. A session that a deployment starts, on its schedule or by a manual run, is created anyway. The tool then returns nothing from hosts outside `allowed_hosts` |
| A web tool has no list of its own | The tool returns pages and results only from hosts in `allowed_hosts`. Set `allowed_domains` on the tool as well |
| `allowed_hosts` has no entries | Neither web tool returns a page or a search result |
| You add a host to `allowed_hosts` for a web tool | The host is also open to code in the sandbox |

The two lists match hosts differently:

| List | Entry | Matches | Does not match |
| ----- | ----- | ----- | ----- |
| `allowed_hosts` (environment) | `example.com` | `example.com` | `www.example.com` |
| `allowed_hosts` (environment) | `*.example.com` | Every subdomain | `example.com` |
| `allowed_domains` (web tool) | `example.com` | `example.com` and every subdomain | Other domains |

If the agent needs a site and all of its subdomains, list both `example.com` and `*.example.com` in `allowed_hosts` (java, php: `allowedHosts`; csharp, go: `AllowedHosts`), and otherwise list exact hosts. If a tool lists `example.com` and `allowed_hosts` (java, php: `allowedHosts`; csharp, go: `AllowedHosts`) lists only `*.example.com`, the session is created. The check at session creation counts `example.com` as within `*.example.com`, but the tool returns nothing from `example.com` itself. See [Set domain lists on an agent](https://platform.claude.com/docs/en/managed-agents/tools-web-restrictions#set-domain-lists-on-an-agent) for how the two lists match.

The `web_fetch` tool also opens only URLs that have already appeared in the session:

| Where the URL appears | `web_fetch` can open it |
| ----- | ----- |
| The text of a user message, including end-user text that you relay | Yes |
| The description of a `user.define_outcome` event | Yes |
| The address of a web search result | Yes |
| The text of a page that `web_fetch` returned earlier (not a PDF), where the full URL is shown | Yes |
| The text of a custom tool’s result, when Claude called the tool directly | Yes, unless the result is marked `is_error: true` |
| The system prompt | No |
| The agent’s configuration, including `allowed_domains` entries | No |
| Claude’s own output | No |
| Output of `bash` and the other sandbox tools | No |
| An MCP tool result | No |
| A file attached to a user message | No |

In a session with [async tools](https://platform.claude.com/docs/en/managed-agents/async-tools), Claude calls custom tools from scripts and not directly. A URL in a custom tool’s result can count only after two steps. First, Claude reads that the script has ended. Then, Claude writes the whole URL in a message or a later script. The URL can then count as if its source were marked Yes unless the result is marked `is_error: true`. This holds even if the tool only repeats input that a script built.

In a multiagent session, `web_fetch` opens a URL from another agent only if it reached that agent through a source marked Yes. A custom tool’s result from a direct call counts as a source marked Yes. This holds even if Claude wrote its text, for example when the tool repeats its input. A URL can count even when it is written without `https://`, such as `example.com/docs`. The `web_fetch` tool cannot always open a link that shows words instead of its URL, such as “Contact support.” If the agent must fetch a URL that has not appeared in the session, send it in a user message.

This rule reduces the chance that injected text builds a URL that carries private data. End-user text, search results, fetched pages, and custom tool results can still add URLs, so keep `allowed_domains` (java, php: `allowedDomains`; csharp, go: `AllowedDomains`) set. The Messages API applies a similar rule with a different list of sources. See [URL validation](https://platform.claude.com/docs/en/agents-and-tools/tool-use/web-fetch-tool#url-validation).

A domain list on `web_fetch` does not limit the `bash` tool. [Limit the network](https://platform.claude.com/docs/en/managed-agents/secure-deployment#limit-the-network) as well. See [Domain list rules](https://platform.claude.com/docs/en/managed-agents/tools-web-restrictions#domain-list-rules).

## Approve risky actions

Set `auto` on most tools, as the following table shows. Use `always_ask` instead on a tool if you cannot undo its changes outside the sandbox. Also, use it if end-user text that you relay or text in a tool result should not be enough to make the tool run. A [permission policy](https://platform.claude.com/docs/en/managed-agents/permission-policies) determines whether the server allows a tool call, holds it for your approval, or evaluates it.

| Tool | Recommended policy | Why |
| ----- | ----- | ----- |
| `read`, `glob`, `grep` | `always_allow` | They read files in the sandbox and change nothing |
| `bash`, `write`, `edit` | `auto`. Use `always_ask` on a tool if you cannot undo its changes outside the sandbox. Use `always_ask` on `bash` if you relay end-user text | The agent toolset default is `always_allow`, which runs every call without approval |
| `web_fetch` | `auto` | A URL the agent fetches can carry data to the site it points to |
| `web_search` | `always_ask` if the agent handles data you would not want sent in a search query. Otherwise `always_allow` | `allowed_domains` (java, php: `allowedDomains`; csharp, go: `AllowedDomains`) limits which sites results come from, not what the query contains |
| MCP tools that only read data | `auto`, set for each tool in the toolset’s `configs` (csharp, go: `Configs`) | Set `always_ask` in the toolset’s `default_config` (java, php: `defaultConfig`; csharp, go: `DefaultConfig`), so a tool the MCP server adds later still waits for approval |
| MCP tools that change data | `auto`, set for each tool in the toolset’s `configs` (csharp, go: `Configs`). Use `always_ask` on a tool if you cannot undo its changes outside the sandbox | Set `always_ask` in the toolset’s `default_config` (java, php: `defaultConfig`; csharp, go: `DefaultConfig`), so a tool without its own policy still waits for approval |
| Custom tools | `auto`. Use `always_ask` on a tool if you cannot undo its effects or if relayed end-user text alone should not make it run | The default, `always_allow`, passes every call to your application without a check |

The toolset in [Give the agent the smallest tool set](https://platform.claude.com/docs/en/managed-agents/secure-deployment#give-the-agent-the-smallest-tool-set) applies these policies to the built-in tools.

The [`auto` policy](https://platform.claude.com/docs/en/managed-agents/permission-policies#let-the-server-evaluate-each-call-with-auto) lets the server allow a call, deny it, or pause for approval. A person cannot approve every call in a long run, so the server checks each one instead. Pair `auto` with limited networking, a key with narrow permissions, a budget, and an alert on idle sessions. `auto` is not a human checkpoint, so if a person must review a tool’s calls before they run, use `always_ask` on that tool.

`auto` treats text in `user.message` events and the description in a `user.define_outcome` event as your instruction, including end-user text you relay. `auto` can also read earlier tool results, and text in a result can influence how the server evaluates a later call. See [Let the server evaluate each call with `auto`](https://platform.claude.com/docs/en/managed-agents/permission-policies#let-the-server-evaluate-each-call-with-auto).

A paused session waits indefinitely, so an unattended session needs a client that answers paused calls or interrupts the session. In a session with async tools, a call that waits for approval doesn’t stop the agent’s other work. See [Approvals hold one call](https://platform.claude.com/docs/en/managed-agents/async-tools-safety#approvals-hold-one-call).

Review each paused call before you allow it. A client that allows every call without showing it to a person is the same as `always_allow`. See [Respond to confirmation requests](https://platform.claude.com/docs/en/managed-agents/permission-policies#respond-to-confirmation-requests) and [See how each call was evaluated](https://platform.claude.com/docs/en/managed-agents/permission-policies#see-how-each-call-was-evaluated).

Your application runs custom tools, so run only the calls that are allowed. See [Act on the outcome of each call](https://platform.claude.com/docs/en/managed-agents/permission-policies#act-on-the-outcome-of-each-call).

Have a person approve each call to a tool that can move money, such as a tool for payments, withdrawals, transfers, or payouts. Set the tool’s permission policy to `always_ask`, not `always_allow` or `auto`. If it’s a custom tool, don’t run a call until a person has approved it. For text to add to the agent’s system prompt, see [Payments, account numbers, and financial records](https://platform.claude.com/docs/en/build-with-claude/prompt-engineering/claude-prompting-best-practices#payments-account-numbers-and-financial-records).

## Give the agent the smallest tool set

Set `default_config.enabled` (java, php: `defaultConfig.enabled`; csharp, go: `DefaultConfig.Enabled`) to `false` and [enable only the tools the agent needs](https://platform.claude.com/docs/en/managed-agents/tools#enabling-only-specific-tools). The agent toolset enables all eight built-in tools by default.

| Tool | What it does |
| ----- | ----- |
| `bash` | Runs any command, including requests to allowed hosts |
| `write`, `edit` | Change files in the sandbox |
| `read`, `glob`, `grep` | Read files in the sandbox |
| `web_fetch`, `web_search` | Return pages and search results from the web, through Anthropic’s servers |

The support agent needs three built-in tools: `read` and `write` for its draft, and `web_fetch` for the help center. It looks up orders through a [custom tool](https://platform.claude.com/docs/en/managed-agents/tools#custom-tools), `lookup_order`, that your application runs. Your application holds the API key for your order API, so the agent needs neither `bash` nor a credential.

The following sample limits `web_fetch` to `help.example.com` with `allowed_domains` (java, php: `allowedDomains`; csharp, go: `AllowedDomains`). It sets `auto` on `write` and `web_fetch`, as [Approve risky actions](https://platform.claude.com/docs/en/managed-agents/secure-deployment#approve-risky-actions) recommends. If a customer’s ticket leads the agent to use these tools, the agent can only change files in the sandbox or open help center pages. That is why neither tool needs `always_ask`. The sample also sets `always_ask` in `default_config` (java, php: `defaultConfig`; csharp, go: `DefaultConfig`), so a tool you enable later without its own policy uses `always_ask`:

<CodeGroup defaultLanguage="CLI">
  ```bash cURL
  curl -fsSL https://api.anthropic.com/v1/agents \
    -H "x-api-key: $ANTHROPIC_API_KEY" \
    -H "anthropic-version: 2026-10-21" \
    -H "anthropic-beta: managed-agents-2026-04-01" \
    -H "content-type: application/json" \
    -d '{
      "name": "Support Agent",
      "model": "claude-opus-5-6",
      "tools": [
        {
          "type": "agent_toolset_20260401",
          "default_config": {
            "enabled": false,
            "permission_policy": {"type": "always_ask"}
          },
          "configs": [
            {"name": "read", "enabled": true, "permission_policy": {"type": "always_allow"}},
            {"name": "write", "enabled": true, "permission_policy": {"type": "auto"}},
            {
              "name": "web_fetch",
              "enabled": true,
              "allowed_domains": ["help.example.com"],
              "permission_policy": {"type": "auto"}
            }
          ]
        },
        {
          "type": "custom",
          "name": "lookup_order",
          "description": "Look up one order by its ID. Returns the status, the items, and the delivery date.",
          "input_schema": {
            "type": "object",
            "properties": {
              "order_id": {"type": "string", "description": "The order ID from the ticket"}
            },
            "required": ["order_id"]
          }
        }
      ]
    }'
  ```

  <CodeGroupItem>
    ```bash CLI
    ant apply agent.md
    ```

    <File filename="agent.md">
      ```markdown
      ---
      name: Support Agent
      model: claude-opus-5-6
      tools:
        - type: agent_toolset_20260401
          default_config:
            enabled: false
            permission_policy:
              type: always_ask
          configs:
            - name: read
              enabled: true
              permission_policy:
                type: always_allow
            - name: write
              enabled: true
              permission_policy:
                type: auto
            - name: web_fetch
              enabled: true
              allowed_domains: [help.example.com]
              permission_policy:
                type: auto
        - type: custom
          name: lookup_order
          description: Look up one order by its ID. Returns the status, the items, and the delivery date.
          input_schema:
            type: object
            properties:
              order_id:
                type: string
                description: The order ID from the ticket
            required:
              - order_id
      ---
      ```
    </File>
  </CodeGroupItem>

  ```python Python
  tools = [
      {
          "type": "agent_toolset_20260401",
          "default_config": {
              "enabled": False,
              "permission_policy": {"type": "always_ask"},
          },
          "configs": [
              {
                  "name": "read",
                  "enabled": True,
                  "permission_policy": {"type": "always_allow"},
              },
              {
                  "name": "write",
                  "enabled": True,
                  "permission_policy": {"type": "auto"},
              },
              {
                  "name": "web_fetch",
                  "enabled": True,
                  "allowed_domains": ["help.example.com"],
                  "permission_policy": {"type": "auto"},
              },
          ],
      },
      {
          "type": "custom",
          "name": "lookup_order",
          "description": "Look up one order by its ID. Returns the status, the items, and the delivery date.",
          "input_schema": {
              "type": "object",
              "properties": {
                  "order_id": {
                      "type": "string",
                      "description": "The order ID from the ticket",
                  },
              },
              "required": ["order_id"],
          },
      },
  ]
  ```

  ```typescript TypeScript
  const tools = [
    {
      type: "agent_toolset_20260401",
      default_config: {
        enabled: false,
        permission_policy: { type: "always_ask" }
      },
      configs: [
        {
          name: "read",
          enabled: true,
          permission_policy: { type: "always_allow" }
        },
        {
          name: "write",
          enabled: true,
          permission_policy: { type: "auto" }
        },
        {
          name: "web_fetch",
          enabled: true,
          allowed_domains: ["help.example.com"],
          permission_policy: { type: "auto" }
        }
      ]
    },
    {
      type: "custom",
      name: "lookup_order",
      description:
        "Look up one order by its ID. Returns the status, the items, and the delivery date.",
      input_schema: {
        type: "object",
        properties: {
          order_id: { type: "string", description: "The order ID from the ticket" }
        },
        required: ["order_id"]
      }
    }
  ] satisfies Anthropic.Beta.AgentCreateParams["tools"];
  ```

  ```csharp C#
  using System.Text.Json;
  using Anthropic.Models.Beta.Agents;
  using Tool = Anthropic.Models.Beta.Agents.Tool;

  Tool[] tools =
  [
      new BetaManagedAgentsAgentToolset20260401Params
      {
          DefaultConfig = new()
          {
              Enabled = false,
              PermissionPolicy = new BetaManagedAgentsAlwaysAskPolicy(),
          },
          Configs =
          [
              new BetaManagedAgentsReadToolConfigParams
              {
                  Enabled = true,
                  PermissionPolicy = new BetaManagedAgentsAlwaysAllowPolicy(),
              },
              new BetaManagedAgentsWriteToolConfigParams
              {
                  Enabled = true,
                  PermissionPolicy = new BetaManagedAgentsAutoPolicy(),
              },
              new BetaManagedAgentsWebFetchToolConfigParams
              {
                  Enabled = true,
                  AllowedDomains = ["help.example.com"],
                  PermissionPolicy = new BetaManagedAgentsAutoPolicy(),
              },
          ],
      },
      new BetaManagedAgentsCustomToolParams
      {
          Name = "lookup_order",
          Description = "Look up one order by its ID. Returns the status, the items, and the delivery date.",
          InputSchema = new()
          {
              Properties = new Dictionary<string, JsonElement>
              {
                  ["order_id"] = JsonSerializer.SerializeToElement(
                      new { type = "string", description = "The order ID from the ticket" }
                  ),
              },
              Required = ["order_id"],
          },
      },
  ];
  ```

  ```go Go
  tools := []anthropic.BetaAgentNewParamsToolUnion{{
  	OfAgentToolset20260401: &anthropic.BetaManagedAgentsAgentToolset20260401Params{
  		DefaultConfig: anthropic.BetaManagedAgentsAgentToolsetDefaultConfigParams{
  			Enabled: anthropic.Bool(false),
  			PermissionPolicy: anthropic.BetaManagedAgentsAgentToolsetDefaultConfigParamsPermissionPolicyUnion{
  				OfAlwaysAsk: &anthropic.BetaManagedAgentsAlwaysAskPolicyParam{},
  			},
  		},
  		Configs: []anthropic.BetaManagedAgentsAgentToolConfigParamsUnion{
  			{OfRead: &anthropic.BetaManagedAgentsReadToolConfigParams{
  				Enabled: anthropic.Bool(true),
  				PermissionPolicy: anthropic.BetaManagedAgentsReadToolConfigParamsPermissionPolicyUnion{
  					OfAlwaysAllow: &anthropic.BetaManagedAgentsAlwaysAllowPolicyParam{},
  				},
  			}},
  			{OfWrite: &anthropic.BetaManagedAgentsWriteToolConfigParams{
  				Enabled: anthropic.Bool(true),
  				PermissionPolicy: anthropic.BetaManagedAgentsWriteToolConfigParamsPermissionPolicyUnion{
  					OfAuto: &anthropic.BetaManagedAgentsAutoPolicyParam{},
  				},
  			}},
  			{OfWebFetch: &anthropic.BetaManagedAgentsWebFetchToolConfigParams{
  				AllowedDomains: []string{"help.example.com"},
  				Enabled:        anthropic.Bool(true),
  				PermissionPolicy: anthropic.BetaManagedAgentsWebFetchToolConfigParamsPermissionPolicyUnion{
  					OfAuto: &anthropic.BetaManagedAgentsAutoPolicyParam{},
  				},
  			}},
  		},
  	},
  }, {
  	OfCustom: &anthropic.BetaManagedAgentsCustomToolParams{
  		Name:        "lookup_order",
  		Description: "Look up one order by its ID. Returns the status, the items, and the delivery date.",
  		InputSchema: anthropic.BetaManagedAgentsCustomToolInputSchemaParam{
  			Properties: map[string]any{
  				"order_id": map[string]any{
  					"type":        "string",
  					"description": "The order ID from the ticket",
  				},
  			},
  			Required: []string{"order_id"},
  		},
  	},
  }}
  ```

  ```java Java
  import com.anthropic.core.JsonValue;
  import com.anthropic.models.beta.agents.*;
  import java.util.List;
  import java.util.Map;

  var tools = List.of(
      AgentCreateParams.Tool.ofAgentToolset20260401(
          BetaManagedAgentsAgentToolset20260401Params.builder()
              .defaultConfig(
                  BetaManagedAgentsAgentToolsetDefaultConfigParams.builder()
                      .enabled(false)
                      .permissionPolicy(BetaManagedAgentsAlwaysAskPolicy.builder().build())
                      .build()
              )
              .addConfig(
                  BetaManagedAgentsReadToolConfigParams.builder()
                      .enabled(true)
                      .permissionPolicy(BetaManagedAgentsAlwaysAllowPolicy.builder().build())
                      .build()
              )
              .addConfig(
                  BetaManagedAgentsWriteToolConfigParams.builder()
                      .enabled(true)
                      .permissionPolicy(BetaManagedAgentsAutoPolicy.builder().build())
                      .build()
              )
              .addConfig(
                  BetaManagedAgentsWebFetchToolConfigParams.builder()
                      .enabled(true)
                      .allowedDomains(List.of("help.example.com"))
                      .permissionPolicy(BetaManagedAgentsAutoPolicy.builder().build())
                      .build()
              )
              .build()
      ),
      AgentCreateParams.Tool.ofCustom(
          BetaManagedAgentsCustomToolParams.builder()
              .name("lookup_order")
              .description("Look up one order by its ID. Returns the status, the items, and the delivery date.")
              .inputSchema(
                  BetaManagedAgentsCustomToolInputSchema.builder()
                      .properties(
                          BetaManagedAgentsCustomToolInputSchema.Properties.builder()
                              .putAdditionalProperty("order_id", JsonValue.from(Map.of(
                                  "type", "string",
                                  "description", "The order ID from the ticket")))
                              .build()
                      )
                      .addRequired("order_id")
                      .build()
              )
              .build()
      )
  );
  ```

  ```php PHP
  use Anthropic\Beta\Agents\BetaManagedAgentsAgentToolset20260401Params;
  use Anthropic\Beta\Agents\BetaManagedAgentsAgentToolsetDefaultConfigParams;
  use Anthropic\Beta\Agents\BetaManagedAgentsAlwaysAllowPolicy;
  use Anthropic\Beta\Agents\BetaManagedAgentsAlwaysAskPolicy;
  use Anthropic\Beta\Agents\BetaManagedAgentsAutoPolicy;
  use Anthropic\Beta\Agents\BetaManagedAgentsCustomToolInputSchema;
  use Anthropic\Beta\Agents\BetaManagedAgentsCustomToolParams;
  use Anthropic\Beta\Agents\BetaManagedAgentsReadToolConfigParams;
  use Anthropic\Beta\Agents\BetaManagedAgentsWebFetchToolConfigParams;
  use Anthropic\Beta\Agents\BetaManagedAgentsWriteToolConfigParams;

  $tools = [
      BetaManagedAgentsAgentToolset20260401Params::with(
          defaultConfig: BetaManagedAgentsAgentToolsetDefaultConfigParams::with(
              enabled: false,
              permissionPolicy: BetaManagedAgentsAlwaysAskPolicy::with(),
          ),
          configs: [
              BetaManagedAgentsReadToolConfigParams::with(
                  enabled: true,
                  permissionPolicy: BetaManagedAgentsAlwaysAllowPolicy::with(),
              ),
              BetaManagedAgentsWriteToolConfigParams::with(
                  enabled: true,
                  permissionPolicy: BetaManagedAgentsAutoPolicy::with(),
              ),
              BetaManagedAgentsWebFetchToolConfigParams::with(
                  allowedDomains: ['help.example.com'],
                  enabled: true,
                  permissionPolicy: BetaManagedAgentsAutoPolicy::with(),
              ),
          ],
      ),
      BetaManagedAgentsCustomToolParams::with(
          name: 'lookup_order',
          description: 'Look up one order by its ID. Returns the status, the items, and the delivery date.',
          inputSchema: BetaManagedAgentsCustomToolInputSchema::with(
              properties: ['order_id' => ['type' => 'string', 'description' => 'The order ID from the ticket']],
              required: ['order_id'],
          ),
      ),
  ];
  ```

  ```ruby Ruby
  tools = [
    {
      type: "agent_toolset_20260401",
      default_config: {
        enabled: false,
        permission_policy: {type: "always_ask"}
      },
      configs: [
        {
          name: "read",
          enabled: true,
          permission_policy: {type: "always_allow"}
        },
        {
          name: "write",
          enabled: true,
          permission_policy: {type: "auto"}
        },
        {
          name: "web_fetch",
          enabled: true,
          allowed_domains: ["help.example.com"],
          permission_policy: {type: "auto"}
        }
      ]
    },
    {
      type: "custom",
      name: "lookup_order",
      description: "Look up one order by its ID. Returns the status, the items, and the delivery date.",
      input_schema: {
        type: "object",
        properties: {order_id: {type: "string", description: "The order ID from the ticket"}},
        required: ["order_id"]
      }
    }
  ]
  ```

  ```rust Rust
  use anthropic::types::beta::agents::{
      BetaManagedAgentsAgentToolParams, BetaManagedAgentsAgentToolset20260401Params,
      BetaManagedAgentsAgentToolsetDefaultConfigParams, BetaManagedAgentsCustomToolInputSchema,
      BetaManagedAgentsCustomToolParams, BetaManagedAgentsPermissionPolicy,
      BetaManagedAgentsReadToolConfigParams, BetaManagedAgentsWebFetchToolConfigParams,
      BetaManagedAgentsWriteToolConfigParams,
  };
  use serde_json::json;

  #[tokio::main]
  async fn main() -> anthropic::Result<()> {
      let defaults = BetaManagedAgentsAgentToolsetDefaultConfigParams::new()
          .enabled(false)
          .permission_policy(BetaManagedAgentsPermissionPolicy::always_ask());
      let read = BetaManagedAgentsReadToolConfigParams::new()
          .enabled(true)
          .permission_policy(BetaManagedAgentsPermissionPolicy::always_allow());
      let write = BetaManagedAgentsWriteToolConfigParams::new()
          .enabled(true)
          .permission_policy(BetaManagedAgentsPermissionPolicy::auto());
      let web_fetch = BetaManagedAgentsWebFetchToolConfigParams::new()
          .enabled(true)
          .allowed_domains(["help.example.com"])
          .permission_policy(BetaManagedAgentsPermissionPolicy::auto());
      let toolset = BetaManagedAgentsAgentToolset20260401Params::new()
          .default_config(defaults)
          .add_config(read)
          .add_config(write)
          .add_config(web_fetch);

      let schema = BetaManagedAgentsCustomToolInputSchema::try_from(json!({
          "type": "object",
          "properties": {
              "order_id": { "type": "string", "description": "The order ID from the ticket" },
          },
          "required": ["order_id"],
      }))?;
      let lookup_order = BetaManagedAgentsCustomToolParams::builder()
          .name("lookup_order")
          .description(
              "Look up one order by its ID. Returns the status, the items, and the delivery date.",
          )
          .input_schema(schema)
          .build();

      let tools: Vec<BetaManagedAgentsAgentToolParams> = vec![toolset.into(), lookup_order.into()];
      Ok(())
  }
  ```
</CodeGroup>

The sample leaves `lookup_order` on `always_allow` because the tool only reads and the application checks its calls.

An [agent update](https://platform.claude.com/docs/en/managed-agents/agent-setup#update-semantics) replaces the whole `tools` (csharp, go: `Tools`) array, so send every entry you want to keep.

An agent update reaches only new sessions, so also check deployments, agents that list this agent, and existing sessions:

* A deployment pins an agent version, so point each deployment at the new one.
* An agent that lists this one in the [`predefined_agents` (java, php: `predefinedAgents`; csharp, go: `PredefinedAgents`) list of `subagents` (csharp, go: `Subagents`)](https://platform.claude.com/docs/en/managed-agents/multiagent-orchestration#list-the-subagents) or of `workflows` (csharp, go: `Workflows`) keeps the version it pinned. Update that agent too.
* To tighten a session that already exists, [update that session’s tools](https://platform.claude.com/docs/en/managed-agents/session-operations#updating-the-agent-configuration). The session must be `idle`, and the update replaces the whole `tools` (csharp, go: `Tools`) array. In a multiagent session, new `allowed_domains` (java, php: `allowedDomains`; csharp, go: `AllowedDomains`) and `blocked_domains` (java, php: `blockedDomains`; csharp, go: `BlockedDomains`) lists on the web tools of the agent the session runs also apply to every other agent. They apply from each agent’s next turn. Those agents’ enabled tools and permission policies do not change. To change those, update each agent, then start a new session.

Limit MCP servers and custom tools to what the agent needs, too:

* **MCP servers:** An MCP toolset enables every tool the server exposes by default. Set `default_config.enabled` (java, php: `defaultConfig.enabled`; csharp, go: `DefaultConfig.Enabled`) to `false` and enable named tools, so tools a server adds later stay off. Remove servers the agent does not use. See [MCP connector](https://platform.claude.com/docs/en/managed-agents/mcp-connector#configure-which-mcp-tools-are-available).
* **Custom tools:** Your application runs them. Validate each call’s input in your application and limit what the tool can touch.

## Keep untrusted input away from powerful tools

Check which tools and credentials an agent holds whenever it reads untrusted input, which is text that someone outside your team can write. This section uses two terms:

* **Untrusted input:** Webpages, search results, support tickets, emails, repository files, uploads, MCP server results, custom tool results that carry outside text, and end-user messages that you relay
* **Powerful tools:** `bash`, `write`, `edit`, `web_fetch`, `web_search`, MCP tools and custom tools that write or send data, and any tool that uses a credential

Text in untrusted input can tell the agent to use a powerful tool it holds. The support agent reads tickets, so it reaches your order API only through the custom tool `lookup_order`. Your application checks that the order belongs to the ticket’s sender.

| Input the agent reads | Power it also has | Do this |
| ----- | ----- | ----- |
| Tickets, emails, or uploads | `bash` with a credential | Replace `bash` with a custom tool that does one thing. If the agent must keep `bash`, approve each call with `always_ask` |
| Webpages or search results | Writing files or changing records | Turn off the web tools, or limit them to sites you operate or trust |
| MCP results or repository files | MCP tools that write | Use `always_ask` on an MCP tool that writes if you cannot undo its changes. Also, use it if text in a tool result should not be enough to make it run. Enable only the tools the agent needs |
| A mounted GitHub repository | Any tool | Mount only repositories you trust. An agent with `read` loads skills from the repository’s `.claude/skills` directory as agent instructions, with no review step. See [Load skills from a GitHub repository](https://platform.claude.com/docs/en/managed-agents/skills#load-skills-from-a-github-repository) |
| Any untrusted input | Writing to a [memory store](https://platform.claude.com/docs/en/managed-agents/memory#attach-a-memory-store-to-a-session) | Attach the store as `read_only` unless the agent must write. The default is `read_write`, and later sessions read saved text as trusted memory |

In a cloud environment, reading a file with `read` can also load `CLAUDE.md` and `AGENTS.md` files as instructions. They load from the file’s directory and its parent directories, up to the sandbox’s working directory. Files they reference with `@` and a path, such as `@docs/setup.md`, also load, up to five references deep. A reference can point anywhere in the sandbox, for example `@/etc/hosts`. No setting turns this off except disabling `read`, so treat a repository, package, or archive that someone outside your team can write as untrusted input.

When an agent must read untrusted input and also act, this guide recommends one of three designs:

* **Split reading from acting.** In one multiagent session, a [lead agent](https://platform.claude.com/docs/en/managed-agents/multiagent-orchestration#list-the-subagents) gives tasks to a fetcher, which reads the web, and a writer, which changes files or records.
* **Give the agent one narrow custom tool.** Your application runs the tool, checks its input, and holds the credential. The support agent uses this design, not the split. See [Answer tool calls that pause the session](https://platform.claude.com/docs/en/managed-agents/events-and-streaming#answer-tool-calls-that-pause-the-session).
* **Require a person’s approval.** Use `always_ask` on the powerful tool so a person approves each call.

The split uses three agents:

| Agent | Reads | Holds | Passes on |
| ----- | ----- | ----- | ----- |
| Lead (the agent that the session runs) | Your message, and what the other agents send back | No built-in tools. The `predefined_agents` (java, php: `predefinedAgents`; csharp, go: `PredefinedAgents`) list of its `subagents` (csharp, go: `Subagents`) names the fetcher and the writer | A task to each agent |
| Fetcher | Webpages and search results | `web_fetch` and `web_search` only, each with `allowed_domains` (java, php: `allowedDomains`; csharp, go: `AllowedDomains`) | Short results, in a format you ask for in its system prompt |
| Writer | The task from the lead | The tools that write files, run commands, or change records, on `auto` or `always_ask`. No web tools | Its result |

The fetcher builds its results from untrusted pages, and the lead can pass their text on to the writer. Keep `auto` or `always_ask` on the writer’s tools. The fetcher can still send some of what it reads to the sites on its `web_fetch` list, and to the search provider in its queries.

Agents in one multiagent session [share the sandbox](https://platform.claude.com/docs/en/managed-agents/multiagent-orchestration#how-it-works), its files, and the vault credentials, so this split separates only their tools and conversations. For a stronger split, use two sessions with separate environments and vaults. Have your application pass only fixed fields, such as an order ID, between the two sessions.

## Set limits and a way to stop

Set a budget when you create each session, and decide in advance how you stop an agent.

| Control | What it does |
| ----- | ----- |
| Session budget | A cap on spend at public list prices. At the cap, the session and each [thread](https://platform.claude.com/docs/en/managed-agents/session-threads) pause. Requests in progress can complete and their tool calls still run, so spend can pass the cap. See [When a session reaches its budget](https://platform.claude.com/docs/en/managed-agents/budgets#when-a-session-reaches-its-budget) |
| Deployment budget | The same cap, applied to each session a deployment starts |
| [`user.interrupt` event](https://platform.claude.com/docs/en/managed-agents/events-and-streaming#interrupt-the-agent) | Stops the model response immediately. A running tool call can complete first. The session goes `idle`, unless a workflow run keeps it `running`, and resumes on your next message. An interrupt ends no workflow run |
| Archive or delete a session | Archiving keeps the history and blocks new events. Deleting is permanent. It deletes the record, events, and sandbox |
| Pause or archive a deployment | Pausing stops new scheduled runs but still allows manual runs. Archiving ends the schedule permanently. Sessions already running keep running |
| Archive or delete a vault or credential | Removes the secret from running sessions without a restart. Allow for a delay. The sessions keep running, so interrupt them too. A token the agent already fetched with the secret stays in the sandbox |

To stop a running agent, follow these steps:

1. Send `user.interrupt` by itself.
2. For a scheduled agent, also pause the deployment so that no new scheduled run starts. To end the schedule permanently, archive the deployment.
3. If a key might be exposed, rotate it at the service that issued it.
4. If the agent has workflow runs open, also send a `user.message` that asks it to stop them, because an interrupt ends no run. See [Interrupt a session with runs open](https://platform.claude.com/docs/en/managed-agents/workflow-runs#interrupt-a-session-with-runs-open) for the tool calls to cancel first.
5. Wait for the session to go `idle`. A running session cannot be archived or deleted.
6. Archive the session to keep its history. Delete it when you no longer need the history.

An interrupt does not undo what the agent already did or sent. Archiving an agent does not stop its running sessions.

A budget’s `max_list_cost.amount` (java, php: `maxListCost.amount`; csharp, go: `MaxListCost.Amount`) is a whole number of US cents written as a string, so `"125"` means $1.25 USD. See [Set a budget at session creation](https://platform.claude.com/docs/en/managed-agents/budgets#set-a-budget-at-session-creation).

You cannot add a budget to a session created without one. To change or remove a cap, see [Resume a session at its budget](https://platform.claude.com/docs/en/managed-agents/budgets#resume-a-session-at-its-budget). After you remove a session’s cap, you cannot set a new one.

A budget caps spending, but it does not limit what the agent does before the cap. To keep workloads with different trust levels apart, use separate [workspaces](https://platform.claude.com/docs/en/manage-claude/workspaces). Limit each workload to one workspace: where you can, a [Workload Identity Federation](https://platform.claude.com/docs/en/manage-claude/workload-identity-federation) rule enabled only in it, otherwise an API key scoped to it. Access to several workspaces lets the workload act in any of them.

See [Session budgets](https://platform.claude.com/docs/en/managed-agents/budgets), [Session operations](https://platform.claude.com/docs/en/managed-agents/session-operations#archiving-a-session), and [Scheduled deployments](https://platform.claude.com/docs/en/managed-agents/scheduled-deployments#managing-deployment-lifecycle).

## Limit the IP addresses your requests can come from

Consider [IP allowlisting](https://platform.claude.com/docs/en/manage-claude/ip-allowlist), which is in beta, if your organization’s requests come from fixed public IP addresses that you control. With it on, [covered endpoints](https://platform.claude.com/docs/en/manage-claude/ip-allowlist#where-the-allowlist-applies), including those for agents, sessions, and vaults, reject requests from unlisted addresses. On the covered Managed Agents endpoints, that includes requests with an API key or with an access token from [Workload Identity Federation](https://platform.claude.com/docs/en/manage-claude/workload-identity-federation). This makes a leaked key or token much harder to use on those endpoints.

The allowlist applies to your entire organization, so an address left off the list loses access to the covered endpoints and the Claude Console. To [avoid a lockout](https://platform.claude.com/docs/en/manage-claude/ip-allowlist#avoid-locking-yourself-out), follow these steps:

1. Collect the public IPv4 and IPv6 addresses or ranges that traffic leaves from, for every network your organization uses. Home and mobile addresses can change without notice.
2. Have an organization admin [add all of them before saving the allowlist](https://platform.claude.com/docs/en/manage-claude/ip-allowlist#turn-on-the-allowlist).

In step 1, these addresses are easy to miss:

| Add the addresses of | If they are left out |
| ----- | ----- |
| Servers that send tool results or approvals | Sessions that wait for them stay paused |
| [Self-hosted sandbox](https://platform.claude.com/docs/en/managed-agents/self-hosted-sandboxes) workers, and the sandboxes they launch | Sessions can [stay queued](https://platform.claude.com/docs/en/managed-agents/self-hosted-sandboxes-operations#a-session-stays-queued) or stop making progress |
| People and scripts that [stop an agent](https://platform.claude.com/docs/en/managed-agents/secure-deployment#set-limits-and-a-way-to-stop) | They cannot interrupt a session, so it keeps running |

Keep these points in mind:

* **Agents:** The allowlist covers your requests, not the agents themselves. A session in a cloud environment has no address to add, even when a scheduled deployment starts it. You still need to [limit the network](https://platform.claude.com/docs/en/managed-agents/secure-deployment#limit-the-network).
* **Keys in a sandbox:** Do not rely on the allowlist to contain an agent that holds a Claude API key or Claude API access token. [Keep both away from the agent](https://platform.claude.com/docs/en/managed-agents/secure-deployment#keep-credentials-in-vaults), even in a vault.
* **Platforms:** For Managed Agents, IP allowlisting works only on the [first-party Claude API](https://platform.claude.com/docs/en/api/overview#claude-api-vs-cloud-platforms).

See [IP allowlisting limitations](https://platform.claude.com/docs/en/manage-claude/ip-allowlist#limitations).

## Access through Google Cloud IAM

On [Claude Models on Google Cloud (Anthropic managed)](https://platform.claude.com/docs/en/build-with-claude/claude-models-on-google-cloud/anthropic-managed#claude-managed-agents), Google Cloud IAM controls access. Keep these two points in mind:

* **Separating workloads:** An IAM role applies to every workspace in the Google Cloud project. Keep vaults and workloads with different trust levels in separate Google Cloud projects. See [Access on cloud platforms](https://platform.claude.com/docs/en/manage-claude/workspaces#access-on-cloud-platforms).
* **Stopping an agent:** Revoking Google Cloud access does not stop a running session or a scheduled deployment. To stop them, follow the steps in [Set limits and a way to stop](https://platform.claude.com/docs/en/managed-agents/secure-deployment#set-limits-and-a-way-to-stop).

## Next steps

<CardGroup cols={2}>
  <Card title="Cloud environment setup" icon="cloud" href="https://platform.claude.com/docs/en/managed-agents/environments">
    Networking modes, allowed hosts, and package managers.
  </Card>

  <Card title="Permission policies" icon="check" href="https://platform.claude.com/docs/en/managed-agents/permission-policies">
    Approval policies and confirmation requests.
  </Card>

  <Card title="Authenticate with vaults" icon="lock" href="https://platform.claude.com/docs/en/managed-agents/vaults">
    Credential types, injection locations, and rotation.
  </Card>

  <Card title="Session budgets" icon="coins" href="https://platform.claude.com/docs/en/managed-agents/budgets">
    Caps, resuming at a budget, and budgets on deployments.
  </Card>
</CardGroup>