---
title: Security risks and sandbox boundaries
url: https://platform.claude.com/docs/en/managed-agents/secure-deployment-risks
description: Why an agent's settings matter for security, and what the Managed Agents sandbox can and cannot do.
featureMetadata:
  topic:
    title: Managed Agents
    url: https://platform.claude.com/docs/en/managed-agents/overview
  status: beta
  betaHeader: managed-agents-2026-04-01
  zdr:
    eligibility: not-eligible
    note: Not eligible for ZDR, except for self-hosted Managed Agents under Legacy ZDR. Sessions are stateful resources; transcripts persist until you delete them.
  supportedModels:
    - claude-fable-5-2
    - claude-mythos-5-2
    - claude-fable-5-1
    - claude-mythos-5-1
    - claude-fable-5
    - claude-mythos-5
    - claude-mythos-preview
    - claude-opus-5-6
    - claude-opus-5-5
    - claude-opus-5
    - claude-sonnet-5-6
    - claude-sonnet-5-5
    - claude-sonnet-5
    - claude-haiku-5-5
    - claude-haiku-4-5-20251001
    - claude-opus-4-8
    - claude-opus-4-7
    - claude-opus-4-6
    - claude-sonnet-4-6
    - claude-opus-4-5-20251101
  supportedPlatforms:
    Claude API: beta
    Amazon Bedrock: beta
    Claude Platform on AWS: beta
    Claude Models on Google Cloud (Anthropic managed): beta
---

This page explains why the settings in [Secure your Managed Agents deployment](https://platform.claude.com/docs/en/managed-agents/secure-deployment) matter, and what the sandbox can and cannot do.

## Why this matters

Hidden instructions in content that an agent reads can steer the agent. This is called [prompt injection](https://platform.claude.com/docs/en/test-and-evaluate/strengthen-guardrails/mitigate-jailbreaks). Claude is inherently resilient to it, but model behavior is not a security control. The settings in [Secure your Managed Agents deployment](https://platform.claude.com/docs/en/managed-agents/secure-deployment) limit the effect if an attempt succeeds.

Claude can also take a step you did not expect while it keeps working to complete the task you gave it. For example, it might use a tool or credential it can reach to get past an obstacle. The same settings limit what such a step can reach, and an [offline reviewer](https://platform.claude.com/docs/en/managed-agents/secure-deployment-monitoring#optionally-have-an-offline-reviewer-read-every-transcript) can flag it afterward.

| What can go wrong | Example | Controls |
| ----- | ----- | ----- |
| Untrusted input steers the agent | A ticket tells the agent to cancel every open order | [Smallest tool set](https://platform.claude.com/docs/en/managed-agents/secure-deployment#give-the-agent-the-smallest-tool-set), [untrusted input kept away from powerful tools](https://platform.claude.com/docs/en/managed-agents/secure-deployment#keep-untrusted-input-away-from-powerful-tools), [approvals for risky actions](https://platform.claude.com/docs/en/managed-agents/secure-deployment#approve-risky-actions) |
| Code in the sandbox can use a credential | A script the agent was tricked into running sends the agent’s key to an outside host, or uses it to read every customer’s orders | [Credentials in vaults](https://platform.claude.com/docs/en/managed-agents/secure-deployment#keep-credentials-in-vaults), [limited networking](https://platform.claude.com/docs/en/managed-agents/secure-deployment#limit-the-network), [approvals for risky actions](https://platform.claude.com/docs/en/managed-agents/secure-deployment#approve-risky-actions) |
| An open network lets data out | A `bash` command posts a file to an outside host | [Limited networking](https://platform.claude.com/docs/en/managed-agents/secure-deployment#limit-the-network), the [`web_fetch` domain list](https://platform.claude.com/docs/en/managed-agents/secure-deployment#restrict-web-search-and-web-fetch) |
| Claude takes a step you did not expect | To get past an obstacle, it uses a tool or credential it can reach | The settings in [Secure your Managed Agents deployment](https://platform.claude.com/docs/en/managed-agents/secure-deployment). An [offline reviewer](https://platform.claude.com/docs/en/managed-agents/secure-deployment-monitoring#optionally-have-an-offline-reviewer-read-every-transcript) can flag the step afterward |

These settings lower the risk but do not remove it, so do not put data in the sandbox that must never leave it. An agent can still put data it is allowed to read into its own reply or tool output. Limit a key’s permissions at the service that issued it, because these settings do not limit them. The settings do not secure your custom tools, your MCP servers, or your self-hosted infrastructure.

## What the sandbox can and cannot do

Managed Agents keeps the agent loop, session history, and vault secrets outside the sandbox by design. For the design background, see [Scaling Managed Agents](https://www.anthropic.com/engineering/managed-agents).

| Part | Where it runs | What limits it |
| ----- | ----- | ----- |
| Agent loop | Anthropic’s servers | The tool set, permission policies, and budget that you set |
| `bash` and file tools | The sandbox. In a cloud environment, each session gets its own isolated Linux container | Environment networking, the tool set, and permission policies |
| `web_search` and `web_fetch` | Anthropic’s servers | The tool’s own domain list and your organization’s web search and web fetch settings in the Claude Console. In a `limited` cloud environment, the environment’s allowed hosts limit them too. `web_fetch` also opens only URLs that have already appeared in the session |
| Vault secret | Outside the sandbox. MCP credentials never enter it. For an environment variable credential, code sees a placeholder | For an MCP credential, the MCP server URL it is for. For an environment variable credential, the hosts the credential allows, its injection location, and the environment’s allowed hosts |
| Session history | Anthropic’s servers, until you delete the session | The API keys for the workspace, the Developer and Admin roles in the Claude Console, and session deletion |
| Custom tools | Your application | Your code and the tool’s permission policy if your code acts on each call’s outcome |

In a cloud environment, sessions do not share filesystem state. Sessions that attach the same memory store share it.

These limits do not replace each other. For example, limiting the environment’s hosts does not stop the agent from using a credential on a host you allowed.
