---
title: Reference
url: https://platform.claude.com/docs/en/managed-agents/reference
description: Event types, self-hosted worker CLI flags, supported MCP server types, rate limits, and branding guidelines for Claude Managed Agents.
featureMetadata:
  topic:
    title: Managed Agents
    url: https://platform.claude.com/docs/en/managed-agents/overview
  status: beta
  betaHeader: managed-agents-2026-04-01
  zdr:
    eligibility: not-eligible
    note: Not eligible for ZDR, except for self-hosted Managed Agents under Legacy ZDR. Sessions are stateful resources; transcripts persist until you delete them.
  supportedModels:
    - claude-fable-5-2
    - claude-mythos-5-2
    - claude-fable-5-1
    - claude-mythos-5-1
    - claude-fable-5
    - claude-mythos-5
    - claude-mythos-preview
    - claude-opus-5-6
    - claude-opus-5-5
    - claude-opus-5
    - claude-sonnet-5-6
    - claude-sonnet-5-5
    - claude-sonnet-5
    - claude-haiku-5-5
    - claude-haiku-4-5-20251001
    - claude-opus-4-8
    - claude-opus-4-7
    - claude-opus-4-6
    - claude-sonnet-4-6
    - claude-opus-4-5-20251101
  supportedPlatforms:
    Claude API: beta
    Amazon Bedrock: beta
    Claude Platform on AWS: beta
    Claude Models on Google Cloud (Anthropic managed): beta
---

This page collects reference material for Claude Managed Agents. For task-oriented guides, follow the links in each section. For the operations on the session resource, see [Session operations](https://platform.claude.com/docs/en/managed-agents/session-operations).

## Event types

Persisted event type strings follow a `{domain}.{action}` naming convention; the stream-only event deltas (see the **Event deltas** tab) are the exception. See [Session event stream](https://platform.claude.com/docs/en/managed-agents/events-and-streaming) for sending, streaming, and listing events. [Subscribe to webhooks](https://platform.claude.com/docs/en/managed-agents/webhooks#supported-event-types) lists webhook event types separately, and some of their names differ from the stream’s (for example, `session.status_idled` rather than `session.status_idle`).

<Tabs>
  <Tab title="User events">
    | Type | Description |
    | ----- | ----- |
    | `user.message` | A user message with text, image, or document content. |
    | `user.interrupt` | Stop the agent while it runs. It ends no [workflow run](https://platform.claude.com/docs/en/managed-agents/workflow-runs#interrupt-a-session-with-runs-open). |
    | `user.custom_tool_result` | Response to a custom tool call from the agent. |
    | `user.tool_confirmation` | Approve or deny an agent, MCP, or custom tool call when a permission policy requires confirmation. |
    | `user.define_outcome` | Define an [outcome](https://platform.claude.com/docs/en/managed-agents/define-outcomes) for the agent to work toward. |
    | `user.tool_result` | For sessions with `self_hosted` [environments](https://platform.claude.com/docs/en/managed-agents/self-hosted-sandboxes) only, your integration is responsible for providing `agent_toolset` results. The SDK helpers and CLI do this automatically. |
  </Tab>

  <Tab title="Agent events">
    | Type | Description |
    | ----- | ----- |
    | `agent.message` | Agent response content blocks. |
    | `agent.thinking` | Signals the agent is making forward progress through extended thinking. This is a progress signal only and does not carry the thinking content. |
    | `agent.tool_use` | Agent calls a prebuilt agent tool (bash, file operations, and so on). Carries `evaluated_permission` (java, php: `evaluatedPermission`; csharp, go: `EvaluatedPermission`) and, usually, `evaluation` (csharp, go: `Evaluation`) (see [how each call was evaluated](https://platform.claude.com/docs/en/managed-agents/permission-policies#see-how-each-call-was-evaluated)). |
    | `agent.tool_result` | Result of running a prebuilt agent tool. |
    | `agent.mcp_tool_use` | Agent calls an MCP server tool. Carries `evaluated_permission` (java, php: `evaluatedPermission`; csharp, go: `EvaluatedPermission`) and, usually, `evaluation` (csharp, go: `Evaluation`) (see [how each call was evaluated](https://platform.claude.com/docs/en/managed-agents/permission-policies#see-how-each-call-was-evaluated)). |
    | `agent.mcp_tool_result` | Result of running an MCP tool. |
    | `agent.custom_tool_use` | Agent calls one of your custom tools. If the call is allowed, respond with a `user.custom_tool_result` event. |
    | `agent.thread_context_compacted` | Conversation history was compacted to fit the context window. |
    | `agent.thread_message_received` | In a [multiagent](https://platform.claude.com/docs/en/managed-agents/multiagent-orchestration) session, a message from another thread arrived on the thread whose stream carries this event. On the primary thread, an agent sent a report or question to the agent that the session runs. |
    | `agent.thread_message_sent` | In a [multiagent](https://platform.claude.com/docs/en/managed-agents/multiagent-orchestration) session, the thread whose stream carries this event sent a message to another thread. On the primary thread, the agent that the session runs sent a task or follow-up message to another agent. |

    Message content in these events can include a `redacted` content block, `{"type": "redacted"}`: a placeholder for content withheld by Anthropic model policy. The block carries no other fields. Redacted blocks appear only in content the platform emits. If a user event includes one, the API rejects it with a 400 error.
  </Tab>

  <Tab title="Session events">
    | Type | Description |
    | ----- | ----- |
    | `session.status_running` | Agent is actively processing. |
    | `session.status_idle` | Agent finished its current task and is waiting for input. Includes a `stop_reason` (java, php: `stopReason`; csharp, go: `StopReason`) indicating why the agent stopped. |
    | `session.status_rescheduled` | A transient error occurred and the session is retrying automatically. |
    | `session.status_terminated` | Session ended, either because of an unrecoverable error or because it was archived. |
    | `session.deleted` | Session was deleted. Ends any active event stream. The session emits no further events. |
    | `session.updated` | Session update request changed at least one field. Includes only the fields that changed. Updates apply on the next turn. |
    | `session.error` | An error occurred during processing. Includes a typed `error` (csharp, go: `Error`) object with a `retry_status` (java, php: `retryStatus`; csharp, go: `RetryStatus`). |
    | `session.usage` | Snapshot of the session’s cumulative usage and tracked list cost. Carries the session’s usage totals and, if the session has one, its [budget](https://platform.claude.com/docs/en/managed-agents/budgets). |
    | `session.thread_created` | A [multiagent](https://platform.claude.com/docs/en/managed-agents/multiagent-orchestration) thread was created. It includes `workflow_run_id` (java: `workflowRunId`; php: `workflowRunID`; csharp, go: `WorkflowRunID`): the run’s ID for a [workflow run’s thread](https://platform.claude.com/docs/en/managed-agents/workflow-runs#a-runs-threads), and `null` (python: `None`; ruby: `nil`; java: `Optional.empty()`; go: `""`) for any other thread. |
    | `session.thread_status_running` | A session thread began executing. Every session emits this for its primary thread; in [multiagent](https://platform.claude.com/docs/en/managed-agents/multiagent-orchestration) sessions, child-thread transitions are also cross-posted to the primary stream. |
    | `session.thread_status_idle` | A session thread finished its turn and is awaiting input. Includes `stop_reason` (java, php: `stopReason`; csharp, go: `StopReason`). |
    | `session.thread_status_rescheduled` | A session thread hit a transient error and is retrying automatically. |
    | `session.thread_status_terminated` | A session thread terminated and accepts no further input, for example because it was archived or hit an unrecoverable error. An advisor thread also terminates when its consultation ends. The server archives a workflow run’s threads itself. |

    In a session whose agent has [dynamic workflows](https://platform.claude.com/docs/en/managed-agents/multiagent-orchestration#dynamic-workflows) turned on, these `workflow_run.*` events arrive on the session’s stream:

    | Type | Description |
    | ----- | ----- |
    | `workflow_run.created` | A workflow run was created. Includes `workflow_run_id` (java: `workflowRunId`; php: `workflowRunID`; csharp, go: `WorkflowRunID`), the run’s `name` (csharp, go: `Name`) and `description` (csharp, go: `Description`), and `phases` (csharp, go: `Phases`), the phases declared for the run. A status event follows, though after an interrupt it might not. |
    | `workflow_run.status_running` | A workflow run is running. Sent when the run starts, which can be a while after `workflow_run.created`, and again when it resumes after a pause at the budget. A resume after an interrupt might not send it. A run that is idle from the start might get `workflow_run.status_idle` first. Includes `workflow_run_id` (java: `workflowRunId`; php: `workflowRunID`; csharp, go: `WorkflowRunID`). |
    | `workflow_run.status_idle` | A workflow run went idle: it was paused, for example at the session’s budget. A pause after an interrupt might not send it. Includes `workflow_run_id` (java: `workflowRunId`; php: `workflowRunID`; csharp, go: `WorkflowRunID`). |
    | `workflow_run.status_ended` | A workflow run ended. Includes `workflow_run_id` (java: `workflowRunId`; php: `workflowRunID`; csharp, go: `WorkflowRunID`) and `result` (csharp, go: `Result`), whose `type` (csharp, go: `Type`) says how the run ended. |
    | `workflow_run.error` | An error of a workflow run, or a start that the server refused. A run that ends in error gets it, with the same error, before its `workflow_run.status_ended`. Includes `error` (csharp, go: `Error`) and `workflow_run_id` (java: `workflowRunId`; php: `workflowRunID`; csharp, go: `WorkflowRunID`), which is `null` (python: `None`; ruby: `nil`; java: `Optional.empty()`; go: `""`) when no run was created. |
    | `workflow_run.phase_started` | A workflow run entered one of its phases. Includes `workflow_run_id` (java: `workflowRunId`; php: `workflowRunID`; csharp, go: `WorkflowRunID`) and `workflow_run_phase_id` (java: `workflowRunPhaseId`; php: `workflowRunPhaseID`; csharp, go: `WorkflowRunPhaseID`). |
    | `workflow_run.phase_ended` | A workflow run left a phase. Includes `workflow_run_id` (java: `workflowRunId`; php: `workflowRunID`; csharp, go: `WorkflowRunID`), `workflow_run_phase_id` (java: `workflowRunPhaseId`; php: `workflowRunPhaseID`; csharp, go: `WorkflowRunPhaseID`), and `phase_started_id` (java: `phaseStartedId`; php: `phaseStartedID`; csharp, go: `PhaseStartedID`). |
  </Tab>

  <Tab title="Span events">
    Span events are observability markers that wrap activity for timing and usage tracking.

    | Type | Description |
    | ----- | ----- |
    | `span.model_request_start` | A model inference call has started. |
    | `span.model_request_end` | A model inference call has completed. Includes `model_usage` (java, php: `modelUsage`; csharp, go: `ModelUsage`) with token counts. |
    | `span.outcome_evaluation_start` | [Outcome](https://platform.claude.com/docs/en/managed-agents/define-outcomes) evaluation has started. |
    | `span.outcome_evaluation_ongoing` | Heartbeat during an ongoing [outcome](https://platform.claude.com/docs/en/managed-agents/define-outcomes) evaluation. |
    | `span.outcome_evaluation_end` | An [outcome](https://platform.claude.com/docs/en/managed-agents/define-outcomes) evaluation cycle has completed. A `needs_revision` result means another cycle follows; `satisfied`, `max_iterations_reached`, `failed`, and `interrupted` are terminal. |
  </Tab>

  <Tab title="System events">
    | Type | Description |
    | ----- | ----- |
    | `system.message` | Append privileged system-level context that applies to the accompanying turn and all subsequent turns. For the models that accept it, see [Supported models](https://platform.claude.com/docs/en/managed-agents/events-and-streaming#supported-models). On an unsupported primary model, the API rejects the event with `model_does_not_support_mid_conversation_system`. |
  </Tab>

  <Tab title="Event deltas">
    Event deltas are stream-only preview events. The server emits them on stream connections (session-level or per-thread) that opt in with the `event_deltas` (curl: `event_deltas[]`; cli: `--event-delta`; java, php: `eventDeltas`; csharp, go: `EventDeltas`) parameter. The server never persists them to the session’s event history. See [Preview responses with event deltas](https://platform.claude.com/docs/en/managed-agents/event-deltas) for opting in, accumulating, and reconciling them.

    | Type | Description |
    | ----- | ----- |
    | `event_start` | A previewed event has started generating. Carries the upcoming event’s `type` (csharp, go: `Type`) and `id` (csharp, go: `ID`). Stream-only and never persisted. |
    | `event_delta` | Incremental content for a previewed event, identified by `event_id` (java: `eventId`; php: `eventID`; csharp, go: `EventID`). Stream-only and never persisted. |
  </Tab>
</Tabs>

## Self-hosted worker

See [Self-hosted worker reference](https://platform.claude.com/docs/en/managed-agents/self-hosted-sandboxes-reference) for the prebuilt workers that drive a `self_hosted` environment. It covers their `ant beta:worker` CLI flags, environment variables, filesystem paths, and SDK helper options.

## Supported MCP server types

Claude Managed Agents connects to [remote MCP servers](https://platform.claude.com/docs/en/agents-and-tools/remote-mcp-servers) that expose an HTTP endpoint, or to private MCP servers through [MCP tunnels](https://platform.claude.com/docs/en/agents-and-tools/mcp-tunnels/overview). The server should support MCP’s streamable HTTP transport; servers that only support the deprecated SSE transport still work through an automatic fallback. See [MCP connector](https://platform.claude.com/docs/en/managed-agents/mcp-connector) for declaring servers on an agent.

For more information on MCP and building MCP servers, see the [MCP documentation](https://modelcontextprotocol.io).

## Rate limits

Managed Agents endpoints are rate-limited for each organization:

| Operation | Limit |
| ----- | ----- |
| Create endpoints (such as agents, sessions, and environments) | 300 requests per minute |
| Read endpoints (such as retrieve, list, and stream) | 1,200 requests per minute |

Organization-level [spend limits and usage-tier rate limits](https://platform.claude.com/docs/en/api/rate-limits) also apply.

## Branding guidelines

For partners integrating Claude Managed Agents, use of Claude branding is optional. When you reference Claude in your product, follow these rules:

**Allowed:**

* “Claude Agent” (preferred for dropdown menus)
* “Claude” (when within a menu already labeled “Agents”)
* “\{YourAgentName} Powered by Claude” (if you have an existing agent name)

**Not allowed:**

* “Claude Code” or “Claude Code Agent”
* “Claude Cowork” or “Claude Cowork Agent”
* Claude Code-branded ASCII art or visual elements that mimic Claude Code

Your product should maintain its own branding and not appear to be Claude Code, Claude Cowork, or any other Anthropic product. For questions about branding compliance, contact the Anthropic [sales team](https://www.anthropic.com/contact-sales).
